---
title: Academy
url: https://platform.claude.com/docs/en/api/organization/academy
---

# Academy

## Academy › Enrollments

### List Academy Enrollments

**GET** `/v1/organizations/academy/enrollments`

List the Academy Enrollments of the organization's members. Each one shows a member's progress in one Claude Academy course.

The list includes only current members' enrollments that count toward the organization. An enrollment usually counts toward the organization that the member was signed in to when they enrolled. An enrollment can leave the list without notice, such as when a member leaves the organization or deletes their Claude Academy data.

**Accepted credentials:** an Admin API key with the `read:academy` scope.

This endpoint is available to Claude Enterprise organizations only. It is not available to Claude Platform (Claude Console) organizations, or to organizations with HIPAA readiness enabled.

#### Query parameters

- `limit: optional number`

  Number of items to return per page.

  Defaults to `20`. Ranges from `1` to `1000`.

  default: 20, minimum: 1, maximum: 1000

- `order: optional "asc" or "desc"`

  Sort direction. Defaults to `desc`, newest first.

  default: desc

  - `"asc"`

  - `"desc"`

- `order_by: optional "created_at" or "updated_at"`

  Timestamp field to sort by. Defaults to `created_at`. Enrollments with the same timestamp are sorted by `id`.

  default: created_at

  - `"created_at"`

  - `"updated_at"`

- `page: optional string`

  Optionally set to the `next_page` token from the previous response.

  minLength: 1, maxLength: 1024

- `"updated_at[gt]": optional string`

  Filter by `updated_at`, as an RFC 3339 timestamp. Set `order_by=updated_at` too. You can combine [gte], [gt], [lte] and [lt]. [gte] and [gt] also return enrollments updated slightly before the timestamp.

  format: date-time

- `"updated_at[gte]": optional string`

  Filter by `updated_at`, as an RFC 3339 timestamp. Set `order_by=updated_at` too. You can combine [gte], [gt], [lte] and [lt]. [gte] and [gt] also return enrollments updated slightly before the timestamp.

  format: date-time

- `"updated_at[lt]": optional string`

  Filter by `updated_at`, as an RFC 3339 timestamp. Set `order_by=updated_at` too. You can combine [gte], [gt], [lte] and [lt]. [gte] and [gt] also return enrollments updated slightly before the timestamp.

  format: date-time

- `"updated_at[lte]": optional string`

  Filter by `updated_at`, as an RFC 3339 timestamp. Set `order_by=updated_at` too. You can combine [gte], [gt], [lte] and [lt]. [gte] and [gt] also return enrollments updated slightly before the timestamp.

  format: date-time

#### Headers

- `"anthropic-version": optional string`

  The version of the Claude API you want to use.

  Read more about versioning and our version history [here](https://platform.claude.com/docs/en/api/versioning?sdk=http).

#### Returns

- `data: array of AcademyEnrollment`

  - `type: "academy_enrollment"`

    default: academy_enrollment

  - `id: string`

    Tagged ID of the enrollment (`acen_` prefix).

  - `actor: AcademyEnrollmentActor`

    The member whose enrollment this is. Check `type` before reading the other fields, because other types can be added.

    - `AcademyEnrollmentUserActor object`

      The member whose enrollment this is.

      - `type: "user_actor"`

        default: user_actor

      - `email_address: string or null`

        The member's email address; null if they have no verified one.

      - `user_id: string`

        Tagged ID of the user (`user_` prefix).

  - `badge_issued_at: string or null`

    RFC 3339 timestamp of when the member's badge for the course was issued; null while the member has no badge.

    format: date-time

  - `course_id: string`

    ID of the course (`acco_` prefix).

  - `course_title: string or null`

    The course's current title, in English; null when the course is no longer offered to the organization.

  - `created_at: string`

    RFC 3339 timestamp of when the member first enrolled.

    format: date-time

  - `status: AcademyEnrollmentStatus`

    How far the member got. Treat a `type` that you do not recognize as not completed.

    - `AcademyEnrollmentEnrolledStatus object`

      The member has enrolled.

      - `type: "enrolled"`

        default: enrolled

    - `AcademyEnrollmentInProgressStatus object`

      The member has started a lesson.

      - `type: "in_progress"`

        default: in_progress

    - `AcademyEnrollmentCompletedStatus object`

      The member has completed the course.

      - `type: "completed"`

        default: completed

      - `completed_at: string or null`

        RFC 3339 timestamp of when the member completed the course; null when the date is not known.

        format: date-time

    - `AcademyEnrollmentWithdrawnStatus object`

      The member has withdrawn from the course.

      - `type: "withdrawn"`

        default: withdrawn

  - `updated_at: string`

    RFC 3339 timestamp of the latest of: when Claude Academy recorded the enrollment, the last change to `status` or `badge_issued_at`, and when the member moved the enrollment to this organization.

    format: date-time

- `next_page: string or null`

  Token to provide in as `page` in the subsequent request to retrieve the next page of data.

#### Example

```bash
curl https://api.anthropic.com/v1/organizations/academy/enrollments \
    -H 'anthropic-version: 2026-10-21' \
    -H "Authorization: Bearer $ANTHROPIC_API_KEY"
```

##### Response (200)

```json
{
  "data": [
    {
      "id": "acen_01HXYZABCDEFGH",
      "actor": {
        "email_address": "user@example.com",
        "type": "user_actor",
        "user_id": "user_01WxYzAbCdEfGhJkMnPqRsTu"
      },
      "badge_issued_at": "2026-12-08T18:04:10Z",
      "course_id": "acco_tk9do23ky8ac",
      "course_title": "Claude Code 101",
      "created_at": "2026-12-03T16:20:00Z",
      "status": {
        "type": "enrolled"
      },
      "type": "academy_enrollment",
      "updated_at": "2026-12-08T18:04:10Z"
    }
  ],
  "next_page": "next_page"
}
```