---
title: Add a Telemetry Destination Workspace
url: https://platform.claude.com/docs/en/api/organization/telemetry_destinations/workspaces/add
---

# Add a Telemetry Destination Workspace

**POST** `/v1/organizations/telemetry_destinations/{destination_id}/workspaces/{workspace_id}`

Add one workspace to a destination's workspace list.

Under `include` the workspace's spans start going to the destination. Under `exclude` they stop. A list holds at most 1,000 workspaces.

Adding a workspace that is already on the list changes nothing and returns the existing entry. An archived workspace that isn't on the list yet can't be added. A destination whose `workspaces.type` is `all` doesn't have a list, so the API returns 400. To change which workspaces such a destination covers, update its `workspaces`.

See the [OpenTelemetry export guide](https://platform.claude.com/docs/en/manage-claude/opentelemetry/api?sdk=http#choose-workspaces-for-a-destination) to learn more about choosing the workspaces of a destination.

## Path parameters

- `destination_id: string`

  ID of the destination (`tdst_...`).

- `workspace_id: string`

  ID of the workspace to add (`wrkspc_...`).

## Headers

- `"anthropic-version": optional string`

  The version of the Claude API you want to use.

  Read more about versioning and our version history [here](https://platform.claude.com/docs/en/api/versioning?sdk=http).

## Returns

- `TelemetryDestinationWorkspace object`

  A workspace on a telemetry destination's workspace list.

  Under `include`, the destination covers the workspace. Under `exclude`, the destination covers every workspace except this one. The entry doesn't have an `id`. Its `telemetry_destination_id` and `workspace_id` together identify it.

  - `type: "telemetry_destination_workspace"`

  - `created_at: string`

    Time the workspace was added to the list.

    format: date-time

  - `telemetry_destination_id: string`

    ID of the telemetry destination (`tdst_...`).

  - `workspace_id: string`

    ID of the workspace (`wrkspc_...`).

## Example

```bash
curl https://api.anthropic.com/v1/organizations/telemetry_destinations/$DESTINATION_ID/workspaces/$WORKSPACE_ID \
    -X POST \
    -H 'Content-Length: 0' \
    -H 'anthropic-version: 2026-10-21' \
    -H "Authorization: Bearer $ANTHROPIC_API_KEY"
```

### Response (200)

```json
{
  "created_at": "2019-12-27T18:11:19.117Z",
  "telemetry_destination_id": "telemetry_destination_id",
  "type": "telemetry_destination_workspace",
  "workspace_id": "workspace_id"
}
```

## Example (Claude Platform on AWS)

```bash
curl https://aws-external-anthropic.$AWS_REGION.api.aws/v1/organizations/telemetry_destinations/$DESTINATION_ID/workspaces/$WORKSPACE_ID \
    -X POST \
    -H 'anthropic-version: 2026-10-21' \
    --aws-sigv4 "aws:amz:$AWS_REGION:aws-external-anthropic" \
    --user "$AWS_ACCESS_KEY_ID:$AWS_SECRET_ACCESS_KEY" \
    -H "x-amz-security-token: $AWS_SESSION_TOKEN" \
    -H "anthropic-workspace-id: $ANTHROPIC_AWS_WORKSPACE_ID"
```

## Example (Google Cloud, Anthropic managed)

```bash
curl https://claude.googleapis.com/v1/projects/$ANTHROPIC_GOOGLE_CLOUD_PROJECT/locations/global/claudeOrganization/invoke/v1/organizations/telemetry_destinations/$DESTINATION_ID/workspaces/$WORKSPACE_ID \
    -X POST \
    -H 'Content-Length: 0' \
    -H 'anthropic-version: 2026-10-21' \
    -H "Authorization: Bearer $(gcloud auth application-default print-access-token)"
```