---
title: Add Federation Rule Workspace
url: https://platform.claude.com/docs/en/api/organization/federation/rules/workspaces/add
---

# Add Federation Rule Workspace

**POST** `/v1/organizations/federation_rules/{federation_rule_id}/workspaces`

**Requires an OAuth access token with the `org:admin` scope**, from `ant auth login --scope org:admin` or a workload identity federation rule; Admin API keys are not accepted. See [Manage WIF with the Admin API](https://platform.claude.com/docs/en/manage-claude/wif-admin-api?sdk=http).

Enable a federation rule for a workspace.

Idempotent; re-enabling returns the existing enablement. The rule and
workspace must both belong to your organization. Membership of the
rule's target service account in this workspace is not checked at
enablement: token exchange into this workspace is rejected unless the
target is a member (it is implicitly a member of the default workspace).
Archived rules are rejected with 400. With an OAuth token, you can
manage rules whose `oauth_scope` is `workspace:developer` or
`workspace:inference`. For other scopes, you may need a Console session. See
[Permissions and
constraints](https://platform.claude.com/docs/en/manage-claude/wif-admin-api?sdk=http#permissions-and-constraints).

## Path parameters

- `federation_rule_id: string`

  ID of the federation rule.

## Headers

- `"anthropic-version": optional string`

  The version of the Claude API you want to use.

  Read more about versioning and our version history [here](https://platform.claude.com/docs/en/api/versioning?sdk=http).

## Body parameters

- `workspace_id: string`

  Tagged ID of the workspace to enable this rule for.

## Returns

- `FederationRuleWorkspace object`

  - `type: "federation_rule_workspace"`

    default: federation_rule_workspace

  - `created_at: string`

    When this workspace was enabled for the rule.

    format: date-time

  - `created_by_actor_id: string or null`

    Tagged ID (`user_...` or `svac_...`) of the actor that enabled this workspace for the rule, if known.

  - `federation_rule_id: string`

    Tagged ID of the federation rule.

  - `workspace_id: string`

    Tagged ID of the workspace this rule is enabled for.

  - `workspace_name: string or null`

    Workspace display name. Populated when listing; null in the enable response.

## Errors

Any method can also return the general [HTTP errors](https://platform.claude.com/docs/en/api/errors?sdk=http).

Each code below is the value of `error.details.error_code` in the response body.

- `sandbox_egress_restricted` (HTTP status 403)

  The request came from a Claude sandbox with restricted network access, which is not allowed to make this request. Send it from outside the sandbox, or from a sandbox with unrestricted network access.

## Example

```bash
curl https://api.anthropic.com/v1/organizations/federation_rules/$FEDERATION_RULE_ID/workspaces \
    -H 'Content-Type: application/json' \
    -H 'anthropic-version: 2026-10-21' \
    -H "Authorization: Bearer $ANTHROPIC_API_KEY" \
    -d '{
          "workspace_id": "wrkspc_01AbCdEfGhJkLmNpQrStUvWx"
        }'
```

### Response (200)

```json
{
  "created_at": "2024-10-30T23:58:27.427722Z",
  "created_by_actor_id": "created_by_actor_id",
  "federation_rule_id": "federation_rule_id",
  "type": "federation_rule_workspace",
  "workspace_id": "workspace_id",
  "workspace_name": "workspace_name"
}
```