---
title: Add RBAC Group Member
url: https://platform.claude.com/docs/en/api/organization/rbac_groups/members/add
---

# Add RBAC Group Member

**POST** `/v1/organizations/rbac_groups/{rbac_group_id}/members`

Add a User to an RBAC Group. Membership of groups provisioned by an identity provider (source type `"scim"`) cannot be modified via the API.

The RBAC Groups API is available to Claude Enterprise organizations only.

## Path parameters

- `rbac_group_id: string`

  ID of the RBAC Group.

## Headers

- `"anthropic-version": optional string`

  The version of the Claude API you want to use.

  Read more about versioning and our version history [here](https://platform.claude.com/docs/en/api/versioning?sdk=http).

## Body parameters

- `user_id: string`

  ID of the User.

## Returns

- `RBACGroupMember object`

  - `type: "rbac_group_member"`

    Object type.

    For RBAC Group Members, this is always `"rbac_group_member"`.

    default: rbac_group_member

  - `created_at: string`

    RFC 3339 timestamp of when the User was added to the RBAC Group.

    format: date-time

  - `email: string`

    Email of the User.

  - `rbac_group_id: string`

    ID of the RBAC Group.

  - `user_id: string`

    ID of the User.

## Errors

Any method can also return the general [HTTP errors](https://platform.claude.com/docs/en/api/errors?sdk=http).

Each code below is the value of `error.details.error_code` in the response body.

- `rbac_group_grants_owner_access` (HTTP status 400)

  A role attached to an RBAC Group in the request grants owner access, so this API does not add members to that group (directly or through an invite), remove its members, or delete it. Make the change in the organization's admin settings in Claude.

- `rbac_group_owner_access_unconfirmed` (HTTP status 400)

  The API could not finish checking whether an RBAC Group in the request grants owner access, so it made no change. Retrying the same request will not help. Make the change in the organization's admin settings in Claude.

- `sandbox_egress_restricted` (HTTP status 403)

  The request came from a Claude sandbox with restricted network access, which is not allowed to make this request. Send it from outside the sandbox, or from a sandbox with unrestricted network access.

## Example

```bash
curl https://api.anthropic.com/v1/organizations/rbac_groups/$RBAC_GROUP_ID/members \
    -H 'Content-Type: application/json' \
    -H 'anthropic-version: 2026-10-21' \
    -H "Authorization: Bearer $ANTHROPIC_API_KEY" \
    -d '{
          "user_id": "user_01WxYzAbCdEfGhJkMnPqRsTu"
        }'
```

### Response (200)

```json
{
  "created_at": "2024-10-30T23:58:27.427722Z",
  "email": "user@example.com",
  "rbac_group_id": "rbac_group_012rppKaSVsmTo6NqRDXQXNF",
  "type": "rbac_group_member",
  "user_id": "user_01WxYzAbCdEfGhJkMnPqRsTu"
}
```