---
title: Add Workspace To Service Account
url: https://platform.claude.com/docs/en/api/organization/service_accounts/workspaces/add
---

# Add Workspace To Service Account

**POST** `/v1/organizations/service_accounts/{service_account_id}/workspaces`

**Requires an OAuth access token with the `org:admin` scope**, from `ant auth login --scope org:admin` or a workload identity federation rule; Admin API keys are not accepted. See [Manage WIF with the Admin API](https://platform.claude.com/docs/en/manage-claude/wif-admin-api?sdk=http).

Add a service account to a workspace with the given `workspace_role`.

Mirror of `POST /workspaces/{workspace_id}/service_accounts`, addressed
from the service-account side; both create the same membership. If the
service account is already an explicit member of the workspace, its
`workspace_role` is replaced with the value supplied here. Archived
workspaces return 400. Archived service accounts cannot be added and are
rejected.

## Path parameters

- `service_account_id: string`

  ID of the service account.

## Headers

- `"anthropic-version": optional string`

  The version of the Claude API you want to use.

  Read more about versioning and our version history [here](https://platform.claude.com/docs/en/api/versioning?sdk=http).

## Body parameters

- `workspace_id: string`

  Tagged workspace ID to add the service account to.

- `workspace_role: NoBillingWorkspaceRole`

  Role to assign to the service account in this workspace.

  - `"workspace_admin"`

  - `"workspace_developer"`

  - `"workspace_restricted_developer"`

  - `"workspace_user"`

## Returns

- `ServiceAccountWorkspaceMember object`

  - `type: "service_account_workspace_member"`

    default: service_account_workspace_member

  - `created_by_actor_id: string or null`

    Tagged ID (`user_...`/`svac_...`) of the actor who created this membership.

  - `implicit: boolean or null`

    True when this is the implicit default-workspace membership every service account has when no explicit membership exists. Implicit memberships have role `workspace_user` and cannot be removed.

  - `service_account_id: string`

    Tagged service account ID (`svac_...`).

  - `workspace_id: string`

    Tagged workspace ID (`wrkspc_...`).

  - `workspace_role: WorkspaceRole`

    Role of the service account in this workspace. Service accounts cannot hold the `workspace_billing` role.

    - `"workspace_admin"`

    - `"workspace_billing"`

    - `"workspace_developer"`

    - `"workspace_restricted_developer"`

    - `"workspace_user"`

## Errors

Any method can also return the general [HTTP errors](https://platform.claude.com/docs/en/api/errors?sdk=http).

Each code below is the value of `error.details.error_code` in the response body.

- `sandbox_egress_restricted` (HTTP status 403)

  The request came from a Claude sandbox with restricted network access, which is not allowed to make this request. Send it from outside the sandbox, or from a sandbox with unrestricted network access.

## Example

```bash
curl https://api.anthropic.com/v1/organizations/service_accounts/$SERVICE_ACCOUNT_ID/workspaces \
    -H 'Content-Type: application/json' \
    -H 'anthropic-version: 2026-10-21' \
    -H "Authorization: Bearer $ANTHROPIC_API_KEY" \
    -d '{
          "workspace_id": "workspace_id",
          "workspace_role": "workspace_admin"
        }'
```

### Response (200)

```json
{
  "created_by_actor_id": "created_by_actor_id",
  "implicit": true,
  "service_account_id": "service_account_id",
  "type": "service_account_workspace_member",
  "workspace_id": "workspace_id",
  "workspace_role": "workspace_admin"
}
```