---
title: Analytics
url: https://platform.claude.com/docs/en/api/organization/analytics
---

# Analytics

## Domain types

### Analytics Artifact Activity

- `AnalyticsArtifactActivity object`

  Artifact-creation activity for one (`artifact_type`, `is_shared`) bucket
  on a given day.

  Artifacts form a small finite cube — the canonical MIME type (8 values incl.
  `other`) crossed with shared-vs-private — so the response is the full set of
  non-empty buckets, not a ranked/paginated list. Claude Code and Cowork
  artifacts report under `text/html` and are counted from 2026-08-17
  onward; earlier days contain claude.ai chat artifacts only. With
  `group_by[]=product` / `user_id` / `rbac_group_id` each row is further
  split by the flat group keys and counts are scoped to that cut.

  - `artifact_type: string`

    Canonical artifact MIME type (e.g. `text/markdown`, `application/vnd.ant.react`, `image/svg+xml`), or `other`. Claude Code and Cowork artifacts report as `text/html`.

  - `artifacts_created_count: number`

    Number of artifacts created in this bucket on the requested day

  - `distinct_user_count: number`

    Number of distinct users who created artifacts in this bucket on the requested day

  - `is_shared: boolean`

    Whether the artifacts in this bucket have ever been shared (a Claude Code / Cowork artifact is shared once anyone beyond its creator may open it: named members, the whole organization, or anyone with the link).

  - `published_artifacts_created_count: number`

    Number of those artifacts that have been published (for Claude Code / Cowork artifacts: open to anyone with the link); never exceeds `artifacts_created_count`

  - `product: optional string or null`

    Product that produced this row's activity: one of `chat`, `claude_code`, `cowork`, `office_agent`, or `chat_cowork_unified` (Chat and Cowork unified). These are the canonical Cost & Usage product names; an `office_agent` row's per-surface breakdown is in its `office_metrics`. On `/plugins` only `cowork`, `claude_code` and `chat_cowork_unified` occur (the only surfaces with plugin attribution); on `/artifacts` only `chat`, `claude_code`, `cowork` and `chat_cowork_unified` occur (the surfaces that create artifacts); `/apps/chat/projects` does not support the product dimension (a `product` entry in `group_by[]` or `filter[]` there is rejected). Present only when the request grouped by `product`.

  - `rbac_group_id: optional string or null`

    Tagged RBAC group identifier (`rbac_group_...`), matching the spend-limits API spelling. Present only when the request grouped by `rbac_group_id`.

  - `rbac_group_name: optional string or null`

    Resolved RBAC group display name, alongside `rbac_group_id` when name resolution is available. Null if the group has been deleted or its name could not be resolved; `rbac_group_id` remains the stable key.

  - `user_id: optional string or null`

    Tagged user identifier (e.g. `user_...`). Present only when the request grouped by `user_id`.

### Analytics Artifact Group By

- `AnalyticsArtifactGroupBy = "product" or "rbac_group_id" or "user_id"`

  A dimension to group artifact activity by.

  - `"product"`

  - `"rbac_group_id"`

  - `"user_id"`

### Analytics Chat Cowork Unified Chat Metrics

- `AnalyticsChatCoworkUnifiedChatMetrics object`

  Chat activity recorded while members had Chat and Cowork unified turned
  on.

  - `connectors_used_count: number`

    Same measure as `chat_metrics.connectors_used_count`, for activity recorded while members had Chat and Cowork unified turned on.

  - `distinct_artifacts_created_count: number`

    Same measure as `chat_metrics.distinct_artifacts_created_count`, for activity recorded while members had Chat and Cowork unified turned on. Exact in date-range mode: a creation belongs to exactly one day, so the per-day counts never overlap and their sum over the window is the exact count of distinct creations in it.

  - `distinct_connectors_used_count: number or null`

    Same measure as `chat_metrics.distinct_connectors_used_count`, for activity recorded while members had Chat and Cowork unified turned on. Approximate (typical error <2%) in date-range mode. Null on aggregated rows where a distinct count cannot be computed.

  - `distinct_conversation_count: number or null`

    Number of distinct chat conversations the user participated in while they had Chat and Cowork unified turned on. A chat can be left out on a day when all its messages count in `sessions.message_count`. Approximate (typical error <2%) in date-range mode. Null on aggregated rows where a distinct count cannot be computed.

  - `distinct_files_uploaded_count: number or null`

    Number of distinct files linked to the user while they had Chat and Cowork unified turned on, such as files they upload and images Claude's tools return while it works. Unlike `chat_metrics.distinct_files_uploaded_count`, it often includes files Claude delivers to them in Chat. Long text pasted into Chat usually counts as one file. Approximate (typical error <2%) in date-range mode. Null on aggregated rows where a distinct count cannot be computed.

  - `distinct_projects_created_count: number`

    Same measure as `chat_metrics.distinct_projects_created_count`, for activity recorded while members had Chat and Cowork unified turned on. Exact in date-range mode: a creation belongs to exactly one day, so the per-day counts never overlap and their sum over the window is the exact count of distinct creations in it.

  - `distinct_projects_used_count: number or null`

    Same measure as `chat_metrics.distinct_projects_used_count`, for activity recorded while members had Chat and Cowork unified turned on. Approximate (typical error <2%) in date-range mode. Null on aggregated rows where a distinct count cannot be computed.

  - `distinct_shared_artifacts_viewed_count: number or null`

    Always null: shared-artifact views are not currently measured.

  - `distinct_skills_used_count: number or null`

    Same measure as `chat_metrics.distinct_skills_used_count`, for activity recorded while members had Chat and Cowork unified turned on. Approximate (typical error <2%) in date-range mode. Null on aggregated rows where a distinct count cannot be computed.

  - `message_count: number`

    Number of chat messages sent while members had Chat and Cowork unified
    turned on. A chat can start counting as a Cowork session, for example when
    Claude runs code or edits a file in it. Later messages in that chat can then
    count in `sessions.message_count` instead of here. So don't compare this
    count directly with `chat_metrics.message_count`.

  - `shared_conversations_viewed_count: number`

    Same measure as `chat_metrics.shared_conversations_viewed_count`, for activity recorded while members had Chat and Cowork unified turned on.

  - `thinking_message_count: number`

    Number of chat messages that used extended thinking while members had
    Chat and Cowork unified turned on. It leaves out messages that count in
    `sessions.message_count`, and `sessions` has no thinking count.

### Analytics Chat Cowork Unified Metrics

- `AnalyticsChatCoworkUnifiedMetrics object`

  Activity in Chat and Cowork unified for one user on one day: `chat` holds
  chat activity and `sessions` holds Cowork session activity.

  - `chat: AnalyticsChatCoworkUnifiedChatMetrics`

    Chat activity recorded while members had Chat and Cowork unified turned
    on.

    - `connectors_used_count: number`

      Same measure as `chat_metrics.connectors_used_count`, for activity recorded while members had Chat and Cowork unified turned on.

    - `distinct_artifacts_created_count: number`

      Same measure as `chat_metrics.distinct_artifacts_created_count`, for activity recorded while members had Chat and Cowork unified turned on. Exact in date-range mode: a creation belongs to exactly one day, so the per-day counts never overlap and their sum over the window is the exact count of distinct creations in it.

    - `distinct_connectors_used_count: number or null`

      Same measure as `chat_metrics.distinct_connectors_used_count`, for activity recorded while members had Chat and Cowork unified turned on. Approximate (typical error <2%) in date-range mode. Null on aggregated rows where a distinct count cannot be computed.

    - `distinct_conversation_count: number or null`

      Number of distinct chat conversations the user participated in while they had Chat and Cowork unified turned on. A chat can be left out on a day when all its messages count in `sessions.message_count`. Approximate (typical error <2%) in date-range mode. Null on aggregated rows where a distinct count cannot be computed.

    - `distinct_files_uploaded_count: number or null`

      Number of distinct files linked to the user while they had Chat and Cowork unified turned on, such as files they upload and images Claude's tools return while it works. Unlike `chat_metrics.distinct_files_uploaded_count`, it often includes files Claude delivers to them in Chat. Long text pasted into Chat usually counts as one file. Approximate (typical error <2%) in date-range mode. Null on aggregated rows where a distinct count cannot be computed.

    - `distinct_projects_created_count: number`

      Same measure as `chat_metrics.distinct_projects_created_count`, for activity recorded while members had Chat and Cowork unified turned on. Exact in date-range mode: a creation belongs to exactly one day, so the per-day counts never overlap and their sum over the window is the exact count of distinct creations in it.

    - `distinct_projects_used_count: number or null`

      Same measure as `chat_metrics.distinct_projects_used_count`, for activity recorded while members had Chat and Cowork unified turned on. Approximate (typical error <2%) in date-range mode. Null on aggregated rows where a distinct count cannot be computed.

    - `distinct_shared_artifacts_viewed_count: number or null`

      Always null: shared-artifact views are not currently measured.

    - `distinct_skills_used_count: number or null`

      Same measure as `chat_metrics.distinct_skills_used_count`, for activity recorded while members had Chat and Cowork unified turned on. Approximate (typical error <2%) in date-range mode. Null on aggregated rows where a distinct count cannot be computed.

    - `message_count: number`

      Number of chat messages sent while members had Chat and Cowork unified
      turned on. A chat can start counting as a Cowork session, for example when
      Claude runs code or edits a file in it. Later messages in that chat can then
      count in `sessions.message_count` instead of here. So don't compare this
      count directly with `chat_metrics.message_count`.

    - `shared_conversations_viewed_count: number`

      Same measure as `chat_metrics.shared_conversations_viewed_count`, for activity recorded while members had Chat and Cowork unified turned on.

    - `thinking_message_count: number`

      Number of chat messages that used extended thinking while members had
      Chat and Cowork unified turned on. It leaves out messages that count in
      `sessions.message_count`, and `sessions` has no thinking count.

  - `sessions: AnalyticsChatCoworkUnifiedSessionsMetrics`

    Cowork session activity recorded while members had Chat and Cowork
    unified turned on.

    - `action_count: number`

      Same measure as `cowork_metrics.action_count`, for activity recorded while members had Chat and Cowork unified turned on.

    - `artifacts_created_count: number`

      Same measure as `cowork_metrics.artifacts_created_count`, for activity recorded while members had Chat and Cowork unified turned on. Exact in date-range mode: a creation belongs to exactly one day, so the per-day counts never overlap and their sum over the window is the exact count of distinct creations in it.

    - `connectors_used_count: number`

      Same measure as `cowork_metrics.connectors_used_count`, for activity recorded while members had Chat and Cowork unified turned on.

    - `dispatch_turn_count: number`

      Same measure as `cowork_metrics.dispatch_turn_count`, for activity recorded while members had Chat and Cowork unified turned on.

    - `distinct_connectors_used_count: number or null`

      Same measure as `cowork_metrics.distinct_connectors_used_count`, for activity recorded while members had Chat and Cowork unified turned on. Approximate (typical error <2%) in date-range mode. Null on aggregated rows where a distinct count cannot be computed.

    - `distinct_plugins_used_count: number or null`

      Same measure as `cowork_metrics.distinct_plugins_used_count`, for activity recorded while members had Chat and Cowork unified turned on. Approximate (typical error <2%) in date-range mode. Null on aggregated rows where a distinct count cannot be computed.

    - `distinct_session_count: number or null`

      Same measure as `cowork_metrics.distinct_session_count`, for activity recorded while members had Chat and Cowork unified turned on. Approximate (typical error <2%) in date-range mode. Null on aggregated rows where a distinct count cannot be computed.

    - `distinct_skills_used_count: number or null`

      Same measure as `cowork_metrics.distinct_skills_used_count`, for activity recorded while members had Chat and Cowork unified turned on. Approximate (typical error <2%) in date-range mode. Null on aggregated rows where a distinct count cannot be computed.

    - `edit_tool_count: number or null`

      Same measure as `cowork_metrics.edit_tool_count`, for activity recorded while members had Chat and Cowork unified turned on.

    - `file_edit_count: number or null`

      Same measure as `cowork_metrics.file_edit_count`, for activity recorded while members had Chat and Cowork unified turned on.

    - `message_count: number`

      Same measure as `cowork_metrics.message_count`, for activity recorded while members had Chat and Cowork unified turned on.

    - `multi_edit_tool_count: number or null`

      Same measure as `cowork_metrics.multi_edit_tool_count`, for activity recorded while members had Chat and Cowork unified turned on. Claude no longer has a multi-edit tool, so expect 0 when not null; each edit is now a separate Edit tool call, counted in `edit_tool_count` and `file_edit_count`.

    - `notebook_edit_tool_count: number or null`

      Same measure as `cowork_metrics.notebook_edit_tool_count`, for activity recorded while members had Chat and Cowork unified turned on.

    - `plugins_used_count: number or null`

      Same measure as `cowork_metrics.plugins_used_count`, for activity recorded while members had Chat and Cowork unified turned on.

    - `sessions_with_file_edits_count: number or null`

      Same measure as `cowork_metrics.sessions_with_file_edits_count`, for activity recorded while members had Chat and Cowork unified turned on. Approximate (typical error <2%) in date-range mode. Null on aggregated rows where a distinct count cannot be computed.

    - `skills_used_count: number`

      Same measure as `cowork_metrics.skills_used_count`, for activity recorded while members had Chat and Cowork unified turned on.

    - `write_tool_count: number or null`

      Same measure as `cowork_metrics.write_tool_count`, for activity recorded while members had Chat and Cowork unified turned on.

### Analytics Chat Cowork Unified Sessions Metrics

- `AnalyticsChatCoworkUnifiedSessionsMetrics object`

  Cowork session activity recorded while members had Chat and Cowork
  unified turned on.

  - `action_count: number`

    Same measure as `cowork_metrics.action_count`, for activity recorded while members had Chat and Cowork unified turned on.

  - `artifacts_created_count: number`

    Same measure as `cowork_metrics.artifacts_created_count`, for activity recorded while members had Chat and Cowork unified turned on. Exact in date-range mode: a creation belongs to exactly one day, so the per-day counts never overlap and their sum over the window is the exact count of distinct creations in it.

  - `connectors_used_count: number`

    Same measure as `cowork_metrics.connectors_used_count`, for activity recorded while members had Chat and Cowork unified turned on.

  - `dispatch_turn_count: number`

    Same measure as `cowork_metrics.dispatch_turn_count`, for activity recorded while members had Chat and Cowork unified turned on.

  - `distinct_connectors_used_count: number or null`

    Same measure as `cowork_metrics.distinct_connectors_used_count`, for activity recorded while members had Chat and Cowork unified turned on. Approximate (typical error <2%) in date-range mode. Null on aggregated rows where a distinct count cannot be computed.

  - `distinct_plugins_used_count: number or null`

    Same measure as `cowork_metrics.distinct_plugins_used_count`, for activity recorded while members had Chat and Cowork unified turned on. Approximate (typical error <2%) in date-range mode. Null on aggregated rows where a distinct count cannot be computed.

  - `distinct_session_count: number or null`

    Same measure as `cowork_metrics.distinct_session_count`, for activity recorded while members had Chat and Cowork unified turned on. Approximate (typical error <2%) in date-range mode. Null on aggregated rows where a distinct count cannot be computed.

  - `distinct_skills_used_count: number or null`

    Same measure as `cowork_metrics.distinct_skills_used_count`, for activity recorded while members had Chat and Cowork unified turned on. Approximate (typical error <2%) in date-range mode. Null on aggregated rows where a distinct count cannot be computed.

  - `edit_tool_count: number or null`

    Same measure as `cowork_metrics.edit_tool_count`, for activity recorded while members had Chat and Cowork unified turned on.

  - `file_edit_count: number or null`

    Same measure as `cowork_metrics.file_edit_count`, for activity recorded while members had Chat and Cowork unified turned on.

  - `message_count: number`

    Same measure as `cowork_metrics.message_count`, for activity recorded while members had Chat and Cowork unified turned on.

  - `multi_edit_tool_count: number or null`

    Same measure as `cowork_metrics.multi_edit_tool_count`, for activity recorded while members had Chat and Cowork unified turned on. Claude no longer has a multi-edit tool, so expect 0 when not null; each edit is now a separate Edit tool call, counted in `edit_tool_count` and `file_edit_count`.

  - `notebook_edit_tool_count: number or null`

    Same measure as `cowork_metrics.notebook_edit_tool_count`, for activity recorded while members had Chat and Cowork unified turned on.

  - `plugins_used_count: number or null`

    Same measure as `cowork_metrics.plugins_used_count`, for activity recorded while members had Chat and Cowork unified turned on.

  - `sessions_with_file_edits_count: number or null`

    Same measure as `cowork_metrics.sessions_with_file_edits_count`, for activity recorded while members had Chat and Cowork unified turned on. Approximate (typical error <2%) in date-range mode. Null on aggregated rows where a distinct count cannot be computed.

  - `skills_used_count: number`

    Same measure as `cowork_metrics.skills_used_count`, for activity recorded while members had Chat and Cowork unified turned on.

  - `write_tool_count: number or null`

    Same measure as `cowork_metrics.write_tool_count`, for activity recorded while members had Chat and Cowork unified turned on.

### Analytics Chat Metrics

- `AnalyticsChatMetrics object`

  Claude.ai activity metrics for a single user on a given day.

  - `connectors_used_count: number`

    Number of MCP connector invocations.

  - `distinct_artifacts_created_count: number`

    Number of distinct artifacts created. Exact in date-range mode: a creation belongs to exactly one day, so the per-day counts never overlap and their sum over the window is the exact count of distinct creations in it.

  - `distinct_connectors_used_count: number or null`

    Distinct claude.ai connectors this user used. Excludes calls whose connector could not be identified and all calls from organizations with zero data retention. Approximate (typical error <2%) in date-range mode. Null on aggregated rows where a distinct count cannot be computed.

  - `distinct_conversation_count: number or null`

    Number of distinct conversations the user participated in. Approximate (typical error <2%) in date-range mode. Null on aggregated rows where a distinct count cannot be computed.

  - `distinct_files_uploaded_count: number or null`

    Number of distinct files linked to the user. This includes files they upload and images Claude's tools return while it works, but usually not files Claude delivers to them in Chat. An image or PDF uploaded to a chat while code execution and file creation is on often counts as two files. Long text pasted into Chat usually counts as one file. Approximate (typical error <2%) in date-range mode. Null on aggregated rows where a distinct count cannot be computed.

  - `distinct_projects_created_count: number`

    Number of distinct projects created. Exact in date-range mode: a creation belongs to exactly one day, so the per-day counts never overlap and their sum over the window is the exact count of distinct creations in it.

  - `distinct_projects_used_count: number or null`

    Number of distinct projects used. Approximate (typical error <2%) in date-range mode. Null on aggregated rows where a distinct count cannot be computed.

  - `distinct_shared_artifacts_viewed_count: number or null`

    Number of distinct shared artifacts the user viewed. Approximate (typical error <2%) in date-range mode. Null on aggregated rows where a distinct count cannot be computed.

  - `distinct_skills_used_count: number or null`

    Number of distinct skills used. Approximate (typical error <2%) in date-range mode. Null on aggregated rows where a distinct count cannot be computed.

  - `message_count: number`

    Number of messages sent

  - `shared_conversations_viewed_count: number`

    Number of times the user opened a shared conversation in a project

  - `thinking_message_count: number`

    Number of messages that used extended thinking

### Analytics Claude Code Metrics

- `AnalyticsClaudeCodeMetrics object`

  Claude Code activity metrics for a single user on a given day.

  - `core_metrics: AnalyticsCoreCodeMetrics`

    Core Claude Code activity metrics for a single user on a given day.

    - `artifacts_created_count: number`

      Number of artifacts created in Claude Code sessions: an artifact counts once, on the day a session first saves it. Counted from 2026-08-17; 0 on earlier days. Exact in date-range mode: a creation belongs to exactly one day, so the per-day counts never overlap and their sum over the window is the exact count of distinct creations in it.

    - `commit_count: number`

      Number of commits made via Claude Code

    - `distinct_session_count: number or null`

      Number of distinct Claude Code sessions. On aggregated rows and in date-range mode: summed per-day distinct counts. A session essentially never spans a UTC day, so the sum is in practice the true distinct count.

    - `lines_of_code: AnalyticsLinesOfCode`

      Lines of code added and removed via Claude Code.

      - `added_count: number`

        Lines of code added

      - `removed_count: number`

        Lines of code removed

    - `pull_request_count: number`

      Number of pull requests created via Claude Code

  - `tool_actions: AnalyticsToolActions`

    Per-tool accepted/rejected counts for Claude Code file modification tools.

    - `edit_tool: AnalyticsToolActionCounts`

      Accepted/rejected counts for a single Claude Code tool type.

      - `accepted_count: number`

        Number of tool proposals accepted

      - `rejected_count: number`

        Number of tool proposals rejected

    - `multi_edit_tool: AnalyticsToolActionCounts`

      Accepted/rejected counts for a single Claude Code tool type.

    - `notebook_edit_tool: AnalyticsToolActionCounts`

      Accepted/rejected counts for a single Claude Code tool type.

    - `write_tool: AnalyticsToolActionCounts`

      Accepted/rejected counts for a single Claude Code tool type.

### Analytics Claude Tag Metrics

- `AnalyticsClaudeTagMetrics object`

  Claude Tag activity metrics for a single linked user on a given day.

  - `active_day_count: number or null`

    1 on a day the user was active in Claude Tag in Slack, otherwise 0. Summed over the window in date-range mode, so it is the number of active days; on grouped rows, the total of each member's active days. Null when Claude Tag data cannot be read for the request. Otherwise, 0 on a row filtered by project, and null on any other row when no covered day was measured.

  - `active_message_count: number or null`

    Number of the user's Slack messages that made them active: @-mentions, direct messages, group direct message asks, and thread posts Claude answered. Other messages are not counted. Null when Claude Tag data cannot be read for the request. Otherwise, 0 on a row filtered by project, and null on any other row when no covered day was measured.

### Analytics Connector Activity

- `AnalyticsConnectorActivity object`

  Per-connector activity data for a given day.

  - `chat_metrics: AnalyticsConnectorChatMetrics`

    Claude.ai activity metrics for a single connector on a given day.

    - `distinct_conversation_connector_used_count: number or null`

      Number of distinct conversations in which the connector was used. Approximate (typical error <2%) in date-range mode. Null on aggregated rows where a distinct count cannot be computed.

  - `claude_code_metrics: AnalyticsConnectorClaudeCodeMetrics`

    Claude Code activity metrics for a single connector on a given day.

    - `distinct_session_connector_used_count: number or null`

      Number of distinct Claude Code sessions in which the connector was used. Approximate (typical error <2%) in date-range mode. Null on aggregated rows where a distinct count cannot be computed.

  - `connector_display_name: string or null`

    Human-readable display name for rows whose `connector_name` is an opaque connector id rather than a readable name, resolved at request time from the organization's connectors (including connectors that have since been removed). `connector_name` remains the row's stable key for sorting and pagination, and `filter[]=connector_name:{value}` also matches these rows by display name. Display names are not unique, and the same connector's claude.ai usage can appear under a separate row with a readable `connector_name`. Null when `connector_name` is already a readable name, when the id cannot be resolved to one of the organization's connectors, or when display-name resolution is not enabled for this organization.

  - `connector_name: string`

    Name of the connector. Some rows carry an opaque connector id here instead of a readable name; `connector_display_name` holds the resolved name for those rows.

  - `cowork_metrics: AnalyticsConnectorCoworkMetrics`

    Cowork activity metrics for a single connector on a given day.

    - `distinct_session_connector_used_count: number or null`

      Number of distinct Cowork sessions in which the connector was used. Approximate (typical error <2%) in date-range mode. Null on aggregated rows where a distinct count cannot be computed.

  - `distinct_user_count: number`

    Number of distinct users who used the connector on the requested day, or, in date-range mode, over the requested window — recomputed as an exact distinct count over the window, never a sum of per-day values.

  - `individual_auth_distinct_user_count: number or null`

    Number of distinct users whose use of this connector on the requested day ran on their own individual credential, connected through their own consent flow. Companion bucket to `managed_auth_distinct_user_count`, which carries the measurement, attribution, and null rules. Users whose requests used no stored credential count in neither bucket.

  - `managed_auth_distinct_user_count: number or null`

    Number of distinct users whose use of this connector on the requested day ran on Enterprise Managed Auth (an organization-managed credential provisioned through the organization's identity provider), read from the token record each request used. Null, never 0, when managed-auth reporting is not enabled for the organization, the value cannot be attributed to the row, no credentialed requests and no managed-token mint events (a managed credential being provisioned for a user's use of the connector) were observed that day, or the day predates 2026-07-01, the first day the backing data exists (forward-only data, no backfill). When credentialed requests or mint events were observed and attributed, both managed-auth fields populate, reporting 0 for a bucket with no users; the two counts are independent, not a partition — a user whose requests that day used both kinds of credential counts in both. Mint events carry user but not surface attribution, so they count as observed auth activity on `user_id` and `rbac_group_id` cuts — attributed to the user the credential was provisioned for — but never on a cut that references `product` (group or filter). Date-range rollup mode (`starting_date`/`ending_date`) computes both fields exactly over the window — distinct users with at least one qualifying day — when the whole window starts on or after 2026-07-01, with the null-versus-0 and mint-event rules applying with the window in place of the day; a range starting earlier reports every managed-auth field as null, never a partial-window value.

  - `office_metrics: AnalyticsConnectorOfficeMetrics`

    Office Agent activity metrics for a single connector on a given day, broken out by Office product.

    - `excel: AnalyticsConnectorOfficeProductMetrics`

      Office Agent activity metrics for a single connector on a given day within one Office product.

      - `distinct_session_connector_used_count: number or null`

        Number of distinct Office Agent sessions in which the connector was used. Approximate (typical error <2%) in date-range mode. Null on aggregated rows where a distinct count cannot be computed.

    - `outlook: AnalyticsConnectorOfficeProductMetrics`

      Office Agent activity metrics for a single connector on a given day within one Office product.

    - `powerpoint: AnalyticsConnectorOfficeProductMetrics`

      Office Agent activity metrics for a single connector on a given day within one Office product.

    - `word: AnalyticsConnectorOfficeProductMetrics`

      Office Agent activity metrics for a single connector on a given day within one Office product.

  - `read_call_count: number or null`

    Number of connector tool calls on the requested day whose trusted read-only annotation marked them read-only. Call count, not distinct users. Every call recorded on a classified surface lands in exactly one of `read_call_count`, `write_call_count`, or `unclassified_call_count`, so the three sum to the day's classified calls. Classification is forward-only per surface: claude.ai from 2026-06-01, Claude Code from 2026-05-30, Claude in Office from 2026-05-29, Cowork from 2026-06-02 (Cowork clients predating annotation forwarding land in `unclassified_call_count`). Null, never 0, when the value cannot be stated: the read/write split is not enabled for this organization, or the day predates 2026-05-29. For a date-range total, sum the per-day values, but treat a window that extends before 2026-05-29 as null rather than summing only its covered days — date-range rollup mode (`starting_date`/`ending_date`) applies both rules server-side.

  - `unclassified_call_count: number or null`

    Number of connector tool calls on the requested day with no trusted read-only annotation — the annotation is optional in the MCP spec and is discarded when connector access controls are active, so unclassified calls are common. This field shows how much of the day's classified activity the read/write split actually covers. Call count, not distinct users. One of the three call-classification buckets; see `read_call_count` for the per-surface data-start dates, null conditions, and date-range guidance.

  - `write_call_count: number or null`

    Number of connector tool calls on the requested day whose trusted read-only annotation marked them not read-only. Call count, not distinct users. One of the three call-classification buckets; see `read_call_count` for the per-surface data-start dates, null conditions, and date-range guidance.

  - `chat_cowork_unified_metrics: optional AnalyticsConnectorChatCoworkUnifiedMetrics or null`

    Connector use recorded while members had Chat and Cowork unified (Cowork's features inside claude.ai chat) turned on, split into chat conversations and Cowork sessions. A count is null in date-range mode where it cannot be computed. Omitted from the response where Chat and Cowork unified is not available.

    - `chat: AnalyticsConnectorChatCoworkUnifiedChatMetrics`

      A connector's use in chat conversations recorded while members had
      Chat and Cowork unified turned on.

      - `distinct_conversation_connector_used_count: number or null`

        Same measure as `chat_metrics.distinct_conversation_connector_used_count`, for activity recorded while members had Chat and Cowork unified turned on. Approximate (typical error <2%) in date-range mode. Null on aggregated rows where a distinct count cannot be computed.

    - `sessions: AnalyticsConnectorChatCoworkUnifiedSessionsMetrics`

      A connector's use in Cowork sessions recorded while members had
      Chat and Cowork unified turned on.

      - `distinct_session_connector_used_count: number or null`

        Same measure as `cowork_metrics.distinct_session_connector_used_count`, for activity recorded while members had Chat and Cowork unified turned on. Approximate (typical error <2%) in date-range mode. Null on aggregated rows where a distinct count cannot be computed.

  - `product: optional string or null`

    Product that produced this row's activity: one of `chat`, `claude_code`, `cowork`, `office_agent`, or `chat_cowork_unified` (Chat and Cowork unified). These are the canonical Cost & Usage product names; an `office_agent` row's per-surface breakdown is in its `office_metrics`. On `/plugins` only `cowork`, `claude_code` and `chat_cowork_unified` occur (the only surfaces with plugin attribution); on `/artifacts` only `chat`, `claude_code`, `cowork` and `chat_cowork_unified` occur (the surfaces that create artifacts); `/apps/chat/projects` does not support the product dimension (a `product` entry in `group_by[]` or `filter[]` there is rejected). Present only when the request grouped by `product`.

  - `rbac_group_id: optional string or null`

    Tagged RBAC group identifier (`rbac_group_...`), matching the spend-limits API spelling. Present only when the request grouped by `rbac_group_id`.

  - `rbac_group_name: optional string or null`

    Resolved RBAC group display name, alongside `rbac_group_id` when name resolution is available. Null if the group has been deleted or its name could not be resolved; `rbac_group_id` remains the stable key.

  - `user_id: optional string or null`

    Tagged user identifier (e.g. `user_...`). Present only when the request grouped by `user_id`.

### Analytics Connector Chat Cowork Unified Chat Metrics

- `AnalyticsConnectorChatCoworkUnifiedChatMetrics object`

  A connector's use in chat conversations recorded while members had
  Chat and Cowork unified turned on.

  - `distinct_conversation_connector_used_count: number or null`

    Same measure as `chat_metrics.distinct_conversation_connector_used_count`, for activity recorded while members had Chat and Cowork unified turned on. Approximate (typical error <2%) in date-range mode. Null on aggregated rows where a distinct count cannot be computed.

### Analytics Connector Chat Cowork Unified Metrics

- `AnalyticsConnectorChatCoworkUnifiedMetrics object`

  A connector's use in Chat and Cowork unified on one day: `chat` holds its
  use in chat conversations and `sessions` its use in Cowork sessions.

  - `chat: AnalyticsConnectorChatCoworkUnifiedChatMetrics`

    A connector's use in chat conversations recorded while members had
    Chat and Cowork unified turned on.

    - `distinct_conversation_connector_used_count: number or null`

      Same measure as `chat_metrics.distinct_conversation_connector_used_count`, for activity recorded while members had Chat and Cowork unified turned on. Approximate (typical error <2%) in date-range mode. Null on aggregated rows where a distinct count cannot be computed.

  - `sessions: AnalyticsConnectorChatCoworkUnifiedSessionsMetrics`

    A connector's use in Cowork sessions recorded while members had
    Chat and Cowork unified turned on.

    - `distinct_session_connector_used_count: number or null`

      Same measure as `cowork_metrics.distinct_session_connector_used_count`, for activity recorded while members had Chat and Cowork unified turned on. Approximate (typical error <2%) in date-range mode. Null on aggregated rows where a distinct count cannot be computed.

### Analytics Connector Chat Cowork Unified Sessions Metrics

- `AnalyticsConnectorChatCoworkUnifiedSessionsMetrics object`

  A connector's use in Cowork sessions recorded while members had
  Chat and Cowork unified turned on.

  - `distinct_session_connector_used_count: number or null`

    Same measure as `cowork_metrics.distinct_session_connector_used_count`, for activity recorded while members had Chat and Cowork unified turned on. Approximate (typical error <2%) in date-range mode. Null on aggregated rows where a distinct count cannot be computed.

### Analytics Connector Chat Metrics

- `AnalyticsConnectorChatMetrics object`

  Claude.ai activity metrics for a single connector on a given day.

  - `distinct_conversation_connector_used_count: number or null`

    Number of distinct conversations in which the connector was used. Approximate (typical error <2%) in date-range mode. Null on aggregated rows where a distinct count cannot be computed.

### Analytics Connector Claude Code Metrics

- `AnalyticsConnectorClaudeCodeMetrics object`

  Claude Code activity metrics for a single connector on a given day.

  - `distinct_session_connector_used_count: number or null`

    Number of distinct Claude Code sessions in which the connector was used. Approximate (typical error <2%) in date-range mode. Null on aggregated rows where a distinct count cannot be computed.

### Analytics Connector Cowork Metrics

- `AnalyticsConnectorCoworkMetrics object`

  Cowork activity metrics for a single connector on a given day.

  - `distinct_session_connector_used_count: number or null`

    Number of distinct Cowork sessions in which the connector was used. Approximate (typical error <2%) in date-range mode. Null on aggregated rows where a distinct count cannot be computed.

### Analytics Connector Group By

- `AnalyticsConnectorGroupBy = "product" or "rbac_group_id" or "user_id"`

  A dimension to group connector activity by.

  - `"product"`

  - `"rbac_group_id"`

  - `"user_id"`

### Analytics Connector Office Metrics

- `AnalyticsConnectorOfficeMetrics object`

  Office Agent activity metrics for a single connector on a given day, broken out by Office product.

  - `excel: AnalyticsConnectorOfficeProductMetrics`

    Office Agent activity metrics for a single connector on a given day within one Office product.

    - `distinct_session_connector_used_count: number or null`

      Number of distinct Office Agent sessions in which the connector was used. Approximate (typical error <2%) in date-range mode. Null on aggregated rows where a distinct count cannot be computed.

  - `outlook: AnalyticsConnectorOfficeProductMetrics`

    Office Agent activity metrics for a single connector on a given day within one Office product.

  - `powerpoint: AnalyticsConnectorOfficeProductMetrics`

    Office Agent activity metrics for a single connector on a given day within one Office product.

  - `word: AnalyticsConnectorOfficeProductMetrics`

    Office Agent activity metrics for a single connector on a given day within one Office product.

### Analytics Connector Office Product Metrics

- `AnalyticsConnectorOfficeProductMetrics object`

  Office Agent activity metrics for a single connector on a given day within one Office product.

  - `distinct_session_connector_used_count: number or null`

    Number of distinct Office Agent sessions in which the connector was used. Approximate (typical error <2%) in date-range mode. Null on aggregated rows where a distinct count cannot be computed.

### Analytics Core Code Metrics

- `AnalyticsCoreCodeMetrics object`

  Core Claude Code activity metrics for a single user on a given day.

  - `artifacts_created_count: number`

    Number of artifacts created in Claude Code sessions: an artifact counts once, on the day a session first saves it. Counted from 2026-08-17; 0 on earlier days. Exact in date-range mode: a creation belongs to exactly one day, so the per-day counts never overlap and their sum over the window is the exact count of distinct creations in it.

  - `commit_count: number`

    Number of commits made via Claude Code

  - `distinct_session_count: number or null`

    Number of distinct Claude Code sessions. On aggregated rows and in date-range mode: summed per-day distinct counts. A session essentially never spans a UTC day, so the sum is in practice the true distinct count.

  - `lines_of_code: AnalyticsLinesOfCode`

    Lines of code added and removed via Claude Code.

    - `added_count: number`

      Lines of code added

    - `removed_count: number`

      Lines of code removed

  - `pull_request_count: number`

    Number of pull requests created via Claude Code

### Analytics Cowork Metrics

- `AnalyticsCoworkMetrics object`

  Cowork activity metrics for a single user on a given day.

  - `action_count: number`

    Number of tool actions completed in Cowork sessions

  - `artifacts_created_count: number`

    Number of artifacts created in Cowork sessions: an artifact counts once, on the day a session first saves it. Counted from 2026-08-17; 0 on earlier days. Exact in date-range mode: a creation belongs to exactly one day, so the per-day counts never overlap and their sum over the window is the exact count of distinct creations in it.

  - `connectors_used_count: number`

    Total number of connector invocations in Cowork sessions

  - `dispatch_turn_count: number`

    Number of Dispatch (background agent) turns completed

  - `distinct_connectors_used_count: number or null`

    Number of distinct connectors used in Cowork sessions. Approximate (typical error <2%) in date-range mode. Null on aggregated rows where a distinct count cannot be computed.

  - `distinct_plugins_used_count: number or null`

    Number of distinct plugins used in Cowork sessions. Null while Cowork plugin-use metrics are not enabled for this organization. Approximate (typical error <2%) in date-range mode. Null on aggregated rows where a distinct count cannot be computed.

  - `distinct_session_count: number or null`

    Number of distinct Cowork sessions. Approximate (typical error <2%) in date-range mode. Null on aggregated rows where a distinct count cannot be computed.

  - `distinct_skills_used_count: number or null`

    Number of distinct skills used in Cowork sessions. Approximate (typical error <2%) in date-range mode. Null on aggregated rows where a distinct count cannot be computed.

  - `edit_tool_count: number or null`

    Number of successful Edit tool calls in Cowork sessions. Null while the file-edit metrics are not enabled for this organization.

  - `file_edit_count: number or null`

    Number of successful file-edit tool calls (Edit, MultiEdit, Write, NotebookEdit) in Cowork sessions. Null, never 0, while the file-edit metrics are not enabled for this organization.

  - `message_count: number`

    Number of messages sent in Cowork sessions

  - `multi_edit_tool_count: number or null`

    Number of successful MultiEdit tool calls in Cowork sessions. Null while the file-edit metrics are not enabled for this organization.

  - `notebook_edit_tool_count: number or null`

    Number of successful NotebookEdit tool calls in Cowork sessions. Null while the file-edit metrics are not enabled for this organization.

  - `plugins_used_count: number or null`

    Total number of plugin invocations in Cowork sessions. Null while Cowork plugin-use metrics are not enabled for this organization.

  - `sessions_with_file_edits_count: number or null`

    Number of distinct Cowork sessions with at least one successful file-edit tool call. Null while the file-edit metrics are not enabled for this organization. Approximate (typical error <2%) in date-range mode. Null on aggregated rows where a distinct count cannot be computed.

  - `skills_used_count: number`

    Total number of skill invocations in Cowork sessions

  - `write_tool_count: number or null`

    Number of successful Write tool calls in Cowork sessions. Null while the file-edit metrics are not enabled for this organization.

### Analytics Design Metrics

- `AnalyticsDesignMetrics object`

  Claude Design activity metrics for a single user on a given day.

  - `distinct_projects_created_count: number`

    Number of distinct Claude Design projects created. Exact in date-range mode: a creation belongs to exactly one day, so the per-day counts never overlap and their sum over the window is the exact count of distinct creations in it.

  - `distinct_projects_used_count: number or null`

    Number of distinct Claude Design projects the user worked in. Approximate (typical error <2%) in date-range mode. Null on aggregated rows where a distinct count cannot be computed.

  - `distinct_session_count: number or null`

    Number of distinct Claude Design sessions. Approximate (typical error <2%) in date-range mode. Null on aggregated rows where a distinct count cannot be computed.

  - `message_count: number`

    Number of messages sent in Claude Design sessions

### Analytics Lines Of Code

- `AnalyticsLinesOfCode object`

  Lines of code added and removed via Claude Code.

  - `added_count: number`

    Lines of code added

  - `removed_count: number`

    Lines of code removed

### Analytics Office Metrics

- `AnalyticsOfficeMetrics object`

  Office Agent activity metrics for a single user on a given day, broken out by Office product.

  - `excel: AnalyticsOfficeProductMetrics`

    Office Agent activity metrics for a single user on a given day within one Office product.

    - `connectors_used_count: number`

      Number of MCP connector invocations

    - `distinct_connectors_used_count: number or null`

      Number of distinct MCP connectors used. Approximate (typical error <2%) in date-range mode. Null on aggregated rows where a distinct count cannot be computed.

    - `distinct_session_count: number or null`

      Number of distinct Office Agent sessions. Approximate (typical error <2%) in date-range mode. Null on aggregated rows where a distinct count cannot be computed.

    - `distinct_skills_used_count: number or null`

      Number of distinct skills used. Approximate (typical error <2%) in date-range mode. Null on aggregated rows where a distinct count cannot be computed.

    - `message_count: number`

      Number of messages sent

    - `skills_used_count: number`

      Number of skill invocations

  - `outlook: AnalyticsOfficeProductMetrics`

    Office Agent activity metrics for a single user on a given day within one Office product.

  - `powerpoint: AnalyticsOfficeProductMetrics`

    Office Agent activity metrics for a single user on a given day within one Office product.

  - `word: AnalyticsOfficeProductMetrics`

    Office Agent activity metrics for a single user on a given day within one Office product.

### Analytics Office Product Metrics

- `AnalyticsOfficeProductMetrics object`

  Office Agent activity metrics for a single user on a given day within one Office product.

  - `connectors_used_count: number`

    Number of MCP connector invocations

  - `distinct_connectors_used_count: number or null`

    Number of distinct MCP connectors used. Approximate (typical error <2%) in date-range mode. Null on aggregated rows where a distinct count cannot be computed.

  - `distinct_session_count: number or null`

    Number of distinct Office Agent sessions. Approximate (typical error <2%) in date-range mode. Null on aggregated rows where a distinct count cannot be computed.

  - `distinct_skills_used_count: number or null`

    Number of distinct skills used. Approximate (typical error <2%) in date-range mode. Null on aggregated rows where a distinct count cannot be computed.

  - `message_count: number`

    Number of messages sent

  - `skills_used_count: number`

    Number of skill invocations

### Analytics Order

- `AnalyticsOrder = "asc" or "desc"`

  Sort direction: `asc` or `desc`. Defaults to `asc` for the endpoint's sort column and to `desc` when `order_by` names a metric (a top-N ranking). Applies to `order_by`, or to the endpoint's default sort field when `order_by` is omitted.

  - `"asc"`

  - `"desc"`

### Analytics Plugin Activity

- `AnalyticsPluginActivity object`

  Per-plugin install + invocation activity for a given day.

  With `group_by[]=user_id` / `rbac_group_id` / `product` (`cowork`,
  `claude_code` and `chat_cowork_unified` only on this endpoint) each row is
  one (plugin, user), (plugin, group), or (plugin, product) cut: the flat
  `user_id` / `rbac_group_id` / `product` keys carry the cut and the counts
  are scoped to it.

  - `claude_code_metrics: AnalyticsPluginClaudeCodeMetrics`

    Claude Code activity metrics for a single plugin on a given day.

    - `distinct_session_plugin_used_count: number or null`

      Number of distinct Claude Code sessions in which the plugin was invoked. Null on aggregated rows where a distinct count cannot be computed.

  - `cowork_metrics: AnalyticsPluginCoworkMetrics`

    Cowork activity metrics for a single plugin on a given day.

    - `distinct_session_plugin_used_count: number or null`

      Number of distinct Cowork sessions in which the plugin was invoked. Null on aggregated rows where a distinct count cannot be computed.

  - `distinct_user_count: number`

    Number of distinct users with recorded install or invocation activity for the plugin on the requested day (install-only users count), or, in date-range mode, over the requested window — recomputed as an exact distinct count over the window, never a sum of per-day values.

  - `install_count: number or null`

    Number of distinct users who installed the plugin on the requested day, or, in date-range mode, over the requested window — recomputed as an exact distinct count over the window, never a sum of per-day values.

  - `invocation_count: number`

    Number of plugin invocations on the requested day

  - `organization_plugin_id: string or null`

    ID of the organization's own plugin that matches this row, or null if there's no match or the ID is unknown. The Plugins API uses the same ID. Usage reported for this ID may include other plugins with the same name. A future API version will move this ID to `plugin_id`.

  - `plugin_id: string or null`

    Same as `qualified_plugin_name`. A future API version will return the plugin's ID here instead.

  - `plugin_name: string`

    Name of the plugin

  - `qualified_plugin_name: string or null`

    Plugin and marketplace name (e.g. `serena@claude-plugins-official`). Null if it isn't known.

  - `chat_cowork_unified_metrics: optional AnalyticsPluginChatCoworkUnifiedMetrics or null`

    Plugin use recorded while members had Chat and Cowork unified (Cowork's features inside claude.ai chat) turned on. A count is null in date-range mode where it cannot be computed. Omitted from the response where Chat and Cowork unified is not available.

    - `distinct_session_plugin_used_count: number or null`

      Same measure as `cowork_metrics.distinct_session_plugin_used_count`, for activity recorded while members had Chat and Cowork unified turned on. Null on aggregated rows where a distinct count cannot be computed.

  - `product: optional string or null`

    Product that produced this row's activity: one of `chat`, `claude_code`, `cowork`, `office_agent`, or `chat_cowork_unified` (Chat and Cowork unified). These are the canonical Cost & Usage product names; an `office_agent` row's per-surface breakdown is in its `office_metrics`. On `/plugins` only `cowork`, `claude_code` and `chat_cowork_unified` occur (the only surfaces with plugin attribution); on `/artifacts` only `chat`, `claude_code`, `cowork` and `chat_cowork_unified` occur (the surfaces that create artifacts); `/apps/chat/projects` does not support the product dimension (a `product` entry in `group_by[]` or `filter[]` there is rejected). Present only when the request grouped by `product`.

  - `rbac_group_id: optional string or null`

    Tagged RBAC group identifier (`rbac_group_...`), matching the spend-limits API spelling. Present only when the request grouped by `rbac_group_id`.

  - `rbac_group_name: optional string or null`

    Resolved RBAC group display name, alongside `rbac_group_id` when name resolution is available. Null if the group has been deleted or its name could not be resolved; `rbac_group_id` remains the stable key.

  - `user_id: optional string or null`

    Tagged user identifier (e.g. `user_...`). Present only when the request grouped by `user_id`.

### Analytics Plugin Chat Cowork Unified Metrics

- `AnalyticsPluginChatCoworkUnifiedMetrics object`

  A plugin's use in Cowork sessions recorded while members had Chat
  and Cowork unified turned on.

  - `distinct_session_plugin_used_count: number or null`

    Same measure as `cowork_metrics.distinct_session_plugin_used_count`, for activity recorded while members had Chat and Cowork unified turned on. Null on aggregated rows where a distinct count cannot be computed.

### Analytics Plugin Claude Code Metrics

- `AnalyticsPluginClaudeCodeMetrics object`

  Claude Code activity metrics for a single plugin on a given day.

  - `distinct_session_plugin_used_count: number or null`

    Number of distinct Claude Code sessions in which the plugin was invoked. Null on aggregated rows where a distinct count cannot be computed.

### Analytics Plugin Cowork Metrics

- `AnalyticsPluginCoworkMetrics object`

  Cowork activity metrics for a single plugin on a given day.

  - `distinct_session_plugin_used_count: number or null`

    Number of distinct Cowork sessions in which the plugin was invoked. Null on aggregated rows where a distinct count cannot be computed.

### Analytics Plugin Group By

- `AnalyticsPluginGroupBy = "product" or "rbac_group_id" or "user_id"`

  A dimension to group plugin activity by.

  - `"product"`

  - `"rbac_group_id"`

  - `"user_id"`

### Analytics Project Activity

- `AnalyticsProjectActivity object`

  Per-project activity data for a given day.

  - `created_at: string or null`

    Project creation timestamp in RFC 3339 format. Null if the project was deleted before attribution was recorded.

    format: date-time

  - `created_by: AnalyticsUser or null`

    User who created the project. Null if the project was deleted before attribution was recorded, or if the creator's account no longer exists.

    - `type: "user"`

      Object type. Always `user`.

      default: user

    - `id: string`

      Tagged user identifier (e.g. `user_...`)

    - `email_address: string`

      Email address of the user

  - `distinct_conversation_count: number or null`

    Number of distinct conversations in the project. Null on aggregated rows where a distinct count cannot be computed.

  - `distinct_user_count: number`

    Number of distinct users who used the project on the requested day, or, in date-range mode, over the requested window — recomputed as an exact distinct count over the window, never a sum of per-day values.

  - `message_count: number`

    Number of messages sent in the project on the requested day

  - `project_id: string`

    Tagged project identifier (e.g. `claude_proj_...`)

  - `project_name: string`

    Name of the project

  - `rbac_group_id: optional string or null`

    Tagged RBAC group identifier (`rbac_group_...`), matching the spend-limits API spelling. Present only when the request grouped by `rbac_group_id`.

  - `rbac_group_name: optional string or null`

    Resolved RBAC group display name, alongside `rbac_group_id` when name resolution is available. Null if the group has been deleted or its name could not be resolved; `rbac_group_id` remains the stable key.

  - `user_id: optional string or null`

    Tagged user identifier (e.g. `user_...`). Present only when the request grouped by `user_id`.

### Analytics Project Group By

- `AnalyticsProjectGroupBy = "rbac_group_id" or "user_id"`

  A dimension to group chat project activity by.

  - `"rbac_group_id"`

  - `"user_id"`

### Analytics Science Metrics

- `AnalyticsScienceMetrics object`

  Claude Science activity metrics for a single user on a given day.

  - `delegation_count: number`

    Number of delegations (handoffs to a specialized agent) in Claude Science sessions

  - `distinct_session_count: number or null`

    Number of distinct Claude Science sessions. Approximate (typical error <2%) in date-range mode. Null on aggregated rows where a distinct count cannot be computed.

  - `message_count: number`

    Number of messages sent in Claude Science sessions

  - `remote_compute_job_count: number`

    Number of remote compute jobs launched from Claude Science sessions

  - `skills_used_count: number`

    Total number of skill invocations in Claude Science sessions

### Analytics Single Day Activity Summary

- `AnalyticsSingleDayActivitySummary object`

  Per-day entry in the /summaries response.

  - `assigned_seat_count: number or null`

    Number of seats currently assigned to members. Null when the response is scoped to an RBAC group — seat assignment is org-wide and has no per-group analogue.

  - `cowork_daily_active_user_count: number`

    Number of users with Cowork activity on the requested day

  - `cowork_monthly_active_user_count: number`

    Number of users with Cowork activity in the 30-day rolling window

  - `cowork_weekly_active_user_count: number`

    Number of users with Cowork activity in the 7-day rolling window

  - `daily_active_user_count: number`

    Number of users with token consumption on the requested day

  - `daily_adoption_rate: number or null`

    Percentage of assigned seats with activity on the requested day (`DAU / assigned_seat_count * 100`). Null when the response is scoped to an RBAC group.

  - `ending_at: string`

    End of the aggregation period (exclusive), UTC midnight in RFC 3339 format (e.g. `2026-01-16T00:00:00Z`).

    format: date-time

  - `monthly_active_user_count: number`

    Number of users with token consumption in the 30-day rolling window

  - `monthly_adoption_rate: number or null`

    Percentage of assigned seats with activity in the 30-day rolling window (`MAU / assigned_seat_count * 100`). Null when the response is scoped to an RBAC group.

  - `pending_invite_count: number or null`

    Number of pending invitations to join the organization. Null when the response is scoped to an RBAC group.

  - `starting_at: string`

    Start of the aggregation period (inclusive), UTC midnight in RFC 3339 format (e.g. `2026-01-15T00:00:00Z`).

    format: date-time

  - `weekly_active_user_count: number`

    Number of users with token consumption in the 7-day rolling window

  - `weekly_adoption_rate: number or null`

    Percentage of assigned seats with activity in the 7-day rolling window (`WAU / assigned_seat_count * 100`). Null when the response is scoped to an RBAC group.

  - `chat_cowork_unified_daily_active_user_count: optional number or null`

    Number of users with activity in Chat and Cowork unified on the requested day. Omitted from the response where Chat and Cowork unified is not available.

  - `chat_cowork_unified_monthly_active_user_count: optional number or null`

    Number of users with activity in Chat and Cowork unified in the 28-day rolling window (30 days when the request filters by `rbac_group_id`). Omitted from the response where Chat and Cowork unified is not available.

  - `chat_cowork_unified_weekly_active_user_count: optional number or null`

    Number of users with activity in Chat and Cowork unified in the 7-day rolling window. Omitted from the response where Chat and Cowork unified is not available.

  - `chat_daily_active_user_count: optional number or null`

    Number of users with claude.ai (chat) activity on the requested day. Omitted from the response while the per-product breakdown is not enabled for this organization.

  - `chat_monthly_active_user_count: optional number or null`

    Number of users with claude.ai (chat) activity in the 30-day rolling window. Omitted from the response while the per-product breakdown is not enabled for this organization.

  - `chat_weekly_active_user_count: optional number or null`

    Number of users with claude.ai (chat) activity in the 7-day rolling window. Omitted from the response while the per-product breakdown is not enabled for this organization.

  - `claude_code_daily_active_user_count: optional number or null`

    Number of users with Claude Code activity on the requested day. Omitted from the response while the per-product breakdown is not enabled for this organization.

  - `claude_code_monthly_active_user_count: optional number or null`

    Number of users with Claude Code activity in the 30-day rolling window. Omitted from the response while the per-product breakdown is not enabled for this organization.

  - `claude_code_weekly_active_user_count: optional number or null`

    Number of users with Claude Code activity in the 7-day rolling window. Omitted from the response while the per-product breakdown is not enabled for this organization.

  - `claude_design_daily_active_user_count: optional number or null`

    Number of users with Claude Design activity on the requested day. Omitted from the response while the per-product breakdown is not enabled for this organization.

  - `claude_design_monthly_active_user_count: optional number or null`

    Number of users with Claude Design activity in the 30-day rolling window. Omitted from the response while the per-product breakdown is not enabled for this organization.

  - `claude_design_weekly_active_user_count: optional number or null`

    Number of users with Claude Design activity in the 7-day rolling window. Omitted from the response while the per-product breakdown is not enabled for this organization.

  - `claude_tag_daily_active_user_count: optional number or null`

    Number of Slack users active in Claude Tag on the requested day. Counts distinct Slack users, including users who have not linked a Claude account, so it can exceed `daily_active_user_count` and `assigned_seat_count`. Null on a day with no measured value, when Claude Tag data cannot be read for the request, and when the response is scoped to an RBAC group, because an unlinked user belongs to no group. Omitted from the response on deployments that do not offer Claude Tag reporting.

  - `claude_tag_monthly_active_user_count: optional number or null`

    Number of Slack users active in Claude Tag in the 28-day rolling window. Counts distinct Slack users, including users who have not linked a Claude account, so it can exceed `daily_active_user_count` and `assigned_seat_count`. Null on a day with no measured value, when Claude Tag data cannot be read for the request, and when the response is scoped to an RBAC group, because an unlinked user belongs to no group. Omitted from the response on deployments that do not offer Claude Tag reporting.

  - `claude_tag_weekly_active_user_count: optional number or null`

    Number of Slack users active in Claude Tag in the 7-day rolling window. Counts distinct Slack users, including users who have not linked a Claude account, so it can exceed `daily_active_user_count` and `assigned_seat_count`. Null on a day with no measured value, when Claude Tag data cannot be read for the request, and when the response is scoped to an RBAC group, because an unlinked user belongs to no group. Omitted from the response on deployments that do not offer Claude Tag reporting.

  - `office_agent_daily_active_user_count: optional number or null`

    Number of users with Claude in Office activity on the requested day. Omitted from the response while the per-product breakdown is not enabled for this organization.

  - `office_agent_monthly_active_user_count: optional number or null`

    Number of users with Claude in Office activity in the 30-day rolling window. Omitted from the response while the per-product breakdown is not enabled for this organization.

  - `office_agent_weekly_active_user_count: optional number or null`

    Number of users with Claude in Office activity in the 7-day rolling window. Omitted from the response while the per-product breakdown is not enabled for this organization.

  - `science_daily_active_user_count: optional number or null`

    Number of users with Claude Science activity on the requested day. Omitted from the response while the per-product breakdown is not enabled for this organization.

  - `science_entitled_user_count: optional number or null`

    Number of users with a Claude Science seat entitlement (per-seat RBAC) at the time of the daily snapshot. The funnel top; independent of the org-level Claude Science toggle. Null when the response is scoped to an RBAC group — entitlement is org-wide and has no per-group analogue. Omitted from the response while the per-product breakdown is not enabled for this organization.

  - `science_monthly_active_user_count: optional number or null`

    Number of users with Claude Science activity in the 30-day rolling window. Omitted from the response while the per-product breakdown is not enabled for this organization.

  - `science_weekly_active_user_count: optional number or null`

    Number of users with Claude Science activity in the 7-day rolling window. Omitted from the response while the per-product breakdown is not enabled for this organization.

### Analytics Skill Activity

- `AnalyticsSkillActivity object`

  Per-skill activity data for a given day.

  - `attributed_list_price: string or null`

    List-price (rate-card) value of the member requests attributed to this skill, as a decimal string in the minor unit of `currency` (cents for USD), from Claude Code, Cowork, and Office Agent request-level attribution — the value of requests that involved the skill, not the skill's incremental cost. Unlike `estimated_overage_spend` this reflects usage value regardless of how it was funded — seat-covered usage counts — but it is undiscounted and does not tie to billed spend or the organization's spend reporting. claude.ai chat usage carries no request-level attribution and contributes nothing: the field is null on `chat` product rows and on `office_agent` product cuts dated before 2026-06-18 (the Office Agent attribution data-start), and on ungrouped rows it covers the Claude Code + Cowork + Office Agent share only (null when no attributable usage exists). Also null under the same conditions as `estimated_overage_spend` (spend reporting not enabled for this organization, `office_agent` product cuts before the 2026-06-18 data-start). "0" means attributable usage existed but none was attributed to this skill. Addable across days: date-range rollup mode returns the window's sum. On `group_by[]` and `filter[]` shapes both amounts can total below the ungrouped value for the same skill over the same date or range: spend attributed to a member–skill pair with no counted usage on that day is excluded from those cuts.

  - `chat_metrics: AnalyticsSkillChatMetrics`

    Claude.ai activity metrics for a single skill on a given day.

    - `distinct_conversation_skill_used_count: number or null`

      Number of distinct conversations in which the skill was used. A skill counts as used only when it is explicitly activated — the model (or the user, via the skill's slash command) invokes it, reading its instructions into context as part of that activation. Skills that are merely installed or listed as available, or whose content reaches the context without an activation (preloaded, hook-injected, or read as a plain file), are not counted. Approximate (typical error <2%) in date-range mode. Null on aggregated rows where a distinct count cannot be computed.

  - `claude_code_metrics: AnalyticsSkillClaudeCodeMetrics`

    Claude Code activity metrics for a single skill on a given day.

    - `distinct_session_skill_used_count: number or null`

      Number of distinct Claude Code sessions in which the skill was used. A skill counts as used only when it is explicitly activated — the model (or the user, via the skill's slash command) invokes it, reading its instructions into context as part of that activation. Skills that are merely installed or listed as available, or whose content reaches the context without an activation (preloaded, hook-injected, or read as a plain file), are not counted. Approximate (typical error <2%) in date-range mode. Null on aggregated rows where a distinct count cannot be computed.

  - `cowork_metrics: AnalyticsSkillCoworkMetrics`

    Cowork activity metrics for a single skill on a given day.

    - `distinct_session_skill_used_count: number or null`

      Number of distinct Cowork sessions in which the skill was used. A skill counts as used only when it is explicitly activated — the model (or the user, via the skill's slash command) invokes it, reading its instructions into context as part of that activation. Skills that are merely installed or listed as available, or whose content reaches the context without an activation (preloaded, hook-injected, or read as a plain file), are not counted. Approximate (typical error <2%) in date-range mode. Null on aggregated rows where a distinct count cannot be computed.

  - `currency: string or null`

    Currency for this row's monetary fields (`estimated_overage_spend` and `attributed_list_price`), as an uppercase ISO-4217 code. Always "USD" when either amount is populated; null whenever both amounts are null.

  - `distinct_user_count: number`

    Number of distinct users who used the skill on the requested day, or, in date-range mode, over the requested window — recomputed as an exact distinct count over the window, never a sum of per-day values. A skill counts as used only when it is explicitly activated — the model (or the user, via the skill's slash command) invokes it, reading its instructions into context as part of that activation. Skills that are merely installed or listed as available, or whose content reaches the context without an activation (preloaded, hook-injected, or read as a plain file), are not counted.

  - `enable_count: number or null`

    Distinct accounts that enabled this skill on the requested day (claude.ai only — the skill analog of plugin `install_count`). The count is org-wide: null when enable reporting is not enabled for this organization, or when the request scopes to `user_id` / `rbac_group_id` / `product` via `group_by[]` or `filter[]` (an org-wide count would be misleading on per-cut rows). A distinct count, not an event count: summing across days double-counts members who enable the skill on more than one day, so it is also null in date-range rollup mode (`starting_date`/`ending_date`).

  - `estimated_overage_spend: string or null`

    Estimated overage spend attributed to this skill, as a decimal string in the minor unit of `currency` (cents for USD; "1250" is $12.50, fractional cents possible) — an allocation of each member's daily post-discount, pre-credit metered overage spend (the same cost basis as the organization's spend reporting and the Cost & Usage API, so per-skill figures are directly comparable; spend with no skill attribution — including any member-day without skill invocations — is not represented, so skill rows sum to at most those totals) across the skills the member used. Overage only: usage covered by included seat allowances bills nothing and allocates $0 here — see `attributed_list_price` for the funding-independent usage-value companion. Claude Code, Cowork, and Office Agent spend use request-level skill attribution; claude.ai chat spend is approximated proportionally to skill-invoking messages. An estimate, not a billing number — and the cost of the requests/messages that involved the skill, not the skill's incremental cost (the same request would still have cost something without the skill active). "0" means no overage spend was attributed; null when spend reporting is not enabled for this organization, on `office_agent` product cuts dated before 2026-06-18 (the Office Agent attribution data-start). Addable across days: date-range rollup mode (`starting_date`/`ending_date`) returns the window's sum. With `group_by[]=user_id` each row carries the user's own attributed spend. On `group_by[]` and `filter[]` shapes both amounts can total below the ungrouped value for the same skill over the same date or range: spend attributed to a member–skill pair with no counted usage on that day is excluded from those cuts.

  - `invocation_count: number or null`

    Total number of times this skill was invoked on the requested day (the skill analog of plugin `invocation_count`). Unlike `distinct_user_count` — which answers '\# of users' — this is the true '# of uses'. A skill counts as used only when it is explicitly activated — the model (or the user, via the skill's slash command) invokes it, reading its instructions into context as part of that activation. Skills that are merely installed or listed as available, or whose content reaches the context without an activation (preloaded, hook-injected, or read as a plain file), are not counted. Null when invocation reporting is not enabled for this organization. Sum across a date range for total uses in the window — date-range rollup mode (`starting_date`/`ending_date`) returns this sum directly.

  - `office_metrics: AnalyticsSkillOfficeMetrics`

    Office Agent activity metrics for a single skill on a given day, broken out by Office product.

    - `excel: AnalyticsSkillOfficeProductMetrics`

      Office Agent activity metrics for a single skill on a given day within one Office product.

      - `distinct_session_skill_used_count: number or null`

        Number of distinct Office Agent sessions in which the skill was used. A skill counts as used only when it is explicitly activated — the model (or the user, via the skill's slash command) invokes it, reading its instructions into context as part of that activation. Skills that are merely installed or listed as available, or whose content reaches the context without an activation (preloaded, hook-injected, or read as a plain file), are not counted. Approximate (typical error <2%) in date-range mode. Null on aggregated rows where a distinct count cannot be computed.

    - `outlook: AnalyticsSkillOfficeProductMetrics`

      Office Agent activity metrics for a single skill on a given day within one Office product.

    - `powerpoint: AnalyticsSkillOfficeProductMetrics`

      Office Agent activity metrics for a single skill on a given day within one Office product.

    - `word: AnalyticsSkillOfficeProductMetrics`

      Office Agent activity metrics for a single skill on a given day within one Office product.

  - `plugin_id: string or null`

    ID of the plugin that the skill came from, as the Plugins API returns it. Null if that isn't known, and for Anthropic's plugins.

  - `share_status: "organization" or "private" or "public" or null`

    Skill share status (claude.ai only): one of `private`, `organization`, or `public`. Null for skills used only in Claude Code or Office (no per-skill share-status concept) and when share-status reporting is not yet available for the organization. Filterable via `filter[]=share_status:{value}`.

    - `"organization"`

    - `"private"`

    - `"public"`

  - `skill_display_name: string or null`

    Human-readable display name for rows whose `skill_name` is an opaque skill id (user/organization skill types and plugin-delivered skills, whose user-defined names usage reports generally withhold). Organization-shared skills and skills delivered by the organization's own plugins (its plugin marketplaces and its library) resolve; plugin skill names are shown without their 'plugin:' prefix. The literal 'unknown' bucket row gets a fixed 'Unknown skill' label. For a member's own skill (private or personal-plugin) it is null, except when the skill's owner used it from Claude Code or Cowork in the requested period: then it shows the name that client reported at the time. Apart from that, the names of members' own skills are not disclosed to analytics-key holders. Also null for Anthropic-provided plugin skills (not resolved), for an organization skill or plugin whose name can no longer be found (for example, one since deleted), when `skill_name` is already a display name, or when display-name resolution is not enabled for this organization.

  - `skill_name: string`

    Name of the skill

  - `chat_cowork_unified_metrics: optional AnalyticsSkillChatCoworkUnifiedMetrics or null`

    Skill use recorded while members had Chat and Cowork unified (Cowork's features inside claude.ai chat) turned on, split into chat conversations and Cowork sessions. A count is null in date-range mode where it cannot be computed. Omitted from the response where Chat and Cowork unified is not available.

    - `chat: AnalyticsSkillChatCoworkUnifiedChatMetrics`

      A skill's use in chat conversations recorded while members had
      Chat and Cowork unified turned on.

      - `distinct_conversation_skill_used_count: number or null`

        Same measure as `chat_metrics.distinct_conversation_skill_used_count`, for activity recorded while members had Chat and Cowork unified turned on. Approximate (typical error <2%) in date-range mode. Null on aggregated rows where a distinct count cannot be computed.

    - `sessions: AnalyticsSkillChatCoworkUnifiedSessionsMetrics`

      A skill's use in Cowork sessions recorded while members had Chat
      and Cowork unified turned on.

      - `distinct_session_skill_used_count: number or null`

        Same measure as `cowork_metrics.distinct_session_skill_used_count`, for activity recorded while members had Chat and Cowork unified turned on. Approximate (typical error <2%) in date-range mode. Null on aggregated rows where a distinct count cannot be computed.

  - `product: optional string or null`

    Product that produced this row's activity: one of `chat`, `claude_code`, `cowork`, `office_agent`, or `chat_cowork_unified` (Chat and Cowork unified). These are the canonical Cost & Usage product names; an `office_agent` row's per-surface breakdown is in its `office_metrics`. On `/plugins` only `cowork`, `claude_code` and `chat_cowork_unified` occur (the only surfaces with plugin attribution); on `/artifacts` only `chat`, `claude_code`, `cowork` and `chat_cowork_unified` occur (the surfaces that create artifacts); `/apps/chat/projects` does not support the product dimension (a `product` entry in `group_by[]` or `filter[]` there is rejected). Present only when the request grouped by `product`.

  - `rbac_group_id: optional string or null`

    Tagged RBAC group identifier (`rbac_group_...`), matching the spend-limits API spelling. Present only when the request grouped by `rbac_group_id`.

  - `rbac_group_name: optional string or null`

    Resolved RBAC group display name, alongside `rbac_group_id` when name resolution is available. Null if the group has been deleted or its name could not be resolved; `rbac_group_id` remains the stable key.

  - `user_id: optional string or null`

    Tagged user identifier (e.g. `user_...`). Present only when the request grouped by `user_id`.

### Analytics Skill Chat Cowork Unified Chat Metrics

- `AnalyticsSkillChatCoworkUnifiedChatMetrics object`

  A skill's use in chat conversations recorded while members had
  Chat and Cowork unified turned on.

  - `distinct_conversation_skill_used_count: number or null`

    Same measure as `chat_metrics.distinct_conversation_skill_used_count`, for activity recorded while members had Chat and Cowork unified turned on. Approximate (typical error <2%) in date-range mode. Null on aggregated rows where a distinct count cannot be computed.

### Analytics Skill Chat Cowork Unified Metrics

- `AnalyticsSkillChatCoworkUnifiedMetrics object`

  A skill's use in Chat and Cowork unified on one day: `chat` holds its use
  in chat conversations and `sessions` its use in Cowork sessions.

  - `chat: AnalyticsSkillChatCoworkUnifiedChatMetrics`

    A skill's use in chat conversations recorded while members had
    Chat and Cowork unified turned on.

    - `distinct_conversation_skill_used_count: number or null`

      Same measure as `chat_metrics.distinct_conversation_skill_used_count`, for activity recorded while members had Chat and Cowork unified turned on. Approximate (typical error <2%) in date-range mode. Null on aggregated rows where a distinct count cannot be computed.

  - `sessions: AnalyticsSkillChatCoworkUnifiedSessionsMetrics`

    A skill's use in Cowork sessions recorded while members had Chat
    and Cowork unified turned on.

    - `distinct_session_skill_used_count: number or null`

      Same measure as `cowork_metrics.distinct_session_skill_used_count`, for activity recorded while members had Chat and Cowork unified turned on. Approximate (typical error <2%) in date-range mode. Null on aggregated rows where a distinct count cannot be computed.

### Analytics Skill Chat Cowork Unified Sessions Metrics

- `AnalyticsSkillChatCoworkUnifiedSessionsMetrics object`

  A skill's use in Cowork sessions recorded while members had Chat
  and Cowork unified turned on.

  - `distinct_session_skill_used_count: number or null`

    Same measure as `cowork_metrics.distinct_session_skill_used_count`, for activity recorded while members had Chat and Cowork unified turned on. Approximate (typical error <2%) in date-range mode. Null on aggregated rows where a distinct count cannot be computed.

### Analytics Skill Chat Metrics

- `AnalyticsSkillChatMetrics object`

  Claude.ai activity metrics for a single skill on a given day.

  - `distinct_conversation_skill_used_count: number or null`

    Number of distinct conversations in which the skill was used. A skill counts as used only when it is explicitly activated — the model (or the user, via the skill's slash command) invokes it, reading its instructions into context as part of that activation. Skills that are merely installed or listed as available, or whose content reaches the context without an activation (preloaded, hook-injected, or read as a plain file), are not counted. Approximate (typical error <2%) in date-range mode. Null on aggregated rows where a distinct count cannot be computed.

### Analytics Skill Claude Code Metrics

- `AnalyticsSkillClaudeCodeMetrics object`

  Claude Code activity metrics for a single skill on a given day.

  - `distinct_session_skill_used_count: number or null`

    Number of distinct Claude Code sessions in which the skill was used. A skill counts as used only when it is explicitly activated — the model (or the user, via the skill's slash command) invokes it, reading its instructions into context as part of that activation. Skills that are merely installed or listed as available, or whose content reaches the context without an activation (preloaded, hook-injected, or read as a plain file), are not counted. Approximate (typical error <2%) in date-range mode. Null on aggregated rows where a distinct count cannot be computed.

### Analytics Skill Cowork Metrics

- `AnalyticsSkillCoworkMetrics object`

  Cowork activity metrics for a single skill on a given day.

  - `distinct_session_skill_used_count: number or null`

    Number of distinct Cowork sessions in which the skill was used. A skill counts as used only when it is explicitly activated — the model (or the user, via the skill's slash command) invokes it, reading its instructions into context as part of that activation. Skills that are merely installed or listed as available, or whose content reaches the context without an activation (preloaded, hook-injected, or read as a plain file), are not counted. Approximate (typical error <2%) in date-range mode. Null on aggregated rows where a distinct count cannot be computed.

### Analytics Skill Group By

- `AnalyticsSkillGroupBy = "product" or "rbac_group_id" or "user_id"`

  A dimension to group skill activity by.

  - `"product"`

  - `"rbac_group_id"`

  - `"user_id"`

### Analytics Skill Office Metrics

- `AnalyticsSkillOfficeMetrics object`

  Office Agent activity metrics for a single skill on a given day, broken out by Office product.

  - `excel: AnalyticsSkillOfficeProductMetrics`

    Office Agent activity metrics for a single skill on a given day within one Office product.

    - `distinct_session_skill_used_count: number or null`

      Number of distinct Office Agent sessions in which the skill was used. A skill counts as used only when it is explicitly activated — the model (or the user, via the skill's slash command) invokes it, reading its instructions into context as part of that activation. Skills that are merely installed or listed as available, or whose content reaches the context without an activation (preloaded, hook-injected, or read as a plain file), are not counted. Approximate (typical error <2%) in date-range mode. Null on aggregated rows where a distinct count cannot be computed.

  - `outlook: AnalyticsSkillOfficeProductMetrics`

    Office Agent activity metrics for a single skill on a given day within one Office product.

  - `powerpoint: AnalyticsSkillOfficeProductMetrics`

    Office Agent activity metrics for a single skill on a given day within one Office product.

  - `word: AnalyticsSkillOfficeProductMetrics`

    Office Agent activity metrics for a single skill on a given day within one Office product.

### Analytics Skill Office Product Metrics

- `AnalyticsSkillOfficeProductMetrics object`

  Office Agent activity metrics for a single skill on a given day within one Office product.

  - `distinct_session_skill_used_count: number or null`

    Number of distinct Office Agent sessions in which the skill was used. A skill counts as used only when it is explicitly activated — the model (or the user, via the skill's slash command) invokes it, reading its instructions into context as part of that activation. Skills that are merely installed or listed as available, or whose content reaches the context without an activation (preloaded, hook-injected, or read as a plain file), are not counted. Approximate (typical error <2%) in date-range mode. Null on aggregated rows where a distinct count cannot be computed.

### Analytics Tool Action Counts

- `AnalyticsToolActionCounts object`

  Accepted/rejected counts for a single Claude Code tool type.

  - `accepted_count: number`

    Number of tool proposals accepted

  - `rejected_count: number`

    Number of tool proposals rejected

### Analytics Tool Actions

- `AnalyticsToolActions object`

  Per-tool accepted/rejected counts for Claude Code file modification tools.

  - `edit_tool: AnalyticsToolActionCounts`

    Accepted/rejected counts for a single Claude Code tool type.

    - `accepted_count: number`

      Number of tool proposals accepted

    - `rejected_count: number`

      Number of tool proposals rejected

  - `multi_edit_tool: AnalyticsToolActionCounts`

    Accepted/rejected counts for a single Claude Code tool type.

  - `notebook_edit_tool: AnalyticsToolActionCounts`

    Accepted/rejected counts for a single Claude Code tool type.

  - `write_tool: AnalyticsToolActionCounts`

    Accepted/rejected counts for a single Claude Code tool type.

### Analytics User

- `AnalyticsUser object`

  A user in the organization, identified by tagged id and email address.

  - `type: "user"`

    Object type. Always `user`.

    default: user

  - `id: string`

    Tagged user identifier (e.g. `user_...`)

  - `email_address: string`

    Email address of the user

### Analytics User Activity

- `AnalyticsUserActivity object`

  Per-user activity data for a given day.

  - `chat_metrics: AnalyticsChatMetrics`

    Claude.ai activity metrics for a single user on a given day.

    - `connectors_used_count: number`

      Number of MCP connector invocations.

    - `distinct_artifacts_created_count: number`

      Number of distinct artifacts created. Exact in date-range mode: a creation belongs to exactly one day, so the per-day counts never overlap and their sum over the window is the exact count of distinct creations in it.

    - `distinct_connectors_used_count: number or null`

      Distinct claude.ai connectors this user used. Excludes calls whose connector could not be identified and all calls from organizations with zero data retention. Approximate (typical error <2%) in date-range mode. Null on aggregated rows where a distinct count cannot be computed.

    - `distinct_conversation_count: number or null`

      Number of distinct conversations the user participated in. Approximate (typical error <2%) in date-range mode. Null on aggregated rows where a distinct count cannot be computed.

    - `distinct_files_uploaded_count: number or null`

      Number of distinct files linked to the user. This includes files they upload and images Claude's tools return while it works, but usually not files Claude delivers to them in Chat. An image or PDF uploaded to a chat while code execution and file creation is on often counts as two files. Long text pasted into Chat usually counts as one file. Approximate (typical error <2%) in date-range mode. Null on aggregated rows where a distinct count cannot be computed.

    - `distinct_projects_created_count: number`

      Number of distinct projects created. Exact in date-range mode: a creation belongs to exactly one day, so the per-day counts never overlap and their sum over the window is the exact count of distinct creations in it.

    - `distinct_projects_used_count: number or null`

      Number of distinct projects used. Approximate (typical error <2%) in date-range mode. Null on aggregated rows where a distinct count cannot be computed.

    - `distinct_shared_artifacts_viewed_count: number or null`

      Number of distinct shared artifacts the user viewed. Approximate (typical error <2%) in date-range mode. Null on aggregated rows where a distinct count cannot be computed.

    - `distinct_skills_used_count: number or null`

      Number of distinct skills used. Approximate (typical error <2%) in date-range mode. Null on aggregated rows where a distinct count cannot be computed.

    - `message_count: number`

      Number of messages sent

    - `shared_conversations_viewed_count: number`

      Number of times the user opened a shared conversation in a project

    - `thinking_message_count: number`

      Number of messages that used extended thinking

  - `claude_apps_tagged_request_count: number or null`

    Number of the user's requests to Claude models that ran under a tag, across all products. A request in a project counts if the project has a tag. Any other request counts if its chat or session has one. A recent day's count can still grow. Null if tags aren't available to the organization, the date range is over 31 days, rows are grouped, the request filters by `rbac_group_id` or `project_id`, or the counts can't be read.

  - `claude_code_metrics: AnalyticsClaudeCodeMetrics`

    Claude Code activity metrics for a single user on a given day.

    - `core_metrics: AnalyticsCoreCodeMetrics`

      Core Claude Code activity metrics for a single user on a given day.

      - `artifacts_created_count: number`

        Number of artifacts created in Claude Code sessions: an artifact counts once, on the day a session first saves it. Counted from 2026-08-17; 0 on earlier days. Exact in date-range mode: a creation belongs to exactly one day, so the per-day counts never overlap and their sum over the window is the exact count of distinct creations in it.

      - `commit_count: number`

        Number of commits made via Claude Code

      - `distinct_session_count: number or null`

        Number of distinct Claude Code sessions. On aggregated rows and in date-range mode: summed per-day distinct counts. A session essentially never spans a UTC day, so the sum is in practice the true distinct count.

      - `lines_of_code: AnalyticsLinesOfCode`

        Lines of code added and removed via Claude Code.

        - `added_count: number`

          Lines of code added

        - `removed_count: number`

          Lines of code removed

      - `pull_request_count: number`

        Number of pull requests created via Claude Code

    - `tool_actions: AnalyticsToolActions`

      Per-tool accepted/rejected counts for Claude Code file modification tools.

      - `edit_tool: AnalyticsToolActionCounts`

        Accepted/rejected counts for a single Claude Code tool type.

        - `accepted_count: number`

          Number of tool proposals accepted

        - `rejected_count: number`

          Number of tool proposals rejected

      - `multi_edit_tool: AnalyticsToolActionCounts`

        Accepted/rejected counts for a single Claude Code tool type.

      - `notebook_edit_tool: AnalyticsToolActionCounts`

        Accepted/rejected counts for a single Claude Code tool type.

      - `write_tool: AnalyticsToolActionCounts`

        Accepted/rejected counts for a single Claude Code tool type.

  - `connector_file_download_count: number or null`

    Number of completed connector file downloads by the user, into any product. File content that a connector takes or returns inside a tool call does not count, which leaves out the Google Drive, Gmail and Microsoft 365 connectors. A transfer on a day when the user had no other activity is not reported. Null if the organization has a customer-managed encryption key, on a row filtered by project, when no covered day was measured, and when the value cannot be read for the request. Counted from 2026-12-14; a date range that starts earlier covers only the days since.

  - `connector_file_upload_count: number or null`

    Number of completed connector file uploads by the user, from any product. File content that a connector takes or returns inside a tool call does not count, which leaves out the Google Drive, Gmail and Microsoft 365 connectors. A transfer on a day when the user had no other activity is not reported. Null if the organization has a customer-managed encryption key, on a row filtered by project, when no covered day was measured, and when the value cannot be read for the request. Counted from 2026-12-14; a date range that starts earlier covers only the days since.

  - `cowork_metrics: AnalyticsCoworkMetrics`

    Cowork activity metrics for a single user on a given day.

    - `action_count: number`

      Number of tool actions completed in Cowork sessions

    - `artifacts_created_count: number`

      Number of artifacts created in Cowork sessions: an artifact counts once, on the day a session first saves it. Counted from 2026-08-17; 0 on earlier days. Exact in date-range mode: a creation belongs to exactly one day, so the per-day counts never overlap and their sum over the window is the exact count of distinct creations in it.

    - `connectors_used_count: number`

      Total number of connector invocations in Cowork sessions

    - `dispatch_turn_count: number`

      Number of Dispatch (background agent) turns completed

    - `distinct_connectors_used_count: number or null`

      Number of distinct connectors used in Cowork sessions. Approximate (typical error <2%) in date-range mode. Null on aggregated rows where a distinct count cannot be computed.

    - `distinct_plugins_used_count: number or null`

      Number of distinct plugins used in Cowork sessions. Null while Cowork plugin-use metrics are not enabled for this organization. Approximate (typical error <2%) in date-range mode. Null on aggregated rows where a distinct count cannot be computed.

    - `distinct_session_count: number or null`

      Number of distinct Cowork sessions. Approximate (typical error <2%) in date-range mode. Null on aggregated rows where a distinct count cannot be computed.

    - `distinct_skills_used_count: number or null`

      Number of distinct skills used in Cowork sessions. Approximate (typical error <2%) in date-range mode. Null on aggregated rows where a distinct count cannot be computed.

    - `edit_tool_count: number or null`

      Number of successful Edit tool calls in Cowork sessions. Null while the file-edit metrics are not enabled for this organization.

    - `file_edit_count: number or null`

      Number of successful file-edit tool calls (Edit, MultiEdit, Write, NotebookEdit) in Cowork sessions. Null, never 0, while the file-edit metrics are not enabled for this organization.

    - `message_count: number`

      Number of messages sent in Cowork sessions

    - `multi_edit_tool_count: number or null`

      Number of successful MultiEdit tool calls in Cowork sessions. Null while the file-edit metrics are not enabled for this organization.

    - `notebook_edit_tool_count: number or null`

      Number of successful NotebookEdit tool calls in Cowork sessions. Null while the file-edit metrics are not enabled for this organization.

    - `plugins_used_count: number or null`

      Total number of plugin invocations in Cowork sessions. Null while Cowork plugin-use metrics are not enabled for this organization.

    - `sessions_with_file_edits_count: number or null`

      Number of distinct Cowork sessions with at least one successful file-edit tool call. Null while the file-edit metrics are not enabled for this organization. Approximate (typical error <2%) in date-range mode. Null on aggregated rows where a distinct count cannot be computed.

    - `skills_used_count: number`

      Total number of skill invocations in Cowork sessions

    - `write_tool_count: number or null`

      Number of successful Write tool calls in Cowork sessions. Null while the file-edit metrics are not enabled for this organization.

  - `design_metrics: AnalyticsDesignMetrics`

    Claude Design activity metrics for a single user on a given day.

    - `distinct_projects_created_count: number`

      Number of distinct Claude Design projects created. Exact in date-range mode: a creation belongs to exactly one day, so the per-day counts never overlap and their sum over the window is the exact count of distinct creations in it.

    - `distinct_projects_used_count: number or null`

      Number of distinct Claude Design projects the user worked in. Approximate (typical error <2%) in date-range mode. Null on aggregated rows where a distinct count cannot be computed.

    - `distinct_session_count: number or null`

      Number of distinct Claude Design sessions. Approximate (typical error <2%) in date-range mode. Null on aggregated rows where a distinct count cannot be computed.

    - `message_count: number`

      Number of messages sent in Claude Design sessions

  - `distinct_user_count: number or null`

    Number of distinct active users represented by this row. Only set for grouped rollups (`group_by[]`); null for per-user rows. In date-range mode, recomputed as an exact distinct count of the group's active members over the requested window, never a sum of per-day values.

  - `office_metrics: AnalyticsOfficeMetrics`

    Office Agent activity metrics for a single user on a given day, broken out by Office product.

    - `excel: AnalyticsOfficeProductMetrics`

      Office Agent activity metrics for a single user on a given day within one Office product.

      - `connectors_used_count: number`

        Number of MCP connector invocations

      - `distinct_connectors_used_count: number or null`

        Number of distinct MCP connectors used. Approximate (typical error <2%) in date-range mode. Null on aggregated rows where a distinct count cannot be computed.

      - `distinct_session_count: number or null`

        Number of distinct Office Agent sessions. Approximate (typical error <2%) in date-range mode. Null on aggregated rows where a distinct count cannot be computed.

      - `distinct_skills_used_count: number or null`

        Number of distinct skills used. Approximate (typical error <2%) in date-range mode. Null on aggregated rows where a distinct count cannot be computed.

      - `message_count: number`

        Number of messages sent

      - `skills_used_count: number`

        Number of skill invocations

    - `outlook: AnalyticsOfficeProductMetrics`

      Office Agent activity metrics for a single user on a given day within one Office product.

    - `powerpoint: AnalyticsOfficeProductMetrics`

      Office Agent activity metrics for a single user on a given day within one Office product.

    - `word: AnalyticsOfficeProductMetrics`

      Office Agent activity metrics for a single user on a given day within one Office product.

  - `science_metrics: AnalyticsScienceMetrics`

    Claude Science activity metrics for a single user on a given day.

    - `delegation_count: number`

      Number of delegations (handoffs to a specialized agent) in Claude Science sessions

    - `distinct_session_count: number or null`

      Number of distinct Claude Science sessions. Approximate (typical error <2%) in date-range mode. Null on aggregated rows where a distinct count cannot be computed.

    - `message_count: number`

      Number of messages sent in Claude Science sessions

    - `remote_compute_job_count: number`

      Number of remote compute jobs launched from Claude Science sessions

    - `skills_used_count: number`

      Total number of skill invocations in Claude Science sessions

  - `user: AnalyticsUser or null`

    The user this row describes. Null on rows aggregated across users.

    - `type: "user"`

      Object type. Always `user`.

      default: user

    - `id: string`

      Tagged user identifier (e.g. `user_...`)

    - `email_address: string`

      Email address of the user

  - `web_search_count: number`

    Number of web searches performed

  - `chat_cowork_unified_metrics: optional AnalyticsChatCoworkUnifiedMetrics or null`

    Activity recorded while the member had Chat and Cowork unified (Cowork's features inside claude.ai chat) turned on, split into `chat` (chat activity) and `sessions` (Cowork activity). Omitted from the response where Chat and Cowork unified is not available.

    - `chat: AnalyticsChatCoworkUnifiedChatMetrics`

      Chat activity recorded while members had Chat and Cowork unified turned
      on.

      - `connectors_used_count: number`

        Same measure as `chat_metrics.connectors_used_count`, for activity recorded while members had Chat and Cowork unified turned on.

      - `distinct_artifacts_created_count: number`

        Same measure as `chat_metrics.distinct_artifacts_created_count`, for activity recorded while members had Chat and Cowork unified turned on. Exact in date-range mode: a creation belongs to exactly one day, so the per-day counts never overlap and their sum over the window is the exact count of distinct creations in it.

      - `distinct_connectors_used_count: number or null`

        Same measure as `chat_metrics.distinct_connectors_used_count`, for activity recorded while members had Chat and Cowork unified turned on. Approximate (typical error <2%) in date-range mode. Null on aggregated rows where a distinct count cannot be computed.

      - `distinct_conversation_count: number or null`

        Number of distinct chat conversations the user participated in while they had Chat and Cowork unified turned on. A chat can be left out on a day when all its messages count in `sessions.message_count`. Approximate (typical error <2%) in date-range mode. Null on aggregated rows where a distinct count cannot be computed.

      - `distinct_files_uploaded_count: number or null`

        Number of distinct files linked to the user while they had Chat and Cowork unified turned on, such as files they upload and images Claude's tools return while it works. Unlike `chat_metrics.distinct_files_uploaded_count`, it often includes files Claude delivers to them in Chat. Long text pasted into Chat usually counts as one file. Approximate (typical error <2%) in date-range mode. Null on aggregated rows where a distinct count cannot be computed.

      - `distinct_projects_created_count: number`

        Same measure as `chat_metrics.distinct_projects_created_count`, for activity recorded while members had Chat and Cowork unified turned on. Exact in date-range mode: a creation belongs to exactly one day, so the per-day counts never overlap and their sum over the window is the exact count of distinct creations in it.

      - `distinct_projects_used_count: number or null`

        Same measure as `chat_metrics.distinct_projects_used_count`, for activity recorded while members had Chat and Cowork unified turned on. Approximate (typical error <2%) in date-range mode. Null on aggregated rows where a distinct count cannot be computed.

      - `distinct_shared_artifacts_viewed_count: number or null`

        Always null: shared-artifact views are not currently measured.

      - `distinct_skills_used_count: number or null`

        Same measure as `chat_metrics.distinct_skills_used_count`, for activity recorded while members had Chat and Cowork unified turned on. Approximate (typical error <2%) in date-range mode. Null on aggregated rows where a distinct count cannot be computed.

      - `message_count: number`

        Number of chat messages sent while members had Chat and Cowork unified
        turned on. A chat can start counting as a Cowork session, for example when
        Claude runs code or edits a file in it. Later messages in that chat can then
        count in `sessions.message_count` instead of here. So don't compare this
        count directly with `chat_metrics.message_count`.

      - `shared_conversations_viewed_count: number`

        Same measure as `chat_metrics.shared_conversations_viewed_count`, for activity recorded while members had Chat and Cowork unified turned on.

      - `thinking_message_count: number`

        Number of chat messages that used extended thinking while members had
        Chat and Cowork unified turned on. It leaves out messages that count in
        `sessions.message_count`, and `sessions` has no thinking count.

    - `sessions: AnalyticsChatCoworkUnifiedSessionsMetrics`

      Cowork session activity recorded while members had Chat and Cowork
      unified turned on.

      - `action_count: number`

        Same measure as `cowork_metrics.action_count`, for activity recorded while members had Chat and Cowork unified turned on.

      - `artifacts_created_count: number`

        Same measure as `cowork_metrics.artifacts_created_count`, for activity recorded while members had Chat and Cowork unified turned on. Exact in date-range mode: a creation belongs to exactly one day, so the per-day counts never overlap and their sum over the window is the exact count of distinct creations in it.

      - `connectors_used_count: number`

        Same measure as `cowork_metrics.connectors_used_count`, for activity recorded while members had Chat and Cowork unified turned on.

      - `dispatch_turn_count: number`

        Same measure as `cowork_metrics.dispatch_turn_count`, for activity recorded while members had Chat and Cowork unified turned on.

      - `distinct_connectors_used_count: number or null`

        Same measure as `cowork_metrics.distinct_connectors_used_count`, for activity recorded while members had Chat and Cowork unified turned on. Approximate (typical error <2%) in date-range mode. Null on aggregated rows where a distinct count cannot be computed.

      - `distinct_plugins_used_count: number or null`

        Same measure as `cowork_metrics.distinct_plugins_used_count`, for activity recorded while members had Chat and Cowork unified turned on. Approximate (typical error <2%) in date-range mode. Null on aggregated rows where a distinct count cannot be computed.

      - `distinct_session_count: number or null`

        Same measure as `cowork_metrics.distinct_session_count`, for activity recorded while members had Chat and Cowork unified turned on. Approximate (typical error <2%) in date-range mode. Null on aggregated rows where a distinct count cannot be computed.

      - `distinct_skills_used_count: number or null`

        Same measure as `cowork_metrics.distinct_skills_used_count`, for activity recorded while members had Chat and Cowork unified turned on. Approximate (typical error <2%) in date-range mode. Null on aggregated rows where a distinct count cannot be computed.

      - `edit_tool_count: number or null`

        Same measure as `cowork_metrics.edit_tool_count`, for activity recorded while members had Chat and Cowork unified turned on.

      - `file_edit_count: number or null`

        Same measure as `cowork_metrics.file_edit_count`, for activity recorded while members had Chat and Cowork unified turned on.

      - `message_count: number`

        Same measure as `cowork_metrics.message_count`, for activity recorded while members had Chat and Cowork unified turned on.

      - `multi_edit_tool_count: number or null`

        Same measure as `cowork_metrics.multi_edit_tool_count`, for activity recorded while members had Chat and Cowork unified turned on. Claude no longer has a multi-edit tool, so expect 0 when not null; each edit is now a separate Edit tool call, counted in `edit_tool_count` and `file_edit_count`.

      - `notebook_edit_tool_count: number or null`

        Same measure as `cowork_metrics.notebook_edit_tool_count`, for activity recorded while members had Chat and Cowork unified turned on.

      - `plugins_used_count: number or null`

        Same measure as `cowork_metrics.plugins_used_count`, for activity recorded while members had Chat and Cowork unified turned on.

      - `sessions_with_file_edits_count: number or null`

        Same measure as `cowork_metrics.sessions_with_file_edits_count`, for activity recorded while members had Chat and Cowork unified turned on. Approximate (typical error <2%) in date-range mode. Null on aggregated rows where a distinct count cannot be computed.

      - `skills_used_count: number`

        Same measure as `cowork_metrics.skills_used_count`, for activity recorded while members had Chat and Cowork unified turned on.

      - `write_tool_count: number or null`

        Same measure as `cowork_metrics.write_tool_count`, for activity recorded while members had Chat and Cowork unified turned on.

  - `claude_tag_metrics: optional AnalyticsClaudeTagMetrics or null`

    Claude Tag activity in Slack by a user who has linked a Claude account. Activity by Slack users who have not linked an account appears only in the `/summaries` Claude Tag counts, so these rows do not add up to those counts. Omitted from the response on deployments that do not offer Claude Tag reporting.

    - `active_day_count: number or null`

      1 on a day the user was active in Claude Tag in Slack, otherwise 0. Summed over the window in date-range mode, so it is the number of active days; on grouped rows, the total of each member's active days. Null when Claude Tag data cannot be read for the request. Otherwise, 0 on a row filtered by project, and null on any other row when no covered day was measured.

    - `active_message_count: number or null`

      Number of the user's Slack messages that made them active: @-mentions, direct messages, group direct message asks, and thread posts Claude answered. Other messages are not counted. Null when Claude Tag data cannot be read for the request. Otherwise, 0 on a row filtered by project, and null on any other row when no covered day was measured.

  - `last_activity_date: optional string or null`

    Most recent UTC day (YYYY-MM-DD) on which the user had any counted activity, within the requested window: equal to the requested `date` in single-day mode, and to the latest active day from `starting_date` (inclusive) to `ending_date` (exclusive) in date-range rollup mode — never a day earlier than the window start. On filtered requests (`filter[]`) only days matching the filter count: with `filter[]=rbac_group_id:{id}` it is the last day the user was active while a member of that group, consistent with the row's other metrics. On grouped (`group_by[]`) rows it is the latest day any member of the group was active (the requested `date` in single-day mode). Omitted from the response while last-activity reporting is not enabled for this organization.

    format: date

  - `rbac_group_id: optional string or null`

    Tagged RBAC group identifier (`rbac_group_...`), matching the spend-limits API spelling. Present only when the request grouped by `rbac_group_id`.

  - `rbac_group_name: optional string or null`

    Resolved RBAC group display name, alongside `rbac_group_id` when name resolution is available. Null if the group has been deleted or its name could not be resolved; `rbac_group_id` remains the stable key.

### Analytics User Group By

- `AnalyticsUserGroupBy = "rbac_group_id"`

  A dimension to group user activity by.

## Analytics › Summaries

### Get Activity Summaries

**GET** `/v1/organizations/analytics/summaries`

Get organization-wide activity summaries for a date range.

Returns one entry per day from `starting_date` (inclusive) to `ending_date`
(exclusive) in `data`, the same `data` / `next_page` envelope as the other
analytics list endpoints; the series is currently returned in full, so
`next_page` is always null.
Data is typically available with a 1-day lag and may be revised by a few
percent over the following days: when `ending_date` is omitted it
defaults to the most recent available day + 1, so the last entry covers
the most recent available day. The series can be scoped to an RBAC group
via `filter[]=rbac_group_id:{id}`. Available to organizations on a Claude
Enterprise plan. Requires an API key with the `read:analytics` scope.

#### Query parameters

- `starting_date: string`

  UTC date in YYYY-MM-DD format. Start of the date range (inclusive). Data is typically available with a 1-day lag (varies by query; the error for a too-recent date names the latest available day) and may be revised by a few percent over the following days. No earlier than 2026-01-01.

  format: date

- `ending_date: optional string`

  UTC date in YYYY-MM-DD format. End of the date range (exclusive). Data is typically available with a 1-day lag, so this can be at most today — which is also the default when omitted, making the last entry cover the most recent available day. Data may be revised by a few percent over the following days. The range may span at most 366 days.

  format: date

- `"filter[]": optional array of string`

  Filters as `dimension:value`. Only `rbac_group_id` is supported (e.g. `filter[]=rbac_group_id:{id}`); repeat the param to OR across groups. Scopes the whole day series to members of the matching group(s), re-aggregated from member-level activity — org-wide seat/invite fields and the adoption rates derived from them are null on scoped rows. `rbac_group_id` accepts the tagged id (`rbac_group_...`, as emitted in responses and by the spend-limits API) or a bare group UUID, and matches users who held the group at any point during each UTC day (time-of-usage attribution). At most 100 entries.

  maxItems: 100

- `limit: optional number`

  Number of results per page (1-1000, default 100). The day series (at most 366 entries) is currently returned in full in a single page, so `limit` does not yet shorten it.

  minimum: 1, maximum: 1000

- `page: optional string`

  Opaque cursor from a previous response's `next_page` field. `next_page` is currently always null, so there is never a cursor to send.

#### Headers

- `"anthropic-version": optional string`

  The version of the Claude API you want to use.

  Read more about versioning and our version history [here](https://platform.claude.com/docs/en/api/versioning?sdk=http).

#### Returns

- `data: array of AnalyticsSingleDayActivitySummary`

  One entry per day in the requested range, ascending by date.

  - `assigned_seat_count: number or null`

    Number of seats currently assigned to members. Null when the response is scoped to an RBAC group — seat assignment is org-wide and has no per-group analogue.

  - `cowork_daily_active_user_count: number`

    Number of users with Cowork activity on the requested day

  - `cowork_monthly_active_user_count: number`

    Number of users with Cowork activity in the 30-day rolling window

  - `cowork_weekly_active_user_count: number`

    Number of users with Cowork activity in the 7-day rolling window

  - `daily_active_user_count: number`

    Number of users with token consumption on the requested day

  - `daily_adoption_rate: number or null`

    Percentage of assigned seats with activity on the requested day (`DAU / assigned_seat_count * 100`). Null when the response is scoped to an RBAC group.

  - `ending_at: string`

    End of the aggregation period (exclusive), UTC midnight in RFC 3339 format (e.g. `2026-01-16T00:00:00Z`).

    format: date-time

  - `monthly_active_user_count: number`

    Number of users with token consumption in the 30-day rolling window

  - `monthly_adoption_rate: number or null`

    Percentage of assigned seats with activity in the 30-day rolling window (`MAU / assigned_seat_count * 100`). Null when the response is scoped to an RBAC group.

  - `pending_invite_count: number or null`

    Number of pending invitations to join the organization. Null when the response is scoped to an RBAC group.

  - `starting_at: string`

    Start of the aggregation period (inclusive), UTC midnight in RFC 3339 format (e.g. `2026-01-15T00:00:00Z`).

    format: date-time

  - `weekly_active_user_count: number`

    Number of users with token consumption in the 7-day rolling window

  - `weekly_adoption_rate: number or null`

    Percentage of assigned seats with activity in the 7-day rolling window (`WAU / assigned_seat_count * 100`). Null when the response is scoped to an RBAC group.

  - `chat_cowork_unified_daily_active_user_count: optional number or null`

    Number of users with activity in Chat and Cowork unified on the requested day. Omitted from the response where Chat and Cowork unified is not available.

  - `chat_cowork_unified_monthly_active_user_count: optional number or null`

    Number of users with activity in Chat and Cowork unified in the 28-day rolling window (30 days when the request filters by `rbac_group_id`). Omitted from the response where Chat and Cowork unified is not available.

  - `chat_cowork_unified_weekly_active_user_count: optional number or null`

    Number of users with activity in Chat and Cowork unified in the 7-day rolling window. Omitted from the response where Chat and Cowork unified is not available.

  - `chat_daily_active_user_count: optional number or null`

    Number of users with claude.ai (chat) activity on the requested day. Omitted from the response while the per-product breakdown is not enabled for this organization.

  - `chat_monthly_active_user_count: optional number or null`

    Number of users with claude.ai (chat) activity in the 30-day rolling window. Omitted from the response while the per-product breakdown is not enabled for this organization.

  - `chat_weekly_active_user_count: optional number or null`

    Number of users with claude.ai (chat) activity in the 7-day rolling window. Omitted from the response while the per-product breakdown is not enabled for this organization.

  - `claude_code_daily_active_user_count: optional number or null`

    Number of users with Claude Code activity on the requested day. Omitted from the response while the per-product breakdown is not enabled for this organization.

  - `claude_code_monthly_active_user_count: optional number or null`

    Number of users with Claude Code activity in the 30-day rolling window. Omitted from the response while the per-product breakdown is not enabled for this organization.

  - `claude_code_weekly_active_user_count: optional number or null`

    Number of users with Claude Code activity in the 7-day rolling window. Omitted from the response while the per-product breakdown is not enabled for this organization.

  - `claude_design_daily_active_user_count: optional number or null`

    Number of users with Claude Design activity on the requested day. Omitted from the response while the per-product breakdown is not enabled for this organization.

  - `claude_design_monthly_active_user_count: optional number or null`

    Number of users with Claude Design activity in the 30-day rolling window. Omitted from the response while the per-product breakdown is not enabled for this organization.

  - `claude_design_weekly_active_user_count: optional number or null`

    Number of users with Claude Design activity in the 7-day rolling window. Omitted from the response while the per-product breakdown is not enabled for this organization.

  - `claude_tag_daily_active_user_count: optional number or null`

    Number of Slack users active in Claude Tag on the requested day. Counts distinct Slack users, including users who have not linked a Claude account, so it can exceed `daily_active_user_count` and `assigned_seat_count`. Null on a day with no measured value, when Claude Tag data cannot be read for the request, and when the response is scoped to an RBAC group, because an unlinked user belongs to no group. Omitted from the response on deployments that do not offer Claude Tag reporting.

  - `claude_tag_monthly_active_user_count: optional number or null`

    Number of Slack users active in Claude Tag in the 28-day rolling window. Counts distinct Slack users, including users who have not linked a Claude account, so it can exceed `daily_active_user_count` and `assigned_seat_count`. Null on a day with no measured value, when Claude Tag data cannot be read for the request, and when the response is scoped to an RBAC group, because an unlinked user belongs to no group. Omitted from the response on deployments that do not offer Claude Tag reporting.

  - `claude_tag_weekly_active_user_count: optional number or null`

    Number of Slack users active in Claude Tag in the 7-day rolling window. Counts distinct Slack users, including users who have not linked a Claude account, so it can exceed `daily_active_user_count` and `assigned_seat_count`. Null on a day with no measured value, when Claude Tag data cannot be read for the request, and when the response is scoped to an RBAC group, because an unlinked user belongs to no group. Omitted from the response on deployments that do not offer Claude Tag reporting.

  - `office_agent_daily_active_user_count: optional number or null`

    Number of users with Claude in Office activity on the requested day. Omitted from the response while the per-product breakdown is not enabled for this organization.

  - `office_agent_monthly_active_user_count: optional number or null`

    Number of users with Claude in Office activity in the 30-day rolling window. Omitted from the response while the per-product breakdown is not enabled for this organization.

  - `office_agent_weekly_active_user_count: optional number or null`

    Number of users with Claude in Office activity in the 7-day rolling window. Omitted from the response while the per-product breakdown is not enabled for this organization.

  - `science_daily_active_user_count: optional number or null`

    Number of users with Claude Science activity on the requested day. Omitted from the response while the per-product breakdown is not enabled for this organization.

  - `science_entitled_user_count: optional number or null`

    Number of users with a Claude Science seat entitlement (per-seat RBAC) at the time of the daily snapshot. The funnel top; independent of the org-level Claude Science toggle. Null when the response is scoped to an RBAC group — entitlement is org-wide and has no per-group analogue. Omitted from the response while the per-product breakdown is not enabled for this organization.

  - `science_monthly_active_user_count: optional number or null`

    Number of users with Claude Science activity in the 30-day rolling window. Omitted from the response while the per-product breakdown is not enabled for this organization.

  - `science_weekly_active_user_count: optional number or null`

    Number of users with Claude Science activity in the 7-day rolling window. Omitted from the response while the per-product breakdown is not enabled for this organization.

- `next_page: string or null`

  Opaque cursor for the next page, or null if no more results. Currently always null: the day series is returned in full.

#### Example

```bash
curl -G https://api.anthropic.com/v1/organizations/analytics/summaries \
    -H 'anthropic-version: 2026-10-21' \
    -H "Authorization: Bearer $ANTHROPIC_API_KEY" \
    -d 'starting_date=2026-09-01'
```

##### Response (200)

```json
{
  "data": [
    {
      "assigned_seat_count": 0,
      "cowork_daily_active_user_count": 0,
      "cowork_monthly_active_user_count": 0,
      "cowork_weekly_active_user_count": 0,
      "daily_active_user_count": 0,
      "daily_adoption_rate": 0,
      "ending_at": "2019-12-27T18:11:19.117Z",
      "monthly_active_user_count": 0,
      "monthly_adoption_rate": 0,
      "pending_invite_count": 0,
      "starting_at": "2019-12-27T18:11:19.117Z",
      "weekly_active_user_count": 0,
      "weekly_adoption_rate": 0,
      "chat_cowork_unified_daily_active_user_count": 0,
      "chat_cowork_unified_monthly_active_user_count": 0,
      "chat_cowork_unified_weekly_active_user_count": 0,
      "chat_daily_active_user_count": 0,
      "chat_monthly_active_user_count": 0,
      "chat_weekly_active_user_count": 0,
      "claude_code_daily_active_user_count": 0,
      "claude_code_monthly_active_user_count": 0,
      "claude_code_weekly_active_user_count": 0,
      "claude_design_daily_active_user_count": 0,
      "claude_design_monthly_active_user_count": 0,
      "claude_design_weekly_active_user_count": 0,
      "claude_tag_daily_active_user_count": 0,
      "claude_tag_monthly_active_user_count": 0,
      "claude_tag_weekly_active_user_count": 0,
      "office_agent_daily_active_user_count": 0,
      "office_agent_monthly_active_user_count": 0,
      "office_agent_weekly_active_user_count": 0,
      "science_daily_active_user_count": 0,
      "science_entitled_user_count": 0,
      "science_monthly_active_user_count": 0,
      "science_weekly_active_user_count": 0
    }
  ],
  "next_page": "next_page"
}
```

## Analytics › Users

### List User Activity

**GET** `/v1/organizations/analytics/users`

Get per-user activity for a given day, with cursor-based pagination.

Returns activity metrics for each user in the organization, sorted by email
address. Use `group_by[]` for per-RBAC-group aggregates, or `filter[]` to
scope results to specific members, groups, or a chat project. Available
to organizations on a Claude Enterprise plan. Requires an API key with
the `read:analytics` scope.

#### Query parameters

- `date: optional string`

  UTC date in YYYY-MM-DD format. The day to get user activity for. Data is typically available with a 1-day lag (varies by query; the error for a too-recent date names the latest available day) and may be revised by a few percent over the following days. No earlier than 2026-01-01.

  format: date

- `ending_date: optional string`

  UTC date in YYYY-MM-DD format. End of the date range (exclusive); only valid with `starting_date`. Data is typically available with a 1-day lag (varies by query; the error for a too-recent date names the latest available day), so this can be at most today — which is also the default when omitted, resolved once when the first page is served and reused for the rest of the pagination sequence. At most 366 days after `starting_date`.

  format: date

- `"filter[]": optional array of string`

  Filters as `dimension:value`, e.g. `filter[]=rbac_group_id:{id}`. Repeat the param for OR within a dimension and across dimensions for AND. Supported dimensions on this endpoint: `project_id`, `rbac_group_id`, `user_id`. Value forms: `project_id` takes a tagged project id (`claude_proj_...`); `rbac_group_id` takes the tagged id (`rbac_group_...`, as emitted in responses and by the spend-limits API) or a bare group UUID, and matches users who held the group at any point during each covered UTC day (time-of-usage attribution); `user_id` takes a tagged user id (`user_...`), as emitted in responses. An unsupported dimension returns 400. At most 100 entries. A `project_id` filter limits each member's row to their claude.ai chat activity in that project and cannot be combined with `group_by[]` or an `rbac_group_id` filter. On these rows, every count in `chat_cowork_unified_metrics.sessions` is 0, because sessions are not measured per project. On any day a member sent a chat message in Chat and Cowork unified, all of that member's project activity for the day is counted in `chat_cowork_unified_metrics.chat` instead of `chat_metrics`.

  maxItems: 100

- `"group_by[]": optional array of AnalyticsUserGroupBy`

  Dimensions to break results out by (e.g. `group_by[]=rbac_group_id`). Supported on this endpoint: `rbac_group_id`. Rows are already per-member, so the one supported grouping aggregates them per RBAC group instead. Grouped rows carry the requested dimension values as additional fields and paginate like ungrouped responses via `next_page`; an unsupported dimension returns 400. `rbac_group_id` attributes a user to every group they held at any point during each covered UTC day, so grouped rows are not an exclusive partition and can sum above org-level totals. At most 100 entries.

  maxItems: 100

- `limit: optional number`

  Number of results per page (1-1000, default 100).

  minimum: 1, maximum: 1000

- `order: optional AnalyticsOrder`

  Sort direction: `asc` or `desc`. Defaults to `asc` for the endpoint's sort column and to `desc` when `order_by` names a metric (a top-N ranking). Applies to `order_by`, or to the endpoint's default sort field when `order_by` is omitted.

  - `"asc"`

  - `"desc"`

- `order_by: optional string`

  Sort field. Supported on this endpoint: `email_address`, `chat_cowork_unified_metrics.chat.message_count`, `chat_cowork_unified_metrics.sessions.action_count`, `chat_cowork_unified_metrics.sessions.artifacts_created_count`, `chat_cowork_unified_metrics.sessions.file_edit_count`, `chat_cowork_unified_metrics.sessions.message_count`, `chat_metrics.distinct_skills_used_count`, `chat_metrics.message_count`, `claude_code_metrics.core_metrics.artifacts_created_count`, `claude_code_metrics.core_metrics.commit_count`, `claude_code_metrics.core_metrics.distinct_session_count`, `claude_code_metrics.core_metrics.lines_of_code.added_count`, `claude_code_metrics.core_metrics.lines_of_code.removed_count`, `claude_code_metrics.core_metrics.pull_request_count`, `cowork_metrics.action_count`, `cowork_metrics.artifacts_created_count`, `cowork_metrics.distinct_connectors_used_count`, `cowork_metrics.distinct_plugins_used_count`, `cowork_metrics.distinct_session_count`, `cowork_metrics.file_edit_count`, `cowork_metrics.message_count`, `design_metrics.distinct_projects_used_count`, `design_metrics.distinct_session_count`, `design_metrics.message_count`, `last_activity_date`, `office_metrics.excel.distinct_session_count`, `office_metrics.excel.message_count`, `office_metrics.outlook.distinct_session_count`, `office_metrics.outlook.message_count`, `office_metrics.powerpoint.distinct_session_count`, `office_metrics.powerpoint.message_count`, `office_metrics.word.distinct_session_count`, `office_metrics.word.message_count`, `web_search_count`. An unsupported value returns 400. The default is `email_address`. Sending it, or `order` without `order_by`, returns 400 if the request also has `group_by[]`. `last_activity_date` can be used only with `starting_date`. The `chat_cowork_unified_metrics` values can be used only where Chat and Cowork unified is available. With a `project_id` filter, the only metrics supported are `chat_metrics.message_count`, `chat_cowork_unified_metrics.chat.message_count`, and `last_activity_date`.

- `page: optional string`

  Opaque cursor from a previous response's `next_page` field.

- `starting_date: optional string`

  UTC date in YYYY-MM-DD format. Start of a date range (inclusive). Enables rollup mode: one row per entity aggregated over the whole range — addable counters are summed across days, and a distinct count is never summed where summing could double-count (a field's range value is recomputed exactly over the window, approximate with typical error under 2%, null, or — for the creation-event counts, whose per-day values cannot overlap — a per-day sum that is itself exact; each field's own description says which). Use either `date` or `starting_date`, not both. Data is typically available with a 1-day lag (varies by query; the error for a too-recent date names the latest available day) and may be revised by a few percent over the following days. No earlier than 2026-01-01.

  format: date

#### Headers

- `"anthropic-version": optional string`

  The version of the Claude API you want to use.

  Read more about versioning and our version history [here](https://platform.claude.com/docs/en/api/versioning?sdk=http).

#### Returns

- `data: array of AnalyticsUserActivity`

  - `chat_metrics: AnalyticsChatMetrics`

    Claude.ai activity metrics for a single user on a given day.

    - `connectors_used_count: number`

      Number of MCP connector invocations.

    - `distinct_artifacts_created_count: number`

      Number of distinct artifacts created. Exact in date-range mode: a creation belongs to exactly one day, so the per-day counts never overlap and their sum over the window is the exact count of distinct creations in it.

    - `distinct_connectors_used_count: number or null`

      Distinct claude.ai connectors this user used. Excludes calls whose connector could not be identified and all calls from organizations with zero data retention. Approximate (typical error <2%) in date-range mode. Null on aggregated rows where a distinct count cannot be computed.

    - `distinct_conversation_count: number or null`

      Number of distinct conversations the user participated in. Approximate (typical error <2%) in date-range mode. Null on aggregated rows where a distinct count cannot be computed.

    - `distinct_files_uploaded_count: number or null`

      Number of distinct files linked to the user. This includes files they upload and images Claude's tools return while it works, but usually not files Claude delivers to them in Chat. An image or PDF uploaded to a chat while code execution and file creation is on often counts as two files. Long text pasted into Chat usually counts as one file. Approximate (typical error <2%) in date-range mode. Null on aggregated rows where a distinct count cannot be computed.

    - `distinct_projects_created_count: number`

      Number of distinct projects created. Exact in date-range mode: a creation belongs to exactly one day, so the per-day counts never overlap and their sum over the window is the exact count of distinct creations in it.

    - `distinct_projects_used_count: number or null`

      Number of distinct projects used. Approximate (typical error <2%) in date-range mode. Null on aggregated rows where a distinct count cannot be computed.

    - `distinct_shared_artifacts_viewed_count: number or null`

      Number of distinct shared artifacts the user viewed. Approximate (typical error <2%) in date-range mode. Null on aggregated rows where a distinct count cannot be computed.

    - `distinct_skills_used_count: number or null`

      Number of distinct skills used. Approximate (typical error <2%) in date-range mode. Null on aggregated rows where a distinct count cannot be computed.

    - `message_count: number`

      Number of messages sent

    - `shared_conversations_viewed_count: number`

      Number of times the user opened a shared conversation in a project

    - `thinking_message_count: number`

      Number of messages that used extended thinking

  - `claude_apps_tagged_request_count: number or null`

    Number of the user's requests to Claude models that ran under a tag, across all products. A request in a project counts if the project has a tag. Any other request counts if its chat or session has one. A recent day's count can still grow. Null if tags aren't available to the organization, the date range is over 31 days, rows are grouped, the request filters by `rbac_group_id` or `project_id`, or the counts can't be read.

  - `claude_code_metrics: AnalyticsClaudeCodeMetrics`

    Claude Code activity metrics for a single user on a given day.

    - `core_metrics: AnalyticsCoreCodeMetrics`

      Core Claude Code activity metrics for a single user on a given day.

      - `artifacts_created_count: number`

        Number of artifacts created in Claude Code sessions: an artifact counts once, on the day a session first saves it. Counted from 2026-08-17; 0 on earlier days. Exact in date-range mode: a creation belongs to exactly one day, so the per-day counts never overlap and their sum over the window is the exact count of distinct creations in it.

      - `commit_count: number`

        Number of commits made via Claude Code

      - `distinct_session_count: number or null`

        Number of distinct Claude Code sessions. On aggregated rows and in date-range mode: summed per-day distinct counts. A session essentially never spans a UTC day, so the sum is in practice the true distinct count.

      - `lines_of_code: AnalyticsLinesOfCode`

        Lines of code added and removed via Claude Code.

        - `added_count: number`

          Lines of code added

        - `removed_count: number`

          Lines of code removed

      - `pull_request_count: number`

        Number of pull requests created via Claude Code

    - `tool_actions: AnalyticsToolActions`

      Per-tool accepted/rejected counts for Claude Code file modification tools.

      - `edit_tool: AnalyticsToolActionCounts`

        Accepted/rejected counts for a single Claude Code tool type.

        - `accepted_count: number`

          Number of tool proposals accepted

        - `rejected_count: number`

          Number of tool proposals rejected

      - `multi_edit_tool: AnalyticsToolActionCounts`

        Accepted/rejected counts for a single Claude Code tool type.

      - `notebook_edit_tool: AnalyticsToolActionCounts`

        Accepted/rejected counts for a single Claude Code tool type.

      - `write_tool: AnalyticsToolActionCounts`

        Accepted/rejected counts for a single Claude Code tool type.

  - `connector_file_download_count: number or null`

    Number of completed connector file downloads by the user, into any product. File content that a connector takes or returns inside a tool call does not count, which leaves out the Google Drive, Gmail and Microsoft 365 connectors. A transfer on a day when the user had no other activity is not reported. Null if the organization has a customer-managed encryption key, on a row filtered by project, when no covered day was measured, and when the value cannot be read for the request. Counted from 2026-12-14; a date range that starts earlier covers only the days since.

  - `connector_file_upload_count: number or null`

    Number of completed connector file uploads by the user, from any product. File content that a connector takes or returns inside a tool call does not count, which leaves out the Google Drive, Gmail and Microsoft 365 connectors. A transfer on a day when the user had no other activity is not reported. Null if the organization has a customer-managed encryption key, on a row filtered by project, when no covered day was measured, and when the value cannot be read for the request. Counted from 2026-12-14; a date range that starts earlier covers only the days since.

  - `cowork_metrics: AnalyticsCoworkMetrics`

    Cowork activity metrics for a single user on a given day.

    - `action_count: number`

      Number of tool actions completed in Cowork sessions

    - `artifacts_created_count: number`

      Number of artifacts created in Cowork sessions: an artifact counts once, on the day a session first saves it. Counted from 2026-08-17; 0 on earlier days. Exact in date-range mode: a creation belongs to exactly one day, so the per-day counts never overlap and their sum over the window is the exact count of distinct creations in it.

    - `connectors_used_count: number`

      Total number of connector invocations in Cowork sessions

    - `dispatch_turn_count: number`

      Number of Dispatch (background agent) turns completed

    - `distinct_connectors_used_count: number or null`

      Number of distinct connectors used in Cowork sessions. Approximate (typical error <2%) in date-range mode. Null on aggregated rows where a distinct count cannot be computed.

    - `distinct_plugins_used_count: number or null`

      Number of distinct plugins used in Cowork sessions. Null while Cowork plugin-use metrics are not enabled for this organization. Approximate (typical error <2%) in date-range mode. Null on aggregated rows where a distinct count cannot be computed.

    - `distinct_session_count: number or null`

      Number of distinct Cowork sessions. Approximate (typical error <2%) in date-range mode. Null on aggregated rows where a distinct count cannot be computed.

    - `distinct_skills_used_count: number or null`

      Number of distinct skills used in Cowork sessions. Approximate (typical error <2%) in date-range mode. Null on aggregated rows where a distinct count cannot be computed.

    - `edit_tool_count: number or null`

      Number of successful Edit tool calls in Cowork sessions. Null while the file-edit metrics are not enabled for this organization.

    - `file_edit_count: number or null`

      Number of successful file-edit tool calls (Edit, MultiEdit, Write, NotebookEdit) in Cowork sessions. Null, never 0, while the file-edit metrics are not enabled for this organization.

    - `message_count: number`

      Number of messages sent in Cowork sessions

    - `multi_edit_tool_count: number or null`

      Number of successful MultiEdit tool calls in Cowork sessions. Null while the file-edit metrics are not enabled for this organization.

    - `notebook_edit_tool_count: number or null`

      Number of successful NotebookEdit tool calls in Cowork sessions. Null while the file-edit metrics are not enabled for this organization.

    - `plugins_used_count: number or null`

      Total number of plugin invocations in Cowork sessions. Null while Cowork plugin-use metrics are not enabled for this organization.

    - `sessions_with_file_edits_count: number or null`

      Number of distinct Cowork sessions with at least one successful file-edit tool call. Null while the file-edit metrics are not enabled for this organization. Approximate (typical error <2%) in date-range mode. Null on aggregated rows where a distinct count cannot be computed.

    - `skills_used_count: number`

      Total number of skill invocations in Cowork sessions

    - `write_tool_count: number or null`

      Number of successful Write tool calls in Cowork sessions. Null while the file-edit metrics are not enabled for this organization.

  - `design_metrics: AnalyticsDesignMetrics`

    Claude Design activity metrics for a single user on a given day.

    - `distinct_projects_created_count: number`

      Number of distinct Claude Design projects created. Exact in date-range mode: a creation belongs to exactly one day, so the per-day counts never overlap and their sum over the window is the exact count of distinct creations in it.

    - `distinct_projects_used_count: number or null`

      Number of distinct Claude Design projects the user worked in. Approximate (typical error <2%) in date-range mode. Null on aggregated rows where a distinct count cannot be computed.

    - `distinct_session_count: number or null`

      Number of distinct Claude Design sessions. Approximate (typical error <2%) in date-range mode. Null on aggregated rows where a distinct count cannot be computed.

    - `message_count: number`

      Number of messages sent in Claude Design sessions

  - `distinct_user_count: number or null`

    Number of distinct active users represented by this row. Only set for grouped rollups (`group_by[]`); null for per-user rows. In date-range mode, recomputed as an exact distinct count of the group's active members over the requested window, never a sum of per-day values.

  - `office_metrics: AnalyticsOfficeMetrics`

    Office Agent activity metrics for a single user on a given day, broken out by Office product.

    - `excel: AnalyticsOfficeProductMetrics`

      Office Agent activity metrics for a single user on a given day within one Office product.

      - `connectors_used_count: number`

        Number of MCP connector invocations

      - `distinct_connectors_used_count: number or null`

        Number of distinct MCP connectors used. Approximate (typical error <2%) in date-range mode. Null on aggregated rows where a distinct count cannot be computed.

      - `distinct_session_count: number or null`

        Number of distinct Office Agent sessions. Approximate (typical error <2%) in date-range mode. Null on aggregated rows where a distinct count cannot be computed.

      - `distinct_skills_used_count: number or null`

        Number of distinct skills used. Approximate (typical error <2%) in date-range mode. Null on aggregated rows where a distinct count cannot be computed.

      - `message_count: number`

        Number of messages sent

      - `skills_used_count: number`

        Number of skill invocations

    - `outlook: AnalyticsOfficeProductMetrics`

      Office Agent activity metrics for a single user on a given day within one Office product.

    - `powerpoint: AnalyticsOfficeProductMetrics`

      Office Agent activity metrics for a single user on a given day within one Office product.

    - `word: AnalyticsOfficeProductMetrics`

      Office Agent activity metrics for a single user on a given day within one Office product.

  - `science_metrics: AnalyticsScienceMetrics`

    Claude Science activity metrics for a single user on a given day.

    - `delegation_count: number`

      Number of delegations (handoffs to a specialized agent) in Claude Science sessions

    - `distinct_session_count: number or null`

      Number of distinct Claude Science sessions. Approximate (typical error <2%) in date-range mode. Null on aggregated rows where a distinct count cannot be computed.

    - `message_count: number`

      Number of messages sent in Claude Science sessions

    - `remote_compute_job_count: number`

      Number of remote compute jobs launched from Claude Science sessions

    - `skills_used_count: number`

      Total number of skill invocations in Claude Science sessions

  - `user: AnalyticsUser or null`

    The user this row describes. Null on rows aggregated across users.

    - `type: "user"`

      Object type. Always `user`.

      default: user

    - `id: string`

      Tagged user identifier (e.g. `user_...`)

    - `email_address: string`

      Email address of the user

  - `web_search_count: number`

    Number of web searches performed

  - `chat_cowork_unified_metrics: optional AnalyticsChatCoworkUnifiedMetrics or null`

    Activity recorded while the member had Chat and Cowork unified (Cowork's features inside claude.ai chat) turned on, split into `chat` (chat activity) and `sessions` (Cowork activity). Omitted from the response where Chat and Cowork unified is not available.

    - `chat: AnalyticsChatCoworkUnifiedChatMetrics`

      Chat activity recorded while members had Chat and Cowork unified turned
      on.

      - `connectors_used_count: number`

        Same measure as `chat_metrics.connectors_used_count`, for activity recorded while members had Chat and Cowork unified turned on.

      - `distinct_artifacts_created_count: number`

        Same measure as `chat_metrics.distinct_artifacts_created_count`, for activity recorded while members had Chat and Cowork unified turned on. Exact in date-range mode: a creation belongs to exactly one day, so the per-day counts never overlap and their sum over the window is the exact count of distinct creations in it.

      - `distinct_connectors_used_count: number or null`

        Same measure as `chat_metrics.distinct_connectors_used_count`, for activity recorded while members had Chat and Cowork unified turned on. Approximate (typical error <2%) in date-range mode. Null on aggregated rows where a distinct count cannot be computed.

      - `distinct_conversation_count: number or null`

        Number of distinct chat conversations the user participated in while they had Chat and Cowork unified turned on. A chat can be left out on a day when all its messages count in `sessions.message_count`. Approximate (typical error <2%) in date-range mode. Null on aggregated rows where a distinct count cannot be computed.

      - `distinct_files_uploaded_count: number or null`

        Number of distinct files linked to the user while they had Chat and Cowork unified turned on, such as files they upload and images Claude's tools return while it works. Unlike `chat_metrics.distinct_files_uploaded_count`, it often includes files Claude delivers to them in Chat. Long text pasted into Chat usually counts as one file. Approximate (typical error <2%) in date-range mode. Null on aggregated rows where a distinct count cannot be computed.

      - `distinct_projects_created_count: number`

        Same measure as `chat_metrics.distinct_projects_created_count`, for activity recorded while members had Chat and Cowork unified turned on. Exact in date-range mode: a creation belongs to exactly one day, so the per-day counts never overlap and their sum over the window is the exact count of distinct creations in it.

      - `distinct_projects_used_count: number or null`

        Same measure as `chat_metrics.distinct_projects_used_count`, for activity recorded while members had Chat and Cowork unified turned on. Approximate (typical error <2%) in date-range mode. Null on aggregated rows where a distinct count cannot be computed.

      - `distinct_shared_artifacts_viewed_count: number or null`

        Always null: shared-artifact views are not currently measured.

      - `distinct_skills_used_count: number or null`

        Same measure as `chat_metrics.distinct_skills_used_count`, for activity recorded while members had Chat and Cowork unified turned on. Approximate (typical error <2%) in date-range mode. Null on aggregated rows where a distinct count cannot be computed.

      - `message_count: number`

        Number of chat messages sent while members had Chat and Cowork unified
        turned on. A chat can start counting as a Cowork session, for example when
        Claude runs code or edits a file in it. Later messages in that chat can then
        count in `sessions.message_count` instead of here. So don't compare this
        count directly with `chat_metrics.message_count`.

      - `shared_conversations_viewed_count: number`

        Same measure as `chat_metrics.shared_conversations_viewed_count`, for activity recorded while members had Chat and Cowork unified turned on.

      - `thinking_message_count: number`

        Number of chat messages that used extended thinking while members had
        Chat and Cowork unified turned on. It leaves out messages that count in
        `sessions.message_count`, and `sessions` has no thinking count.

    - `sessions: AnalyticsChatCoworkUnifiedSessionsMetrics`

      Cowork session activity recorded while members had Chat and Cowork
      unified turned on.

      - `action_count: number`

        Same measure as `cowork_metrics.action_count`, for activity recorded while members had Chat and Cowork unified turned on.

      - `artifacts_created_count: number`

        Same measure as `cowork_metrics.artifacts_created_count`, for activity recorded while members had Chat and Cowork unified turned on. Exact in date-range mode: a creation belongs to exactly one day, so the per-day counts never overlap and their sum over the window is the exact count of distinct creations in it.

      - `connectors_used_count: number`

        Same measure as `cowork_metrics.connectors_used_count`, for activity recorded while members had Chat and Cowork unified turned on.

      - `dispatch_turn_count: number`

        Same measure as `cowork_metrics.dispatch_turn_count`, for activity recorded while members had Chat and Cowork unified turned on.

      - `distinct_connectors_used_count: number or null`

        Same measure as `cowork_metrics.distinct_connectors_used_count`, for activity recorded while members had Chat and Cowork unified turned on. Approximate (typical error <2%) in date-range mode. Null on aggregated rows where a distinct count cannot be computed.

      - `distinct_plugins_used_count: number or null`

        Same measure as `cowork_metrics.distinct_plugins_used_count`, for activity recorded while members had Chat and Cowork unified turned on. Approximate (typical error <2%) in date-range mode. Null on aggregated rows where a distinct count cannot be computed.

      - `distinct_session_count: number or null`

        Same measure as `cowork_metrics.distinct_session_count`, for activity recorded while members had Chat and Cowork unified turned on. Approximate (typical error <2%) in date-range mode. Null on aggregated rows where a distinct count cannot be computed.

      - `distinct_skills_used_count: number or null`

        Same measure as `cowork_metrics.distinct_skills_used_count`, for activity recorded while members had Chat and Cowork unified turned on. Approximate (typical error <2%) in date-range mode. Null on aggregated rows where a distinct count cannot be computed.

      - `edit_tool_count: number or null`

        Same measure as `cowork_metrics.edit_tool_count`, for activity recorded while members had Chat and Cowork unified turned on.

      - `file_edit_count: number or null`

        Same measure as `cowork_metrics.file_edit_count`, for activity recorded while members had Chat and Cowork unified turned on.

      - `message_count: number`

        Same measure as `cowork_metrics.message_count`, for activity recorded while members had Chat and Cowork unified turned on.

      - `multi_edit_tool_count: number or null`

        Same measure as `cowork_metrics.multi_edit_tool_count`, for activity recorded while members had Chat and Cowork unified turned on. Claude no longer has a multi-edit tool, so expect 0 when not null; each edit is now a separate Edit tool call, counted in `edit_tool_count` and `file_edit_count`.

      - `notebook_edit_tool_count: number or null`

        Same measure as `cowork_metrics.notebook_edit_tool_count`, for activity recorded while members had Chat and Cowork unified turned on.

      - `plugins_used_count: number or null`

        Same measure as `cowork_metrics.plugins_used_count`, for activity recorded while members had Chat and Cowork unified turned on.

      - `sessions_with_file_edits_count: number or null`

        Same measure as `cowork_metrics.sessions_with_file_edits_count`, for activity recorded while members had Chat and Cowork unified turned on. Approximate (typical error <2%) in date-range mode. Null on aggregated rows where a distinct count cannot be computed.

      - `skills_used_count: number`

        Same measure as `cowork_metrics.skills_used_count`, for activity recorded while members had Chat and Cowork unified turned on.

      - `write_tool_count: number or null`

        Same measure as `cowork_metrics.write_tool_count`, for activity recorded while members had Chat and Cowork unified turned on.

  - `claude_tag_metrics: optional AnalyticsClaudeTagMetrics or null`

    Claude Tag activity in Slack by a user who has linked a Claude account. Activity by Slack users who have not linked an account appears only in the `/summaries` Claude Tag counts, so these rows do not add up to those counts. Omitted from the response on deployments that do not offer Claude Tag reporting.

    - `active_day_count: number or null`

      1 on a day the user was active in Claude Tag in Slack, otherwise 0. Summed over the window in date-range mode, so it is the number of active days; on grouped rows, the total of each member's active days. Null when Claude Tag data cannot be read for the request. Otherwise, 0 on a row filtered by project, and null on any other row when no covered day was measured.

    - `active_message_count: number or null`

      Number of the user's Slack messages that made them active: @-mentions, direct messages, group direct message asks, and thread posts Claude answered. Other messages are not counted. Null when Claude Tag data cannot be read for the request. Otherwise, 0 on a row filtered by project, and null on any other row when no covered day was measured.

  - `last_activity_date: optional string or null`

    Most recent UTC day (YYYY-MM-DD) on which the user had any counted activity, within the requested window: equal to the requested `date` in single-day mode, and to the latest active day from `starting_date` (inclusive) to `ending_date` (exclusive) in date-range rollup mode — never a day earlier than the window start. On filtered requests (`filter[]`) only days matching the filter count: with `filter[]=rbac_group_id:{id}` it is the last day the user was active while a member of that group, consistent with the row's other metrics. On grouped (`group_by[]`) rows it is the latest day any member of the group was active (the requested `date` in single-day mode). Omitted from the response while last-activity reporting is not enabled for this organization.

    format: date

  - `rbac_group_id: optional string or null`

    Tagged RBAC group identifier (`rbac_group_...`), matching the spend-limits API spelling. Present only when the request grouped by `rbac_group_id`.

  - `rbac_group_name: optional string or null`

    Resolved RBAC group display name, alongside `rbac_group_id` when name resolution is available. Null if the group has been deleted or its name could not be resolved; `rbac_group_id` remains the stable key.

- `next_page: string or null`

  Opaque cursor for the next page, or null if no more results

#### Example

```bash
curl https://api.anthropic.com/v1/organizations/analytics/users \
    -H 'anthropic-version: 2026-10-21' \
    -H "Authorization: Bearer $ANTHROPIC_API_KEY"
```

##### Response (200)

```json
{
  "data": [
    {
      "chat_metrics": {
        "connectors_used_count": 0,
        "distinct_artifacts_created_count": 0,
        "distinct_connectors_used_count": 0,
        "distinct_conversation_count": 0,
        "distinct_files_uploaded_count": 0,
        "distinct_projects_created_count": 0,
        "distinct_projects_used_count": 0,
        "distinct_shared_artifacts_viewed_count": 0,
        "distinct_skills_used_count": 0,
        "message_count": 0,
        "shared_conversations_viewed_count": 0,
        "thinking_message_count": 0
      },
      "claude_apps_tagged_request_count": 0,
      "claude_code_metrics": {
        "core_metrics": {
          "artifacts_created_count": 0,
          "commit_count": 0,
          "distinct_session_count": 0,
          "lines_of_code": {
            "added_count": 0,
            "removed_count": 0
          },
          "pull_request_count": 0
        },
        "tool_actions": {
          "edit_tool": {
            "accepted_count": 0,
            "rejected_count": 0
          },
          "multi_edit_tool": {
            "accepted_count": 0,
            "rejected_count": 0
          },
          "notebook_edit_tool": {
            "accepted_count": 0,
            "rejected_count": 0
          },
          "write_tool": {
            "accepted_count": 0,
            "rejected_count": 0
          }
        }
      },
      "connector_file_download_count": 0,
      "connector_file_upload_count": 0,
      "cowork_metrics": {
        "action_count": 0,
        "artifacts_created_count": 0,
        "connectors_used_count": 0,
        "dispatch_turn_count": 0,
        "distinct_connectors_used_count": 0,
        "distinct_plugins_used_count": 0,
        "distinct_session_count": 0,
        "distinct_skills_used_count": 0,
        "edit_tool_count": 0,
        "file_edit_count": 0,
        "message_count": 0,
        "multi_edit_tool_count": 0,
        "notebook_edit_tool_count": 0,
        "plugins_used_count": 0,
        "sessions_with_file_edits_count": 0,
        "skills_used_count": 0,
        "write_tool_count": 0
      },
      "design_metrics": {
        "distinct_projects_created_count": 0,
        "distinct_projects_used_count": 0,
        "distinct_session_count": 0,
        "message_count": 0
      },
      "distinct_user_count": 0,
      "office_metrics": {
        "excel": {
          "connectors_used_count": 0,
          "distinct_connectors_used_count": 0,
          "distinct_session_count": 0,
          "distinct_skills_used_count": 0,
          "message_count": 0,
          "skills_used_count": 0
        },
        "outlook": {
          "connectors_used_count": 0,
          "distinct_connectors_used_count": 0,
          "distinct_session_count": 0,
          "distinct_skills_used_count": 0,
          "message_count": 0,
          "skills_used_count": 0
        },
        "powerpoint": {
          "connectors_used_count": 0,
          "distinct_connectors_used_count": 0,
          "distinct_session_count": 0,
          "distinct_skills_used_count": 0,
          "message_count": 0,
          "skills_used_count": 0
        },
        "word": {
          "connectors_used_count": 0,
          "distinct_connectors_used_count": 0,
          "distinct_session_count": 0,
          "distinct_skills_used_count": 0,
          "message_count": 0,
          "skills_used_count": 0
        }
      },
      "science_metrics": {
        "delegation_count": 0,
        "distinct_session_count": 0,
        "message_count": 0,
        "remote_compute_job_count": 0,
        "skills_used_count": 0
      },
      "user": {
        "id": "id",
        "email_address": "email_address",
        "type": "user"
      },
      "web_search_count": 0,
      "chat_cowork_unified_metrics": {
        "chat": {
          "connectors_used_count": 0,
          "distinct_artifacts_created_count": 0,
          "distinct_connectors_used_count": 0,
          "distinct_conversation_count": 0,
          "distinct_files_uploaded_count": 0,
          "distinct_projects_created_count": 0,
          "distinct_projects_used_count": 0,
          "distinct_shared_artifacts_viewed_count": 0,
          "distinct_skills_used_count": 0,
          "message_count": 0,
          "shared_conversations_viewed_count": 0,
          "thinking_message_count": 0
        },
        "sessions": {
          "action_count": 0,
          "artifacts_created_count": 0,
          "connectors_used_count": 0,
          "dispatch_turn_count": 0,
          "distinct_connectors_used_count": 0,
          "distinct_plugins_used_count": 0,
          "distinct_session_count": 0,
          "distinct_skills_used_count": 0,
          "edit_tool_count": 0,
          "file_edit_count": 0,
          "message_count": 0,
          "multi_edit_tool_count": 0,
          "notebook_edit_tool_count": 0,
          "plugins_used_count": 0,
          "sessions_with_file_edits_count": 0,
          "skills_used_count": 0,
          "write_tool_count": 0
        }
      },
      "claude_tag_metrics": {
        "active_day_count": 0,
        "active_message_count": 0
      },
      "last_activity_date": "2019-12-27",
      "rbac_group_id": "rbac_group_id",
      "rbac_group_name": "rbac_group_name"
    }
  ],
  "next_page": "next_page"
}
```

## Analytics › Apps › Chat › Projects

### Get Chat Project Usage

**GET** `/v1/organizations/analytics/apps/chat/projects`

Get per-project activity for a given day, with cursor-based pagination.

Returns activity metrics for each project in the organization, sorted by
project ID. Use `group_by[]` to break projects out per member or per RBAC
group, and `filter[]` to scope results; the parameter descriptions list the
supported dimensions. Available to organizations on a Claude Enterprise
plan. Requires an API key with the `read:analytics` scope.

#### Query parameters

- `date: optional string`

  UTC date in YYYY-MM-DD format. The day to get project activity for. Data is typically available with a 1-day lag (varies by query; the error for a too-recent date names the latest available day) and may be revised by a few percent over the following days. No earlier than 2026-01-01.

  format: date

- `ending_date: optional string`

  UTC date in YYYY-MM-DD format. End of the date range (exclusive); only valid with `starting_date`. Data is typically available with a 1-day lag (varies by query; the error for a too-recent date names the latest available day), so this can be at most today — which is also the default when omitted, resolved once when the first page is served and reused for the rest of the pagination sequence. At most 366 days after `starting_date`.

  format: date

- `"filter[]": optional array of string`

  Filters as `dimension:value`, e.g. `filter[]=rbac_group_id:{id}`. Repeat the param for OR within a dimension and across dimensions for AND. Supported dimensions on this endpoint: `project_id`, `rbac_group_id`, `user_id`. Value forms: `project_id` takes a tagged project id (`claude_proj_...`); `rbac_group_id` takes the tagged id (`rbac_group_...`, as emitted in responses and by the spend-limits API) or a bare group UUID, and matches users who held the group at any point during each covered UTC day (time-of-usage attribution); `user_id` takes a tagged user id (`user_...`), as emitted in responses. An unsupported dimension returns 400. At most 100 entries.

  maxItems: 100

- `"group_by[]": optional array of AnalyticsProjectGroupBy`

  Dimensions to break results out by (e.g. `group_by[]=user_id`). Supported on this endpoint: `rbac_group_id`, `user_id`. Grouped rows carry the requested dimension values as additional fields and paginate like ungrouped responses via `next_page`; an unsupported dimension returns 400. `rbac_group_id` attributes a user to every group they held at any point during each covered UTC day, so grouped rows are not an exclusive partition and can sum above org-level totals. At most 100 entries.

  maxItems: 100

  - `"rbac_group_id"`

  - `"user_id"`

- `limit: optional number`

  Number of results per page (1-1000, default 100).

  minimum: 1, maximum: 1000

- `order: optional AnalyticsOrder`

  Sort direction: `asc` or `desc`. Defaults to `asc` for the endpoint's sort column and to `desc` when `order_by` names a metric (a top-N ranking). Applies to `order_by`, or to the endpoint's default sort field when `order_by` is omitted.

  - `"asc"`

  - `"desc"`

- `order_by: optional string`

  Sort field. Supported on this endpoint: `project_id`. An unsupported value returns 400. The default is `project_id`. Sending it, or `order` without `order_by`, returns 400 if the request also has `group_by[]` or a filter on `rbac_group_id` or `user_id`.

- `page: optional string`

  Opaque cursor from a previous response's `next_page` field.

- `starting_date: optional string`

  UTC date in YYYY-MM-DD format. Start of a date range (inclusive). Enables rollup mode: one row per entity aggregated over the whole range — addable counters are summed across days, and a distinct count is never summed where summing could double-count (a field's range value is recomputed exactly over the window, approximate with typical error under 2%, null, or — for the creation-event counts, whose per-day values cannot overlap — a per-day sum that is itself exact; each field's own description says which). Use either `date` or `starting_date`, not both. Data is typically available with a 1-day lag (varies by query; the error for a too-recent date names the latest available day) and may be revised by a few percent over the following days. No earlier than 2026-01-01.

  format: date

#### Headers

- `"anthropic-version": optional string`

  The version of the Claude API you want to use.

  Read more about versioning and our version history [here](https://platform.claude.com/docs/en/api/versioning?sdk=http).

#### Returns

- `data: array of AnalyticsProjectActivity`

  - `created_at: string or null`

    Project creation timestamp in RFC 3339 format. Null if the project was deleted before attribution was recorded.

    format: date-time

  - `created_by: AnalyticsUser or null`

    User who created the project. Null if the project was deleted before attribution was recorded, or if the creator's account no longer exists.

    - `type: "user"`

      Object type. Always `user`.

      default: user

    - `id: string`

      Tagged user identifier (e.g. `user_...`)

    - `email_address: string`

      Email address of the user

  - `distinct_conversation_count: number or null`

    Number of distinct conversations in the project. Null on aggregated rows where a distinct count cannot be computed.

  - `distinct_user_count: number`

    Number of distinct users who used the project on the requested day, or, in date-range mode, over the requested window — recomputed as an exact distinct count over the window, never a sum of per-day values.

  - `message_count: number`

    Number of messages sent in the project on the requested day

  - `project_id: string`

    Tagged project identifier (e.g. `claude_proj_...`)

  - `project_name: string`

    Name of the project

  - `rbac_group_id: optional string or null`

    Tagged RBAC group identifier (`rbac_group_...`), matching the spend-limits API spelling. Present only when the request grouped by `rbac_group_id`.

  - `rbac_group_name: optional string or null`

    Resolved RBAC group display name, alongside `rbac_group_id` when name resolution is available. Null if the group has been deleted or its name could not be resolved; `rbac_group_id` remains the stable key.

  - `user_id: optional string or null`

    Tagged user identifier (e.g. `user_...`). Present only when the request grouped by `user_id`.

- `next_page: string or null`

  Opaque cursor for the next page, or null if no more results

#### Example

```bash
curl https://api.anthropic.com/v1/organizations/analytics/apps/chat/projects \
    -H 'anthropic-version: 2026-10-21' \
    -H "Authorization: Bearer $ANTHROPIC_API_KEY"
```

##### Response (200)

```json
{
  "data": [
    {
      "created_at": "2019-12-27T18:11:19.117Z",
      "created_by": {
        "id": "id",
        "email_address": "email_address",
        "type": "user"
      },
      "distinct_conversation_count": 0,
      "distinct_user_count": 0,
      "message_count": 0,
      "project_id": "project_id",
      "project_name": "project_name",
      "rbac_group_id": "rbac_group_id",
      "rbac_group_name": "rbac_group_name",
      "user_id": "user_id"
    }
  ],
  "next_page": "next_page"
}
```

## Analytics › Connectors

### Get Connector Usage

**GET** `/v1/organizations/analytics/connectors`

Get per-connector usage for a given day, with cursor-based pagination.

Returns connector usage metrics for the organization, sorted by connector
name. Connector names are normalized from their various sources — for
example, "Atlassian MCP server" and "mcp-atlassian" both appear as
"atlassian". Use `group_by[]` to break usage out per member, per RBAC
group, or per product surface, and `filter[]` to scope results; the
parameter descriptions list the supported dimensions. Available to
organizations on a Claude Enterprise plan. Requires an API key with the
`read:analytics` scope.

#### Query parameters

- `date: optional string`

  UTC date in YYYY-MM-DD format. The day to get connector usage for. Data is typically available with a 1-day lag (varies by query; the error for a too-recent date names the latest available day) and may be revised by a few percent over the following days. No earlier than 2026-01-01.

  format: date

- `ending_date: optional string`

  UTC date in YYYY-MM-DD format. End of the date range (exclusive); only valid with `starting_date`. Data is typically available with a 1-day lag (varies by query; the error for a too-recent date names the latest available day), so this can be at most today — which is also the default when omitted, resolved once when the first page is served and reused for the rest of the pagination sequence. At most 366 days after `starting_date`.

  format: date

- `"filter[]": optional array of string`

  Filters as `dimension:value`, e.g. `filter[]=rbac_group_id:{id}`. Repeat the param for OR within a dimension and across dimensions for AND. Supported dimensions on this endpoint: `connector_name`, `product`, `rbac_group_id`, `user_id`. Value forms: `connector_name` matches case-insensitively, a display name such as 'GitHub MCP' also matches its normalized stored form ('github'), and for rows whose `connector_name` is an opaque connector id the connector's display name (`connector_display_name`) also matches; `product` is one of `chat_cowork_unified`, `chat`, `claude_code`, `cowork`, or `office_agent`; `rbac_group_id` takes the tagged id (`rbac_group_...`, as emitted in responses and by the spend-limits API) or a bare group UUID, and matches users who held the group at any point during each covered UTC day (time-of-usage attribution); `user_id` takes a tagged user id (`user_...`), as emitted in responses. An unsupported dimension returns 400. At most 100 entries. `chat_cowork_unified` is accepted as a `product` value only where Chat and Cowork unified is available.

  maxItems: 100

- `"group_by[]": optional array of AnalyticsConnectorGroupBy`

  Dimensions to break results out by (e.g. `group_by[]=user_id`). Supported on this endpoint: `product`, `rbac_group_id`, `user_id`. Grouped rows carry the requested dimension values as additional fields and paginate like ungrouped responses via `next_page`; an unsupported dimension returns 400. `rbac_group_id` attributes a user to every group they held at any point during each covered UTC day, so grouped rows are not an exclusive partition and can sum above org-level totals. At most 100 entries.

  maxItems: 100

  - `"product"`

  - `"rbac_group_id"`

  - `"user_id"`

- `limit: optional number`

  Number of results per page (1-1000, default 100).

  minimum: 1, maximum: 1000

- `order: optional AnalyticsOrder`

  Sort direction: `asc` or `desc`. Defaults to `asc` for the endpoint's sort column and to `desc` when `order_by` names a metric (a top-N ranking). Applies to `order_by`, or to the endpoint's default sort field when `order_by` is omitted.

  - `"asc"`

  - `"desc"`

- `order_by: optional string`

  Sort field. Supported on this endpoint: `connector_name`, `distinct_user_count`, `read_call_count`, `unclassified_call_count`, `write_call_count`. An unsupported value returns 400. The default is `connector_name`. Sending it, or `order` without `order_by`, returns 400 if the request also has `group_by[]` or a filter on `product`, `rbac_group_id`, or `user_id`. `read_call_count`, `write_call_count`, and `unclassified_call_count` return 400 when the requested dates include a day before 2026-05-29.

- `page: optional string`

  Opaque cursor from a previous response's `next_page` field.

- `starting_date: optional string`

  UTC date in YYYY-MM-DD format. Start of a date range (inclusive). Enables rollup mode: one row per entity aggregated over the whole range — addable counters are summed across days, and a distinct count is never summed where summing could double-count (a field's range value is recomputed exactly over the window, approximate with typical error under 2%, null, or — for the creation-event counts, whose per-day values cannot overlap — a per-day sum that is itself exact; each field's own description says which). Use either `date` or `starting_date`, not both. Data is typically available with a 1-day lag (varies by query; the error for a too-recent date names the latest available day) and may be revised by a few percent over the following days. No earlier than 2026-01-01.

  format: date

#### Headers

- `"anthropic-version": optional string`

  The version of the Claude API you want to use.

  Read more about versioning and our version history [here](https://platform.claude.com/docs/en/api/versioning?sdk=http).

#### Returns

- `data: array of AnalyticsConnectorActivity`

  - `chat_metrics: AnalyticsConnectorChatMetrics`

    Claude.ai activity metrics for a single connector on a given day.

    - `distinct_conversation_connector_used_count: number or null`

      Number of distinct conversations in which the connector was used. Approximate (typical error <2%) in date-range mode. Null on aggregated rows where a distinct count cannot be computed.

  - `claude_code_metrics: AnalyticsConnectorClaudeCodeMetrics`

    Claude Code activity metrics for a single connector on a given day.

    - `distinct_session_connector_used_count: number or null`

      Number of distinct Claude Code sessions in which the connector was used. Approximate (typical error <2%) in date-range mode. Null on aggregated rows where a distinct count cannot be computed.

  - `connector_display_name: string or null`

    Human-readable display name for rows whose `connector_name` is an opaque connector id rather than a readable name, resolved at request time from the organization's connectors (including connectors that have since been removed). `connector_name` remains the row's stable key for sorting and pagination, and `filter[]=connector_name:{value}` also matches these rows by display name. Display names are not unique, and the same connector's claude.ai usage can appear under a separate row with a readable `connector_name`. Null when `connector_name` is already a readable name, when the id cannot be resolved to one of the organization's connectors, or when display-name resolution is not enabled for this organization.

  - `connector_name: string`

    Name of the connector. Some rows carry an opaque connector id here instead of a readable name; `connector_display_name` holds the resolved name for those rows.

  - `cowork_metrics: AnalyticsConnectorCoworkMetrics`

    Cowork activity metrics for a single connector on a given day.

    - `distinct_session_connector_used_count: number or null`

      Number of distinct Cowork sessions in which the connector was used. Approximate (typical error <2%) in date-range mode. Null on aggregated rows where a distinct count cannot be computed.

  - `distinct_user_count: number`

    Number of distinct users who used the connector on the requested day, or, in date-range mode, over the requested window — recomputed as an exact distinct count over the window, never a sum of per-day values.

  - `individual_auth_distinct_user_count: number or null`

    Number of distinct users whose use of this connector on the requested day ran on their own individual credential, connected through their own consent flow. Companion bucket to `managed_auth_distinct_user_count`, which carries the measurement, attribution, and null rules. Users whose requests used no stored credential count in neither bucket.

  - `managed_auth_distinct_user_count: number or null`

    Number of distinct users whose use of this connector on the requested day ran on Enterprise Managed Auth (an organization-managed credential provisioned through the organization's identity provider), read from the token record each request used. Null, never 0, when managed-auth reporting is not enabled for the organization, the value cannot be attributed to the row, no credentialed requests and no managed-token mint events (a managed credential being provisioned for a user's use of the connector) were observed that day, or the day predates 2026-07-01, the first day the backing data exists (forward-only data, no backfill). When credentialed requests or mint events were observed and attributed, both managed-auth fields populate, reporting 0 for a bucket with no users; the two counts are independent, not a partition — a user whose requests that day used both kinds of credential counts in both. Mint events carry user but not surface attribution, so they count as observed auth activity on `user_id` and `rbac_group_id` cuts — attributed to the user the credential was provisioned for — but never on a cut that references `product` (group or filter). Date-range rollup mode (`starting_date`/`ending_date`) computes both fields exactly over the window — distinct users with at least one qualifying day — when the whole window starts on or after 2026-07-01, with the null-versus-0 and mint-event rules applying with the window in place of the day; a range starting earlier reports every managed-auth field as null, never a partial-window value.

  - `office_metrics: AnalyticsConnectorOfficeMetrics`

    Office Agent activity metrics for a single connector on a given day, broken out by Office product.

    - `excel: AnalyticsConnectorOfficeProductMetrics`

      Office Agent activity metrics for a single connector on a given day within one Office product.

      - `distinct_session_connector_used_count: number or null`

        Number of distinct Office Agent sessions in which the connector was used. Approximate (typical error <2%) in date-range mode. Null on aggregated rows where a distinct count cannot be computed.

    - `outlook: AnalyticsConnectorOfficeProductMetrics`

      Office Agent activity metrics for a single connector on a given day within one Office product.

    - `powerpoint: AnalyticsConnectorOfficeProductMetrics`

      Office Agent activity metrics for a single connector on a given day within one Office product.

    - `word: AnalyticsConnectorOfficeProductMetrics`

      Office Agent activity metrics for a single connector on a given day within one Office product.

  - `read_call_count: number or null`

    Number of connector tool calls on the requested day whose trusted read-only annotation marked them read-only. Call count, not distinct users. Every call recorded on a classified surface lands in exactly one of `read_call_count`, `write_call_count`, or `unclassified_call_count`, so the three sum to the day's classified calls. Classification is forward-only per surface: claude.ai from 2026-06-01, Claude Code from 2026-05-30, Claude in Office from 2026-05-29, Cowork from 2026-06-02 (Cowork clients predating annotation forwarding land in `unclassified_call_count`). Null, never 0, when the value cannot be stated: the read/write split is not enabled for this organization, or the day predates 2026-05-29. For a date-range total, sum the per-day values, but treat a window that extends before 2026-05-29 as null rather than summing only its covered days — date-range rollup mode (`starting_date`/`ending_date`) applies both rules server-side.

  - `unclassified_call_count: number or null`

    Number of connector tool calls on the requested day with no trusted read-only annotation — the annotation is optional in the MCP spec and is discarded when connector access controls are active, so unclassified calls are common. This field shows how much of the day's classified activity the read/write split actually covers. Call count, not distinct users. One of the three call-classification buckets; see `read_call_count` for the per-surface data-start dates, null conditions, and date-range guidance.

  - `write_call_count: number or null`

    Number of connector tool calls on the requested day whose trusted read-only annotation marked them not read-only. Call count, not distinct users. One of the three call-classification buckets; see `read_call_count` for the per-surface data-start dates, null conditions, and date-range guidance.

  - `chat_cowork_unified_metrics: optional AnalyticsConnectorChatCoworkUnifiedMetrics or null`

    Connector use recorded while members had Chat and Cowork unified (Cowork's features inside claude.ai chat) turned on, split into chat conversations and Cowork sessions. A count is null in date-range mode where it cannot be computed. Omitted from the response where Chat and Cowork unified is not available.

    - `chat: AnalyticsConnectorChatCoworkUnifiedChatMetrics`

      A connector's use in chat conversations recorded while members had
      Chat and Cowork unified turned on.

      - `distinct_conversation_connector_used_count: number or null`

        Same measure as `chat_metrics.distinct_conversation_connector_used_count`, for activity recorded while members had Chat and Cowork unified turned on. Approximate (typical error <2%) in date-range mode. Null on aggregated rows where a distinct count cannot be computed.

    - `sessions: AnalyticsConnectorChatCoworkUnifiedSessionsMetrics`

      A connector's use in Cowork sessions recorded while members had
      Chat and Cowork unified turned on.

      - `distinct_session_connector_used_count: number or null`

        Same measure as `cowork_metrics.distinct_session_connector_used_count`, for activity recorded while members had Chat and Cowork unified turned on. Approximate (typical error <2%) in date-range mode. Null on aggregated rows where a distinct count cannot be computed.

  - `product: optional string or null`

    Product that produced this row's activity: one of `chat`, `claude_code`, `cowork`, `office_agent`, or `chat_cowork_unified` (Chat and Cowork unified). These are the canonical Cost & Usage product names; an `office_agent` row's per-surface breakdown is in its `office_metrics`. On `/plugins` only `cowork`, `claude_code` and `chat_cowork_unified` occur (the only surfaces with plugin attribution); on `/artifacts` only `chat`, `claude_code`, `cowork` and `chat_cowork_unified` occur (the surfaces that create artifacts); `/apps/chat/projects` does not support the product dimension (a `product` entry in `group_by[]` or `filter[]` there is rejected). Present only when the request grouped by `product`.

  - `rbac_group_id: optional string or null`

    Tagged RBAC group identifier (`rbac_group_...`), matching the spend-limits API spelling. Present only when the request grouped by `rbac_group_id`.

  - `rbac_group_name: optional string or null`

    Resolved RBAC group display name, alongside `rbac_group_id` when name resolution is available. Null if the group has been deleted or its name could not be resolved; `rbac_group_id` remains the stable key.

  - `user_id: optional string or null`

    Tagged user identifier (e.g. `user_...`). Present only when the request grouped by `user_id`.

- `next_page: string or null`

  Opaque cursor for the next page, or null if no more results

#### Example

```bash
curl https://api.anthropic.com/v1/organizations/analytics/connectors \
    -H 'anthropic-version: 2026-10-21' \
    -H "Authorization: Bearer $ANTHROPIC_API_KEY"
```

##### Response (200)

```json
{
  "data": [
    {
      "chat_metrics": {
        "distinct_conversation_connector_used_count": 0
      },
      "claude_code_metrics": {
        "distinct_session_connector_used_count": 0
      },
      "connector_display_name": "connector_display_name",
      "connector_name": "connector_name",
      "cowork_metrics": {
        "distinct_session_connector_used_count": 0
      },
      "distinct_user_count": 0,
      "individual_auth_distinct_user_count": 0,
      "managed_auth_distinct_user_count": 0,
      "office_metrics": {
        "excel": {
          "distinct_session_connector_used_count": 0
        },
        "outlook": {
          "distinct_session_connector_used_count": 0
        },
        "powerpoint": {
          "distinct_session_connector_used_count": 0
        },
        "word": {
          "distinct_session_connector_used_count": 0
        }
      },
      "read_call_count": 0,
      "unclassified_call_count": 0,
      "write_call_count": 0,
      "chat_cowork_unified_metrics": {
        "chat": {
          "distinct_conversation_connector_used_count": 0
        },
        "sessions": {
          "distinct_session_connector_used_count": 0
        }
      },
      "product": "product",
      "rbac_group_id": "rbac_group_id",
      "rbac_group_name": "rbac_group_name",
      "user_id": "user_id"
    }
  ],
  "next_page": "next_page"
}
```

## Analytics › Plugins

### Get Plugin Usage

**GET** `/v1/organizations/analytics/plugins`

Get per-plugin install + invocation usage for a given day, with pagination.

Returns plugin usage metrics for the organization across Claude Code,
Cowork, and Chat and Cowork unified (Cowork's features inside claude.ai
chat), sorted by plugin name. The `plugin_name` value `third-party` is an
aggregate bucket, not a plugin: it collects plugin activity, from any
surface, for which the reporting client did not provide a plugin name — so
an organization's own plugins can contribute both to their own named rows
and to this bucket.

The `plugin_name` value `anthropic-skills` is usually not a plugin that
members installed. It collects use of skills that the Claude desktop app
adds to some of the Cowork and Claude Code sessions it runs, such as
Anthropic's built-in skills and skills enabled on a member's account.
Skills used in chat or in cloud sessions almost never add to this row. So
it can fall even when skill use does not, for example when work moves to
chat or cloud sessions after Chat and Cowork unified is turned on.

Skill use recorded without any plugin is in no `/plugins` row.
`third-party` does not collect it, because that row is for plugins whose
name was not provided. Outside those desktop sessions, this can include
skills enabled on a member's account. Use `/skills` to track skill use.

Use `group_by[]` to break usage out per member, per RBAC group, or per
product surface, and `filter[]` to scope results; the parameter
descriptions list the supported dimensions. Requires an API key with the
`read:analytics` scope. `starting_date` / `ending_date` select
range-rollup mode like `/skills`.

#### Query parameters

- `date: optional string`

  UTC date in YYYY-MM-DD format. The day to get plugin usage for. Data is typically available with a 1-day lag (varies by query; the error for a too-recent date names the latest available day) and may be revised by a few percent over the following days. No earlier than 2026-01-01.

  format: date

- `ending_date: optional string`

  UTC date in YYYY-MM-DD format. End of the date range (exclusive); only valid with `starting_date`. Data is typically available with a 1-day lag (varies by query; the error for a too-recent date names the latest available day), so this can be at most today — which is also the default when omitted, resolved once when the first page is served and reused for the rest of the pagination sequence. At most 366 days after `starting_date`.

  format: date

- `"filter[]": optional array of string`

  Filters as `dimension:value`, e.g. `filter[]=rbac_group_id:{id}`. Repeat the param for OR within a dimension and across dimensions for AND. Supported dimensions on this endpoint: `plugin_name`, `product`, `rbac_group_id`, `user_id`. Value forms: `plugin_name` matches case-insensitively; `product` is `chat_cowork_unified`, `claude_code`, or `cowork` (the only surfaces with plugin attribution); `rbac_group_id` takes the tagged id (`rbac_group_...`, as emitted in responses and by the spend-limits API) or a bare group UUID, and matches users who held the group at any point during each covered UTC day (time-of-usage attribution); `user_id` takes a tagged user id (`user_...`), as emitted in responses. An unsupported dimension returns 400. At most 100 entries. `chat_cowork_unified` is accepted as a `product` value only where Chat and Cowork unified is available.

  maxItems: 100

- `"group_by[]": optional array of AnalyticsPluginGroupBy`

  Dimensions to break results out by (e.g. `group_by[]=user_id`). Supported on this endpoint: `product`, `rbac_group_id`, `user_id`. On this endpoint `product` takes the values `chat_cowork_unified`, `claude_code`, or `cowork` only (the surfaces with plugin attribution). Grouped rows carry the requested dimension values as additional fields and paginate like ungrouped responses via `next_page`; an unsupported dimension returns 400. `rbac_group_id` attributes a user to every group they held at any point during each covered UTC day, so grouped rows are not an exclusive partition and can sum above org-level totals. At most 100 entries.

  maxItems: 100

  - `"product"`

  - `"rbac_group_id"`

  - `"user_id"`

- `limit: optional number`

  Number of results per page (1-1000, default 100).

  minimum: 1, maximum: 1000

- `order: optional AnalyticsOrder`

  Sort direction: `asc` or `desc`. Defaults to `asc` for the endpoint's sort column and to `desc` when `order_by` names a metric (a top-N ranking). Applies to `order_by`, or to the endpoint's default sort field when `order_by` is omitted.

  - `"asc"`

  - `"desc"`

- `order_by: optional string`

  Sort field. Supported on this endpoint: `plugin_name`, `distinct_user_count`, `install_count`, `invocation_count`. An unsupported value returns 400. The default is `plugin_name`. Sending it, or `order` without `order_by`, returns 400 if the request also has `group_by[]` or a filter on `product`, `rbac_group_id`, or `user_id`.

- `page: optional string`

  Opaque cursor from a previous response's `next_page` field.

- `starting_date: optional string`

  UTC date in YYYY-MM-DD format. Start of a date range (inclusive). Enables rollup mode: one row per entity aggregated over the whole range — addable counters are summed across days, and a distinct count is never summed where summing could double-count (a field's range value is recomputed exactly over the window, approximate with typical error under 2%, null, or — for the creation-event counts, whose per-day values cannot overlap — a per-day sum that is itself exact; each field's own description says which). Use either `date` or `starting_date`, not both. Data is typically available with a 1-day lag (varies by query; the error for a too-recent date names the latest available day) and may be revised by a few percent over the following days. No earlier than 2026-01-01.

  format: date

#### Headers

- `"anthropic-version": optional string`

  The version of the Claude API you want to use.

  Read more about versioning and our version history [here](https://platform.claude.com/docs/en/api/versioning?sdk=http).

#### Returns

- `data: array of AnalyticsPluginActivity`

  - `claude_code_metrics: AnalyticsPluginClaudeCodeMetrics`

    Claude Code activity metrics for a single plugin on a given day.

    - `distinct_session_plugin_used_count: number or null`

      Number of distinct Claude Code sessions in which the plugin was invoked. Null on aggregated rows where a distinct count cannot be computed.

  - `cowork_metrics: AnalyticsPluginCoworkMetrics`

    Cowork activity metrics for a single plugin on a given day.

    - `distinct_session_plugin_used_count: number or null`

      Number of distinct Cowork sessions in which the plugin was invoked. Null on aggregated rows where a distinct count cannot be computed.

  - `distinct_user_count: number`

    Number of distinct users with recorded install or invocation activity for the plugin on the requested day (install-only users count), or, in date-range mode, over the requested window — recomputed as an exact distinct count over the window, never a sum of per-day values.

  - `install_count: number or null`

    Number of distinct users who installed the plugin on the requested day, or, in date-range mode, over the requested window — recomputed as an exact distinct count over the window, never a sum of per-day values.

  - `invocation_count: number`

    Number of plugin invocations on the requested day

  - `organization_plugin_id: string or null`

    ID of the organization's own plugin that matches this row, or null if there's no match or the ID is unknown. The Plugins API uses the same ID. Usage reported for this ID may include other plugins with the same name. A future API version will move this ID to `plugin_id`.

  - `plugin_id: string or null`

    Same as `qualified_plugin_name`. A future API version will return the plugin's ID here instead.

  - `plugin_name: string`

    Name of the plugin

  - `qualified_plugin_name: string or null`

    Plugin and marketplace name (e.g. `serena@claude-plugins-official`). Null if it isn't known.

  - `chat_cowork_unified_metrics: optional AnalyticsPluginChatCoworkUnifiedMetrics or null`

    Plugin use recorded while members had Chat and Cowork unified (Cowork's features inside claude.ai chat) turned on. A count is null in date-range mode where it cannot be computed. Omitted from the response where Chat and Cowork unified is not available.

    - `distinct_session_plugin_used_count: number or null`

      Same measure as `cowork_metrics.distinct_session_plugin_used_count`, for activity recorded while members had Chat and Cowork unified turned on. Null on aggregated rows where a distinct count cannot be computed.

  - `product: optional string or null`

    Product that produced this row's activity: one of `chat`, `claude_code`, `cowork`, `office_agent`, or `chat_cowork_unified` (Chat and Cowork unified). These are the canonical Cost & Usage product names; an `office_agent` row's per-surface breakdown is in its `office_metrics`. On `/plugins` only `cowork`, `claude_code` and `chat_cowork_unified` occur (the only surfaces with plugin attribution); on `/artifacts` only `chat`, `claude_code`, `cowork` and `chat_cowork_unified` occur (the surfaces that create artifacts); `/apps/chat/projects` does not support the product dimension (a `product` entry in `group_by[]` or `filter[]` there is rejected). Present only when the request grouped by `product`.

  - `rbac_group_id: optional string or null`

    Tagged RBAC group identifier (`rbac_group_...`), matching the spend-limits API spelling. Present only when the request grouped by `rbac_group_id`.

  - `rbac_group_name: optional string or null`

    Resolved RBAC group display name, alongside `rbac_group_id` when name resolution is available. Null if the group has been deleted or its name could not be resolved; `rbac_group_id` remains the stable key.

  - `user_id: optional string or null`

    Tagged user identifier (e.g. `user_...`). Present only when the request grouped by `user_id`.

- `next_page: string or null`

  Opaque cursor for the next page, or null if no more results

#### Example

```bash
curl https://api.anthropic.com/v1/organizations/analytics/plugins \
    -H 'anthropic-version: 2026-10-21' \
    -H "Authorization: Bearer $ANTHROPIC_API_KEY"
```

##### Response (200)

```json
{
  "data": [
    {
      "claude_code_metrics": {
        "distinct_session_plugin_used_count": 0
      },
      "cowork_metrics": {
        "distinct_session_plugin_used_count": 0
      },
      "distinct_user_count": 0,
      "install_count": 0,
      "invocation_count": 0,
      "organization_plugin_id": "organization_plugin_id",
      "plugin_id": "plugin_id",
      "plugin_name": "plugin_name",
      "qualified_plugin_name": "qualified_plugin_name",
      "chat_cowork_unified_metrics": {
        "distinct_session_plugin_used_count": 0
      },
      "product": "product",
      "rbac_group_id": "rbac_group_id",
      "rbac_group_name": "rbac_group_name",
      "user_id": "user_id"
    }
  ],
  "next_page": "next_page"
}
```

## Analytics › Skills

### Get Skill Usage

**GET** `/v1/organizations/analytics/skills`

Get per-skill usage for a given day, with cursor-based pagination.

Returns skill usage metrics for the organization, sorted by skill name.
Use `group_by[]` to break usage out per member, per RBAC group, or per
product surface, and `filter[]` to scope results; the parameter
descriptions list the supported dimensions. Available to organizations
on a Claude Enterprise plan. Requires an API key with the
`read:analytics` scope.

#### Query parameters

- `date: optional string`

  UTC date in YYYY-MM-DD format. The day to get skill usage for. Data is typically available with a 1-day lag (varies by query; the error for a too-recent date names the latest available day) and may be revised by a few percent over the following days. No earlier than 2026-01-01.

  format: date

- `ending_date: optional string`

  UTC date in YYYY-MM-DD format. End of the date range (exclusive); only valid with `starting_date`. Data is typically available with a 1-day lag (varies by query; the error for a too-recent date names the latest available day), so this can be at most today — which is also the default when omitted, resolved once when the first page is served and reused for the rest of the pagination sequence. At most 366 days after `starting_date`.

  format: date

- `"filter[]": optional array of string`

  Filters as `dimension:value`, e.g. `filter[]=rbac_group_id:{id}`. Repeat the param for OR within a dimension and across dimensions for AND. Supported dimensions on this endpoint: `product`, `rbac_group_id`, `share_status`, `skill_name`, `user_id`. Value forms: `product` is one of `chat_cowork_unified`, `chat`, `claude_code`, `cowork`, or `office_agent`; `rbac_group_id` takes the tagged id (`rbac_group_...`, as emitted in responses and by the spend-limits API) or a bare group UUID, and matches users who held the group at any point during each covered UTC day (time-of-usage attribution); `share_status` is one of `organization`, `private`, or `public`; `skill_name` matches case-insensitively; `user_id` takes a tagged user id (`user_...`), as emitted in responses. An unsupported dimension returns 400. At most 100 entries. `chat_cowork_unified` is accepted as a `product` value only where Chat and Cowork unified is available.

  maxItems: 100

- `"group_by[]": optional array of AnalyticsSkillGroupBy`

  Dimensions to break results out by (e.g. `group_by[]=user_id`). Supported on this endpoint: `product`, `rbac_group_id`, `user_id`. Grouped rows carry the requested dimension values as additional fields and paginate like ungrouped responses via `next_page`; an unsupported dimension returns 400. `rbac_group_id` attributes a user to every group they held at any point during each covered UTC day, so grouped rows are not an exclusive partition and can sum above org-level totals. At most 100 entries.

  maxItems: 100

  - `"product"`

  - `"rbac_group_id"`

  - `"user_id"`

- `limit: optional number`

  Number of results per page (1-1000, default 100).

  minimum: 1, maximum: 1000

- `order: optional AnalyticsOrder`

  Sort direction: `asc` or `desc`. Defaults to `asc` for the endpoint's sort column and to `desc` when `order_by` names a metric (a top-N ranking). Applies to `order_by`, or to the endpoint's default sort field when `order_by` is omitted.

  - `"asc"`

  - `"desc"`

- `order_by: optional string`

  Sort field. Supported on this endpoint: `skill_name`, `attributed_list_price`, `distinct_user_count`, `estimated_overage_spend`, `invocation_count`. An unsupported value returns 400. The default is `skill_name`. Sending it, or `order` without `order_by`, returns 400 if the request also has `group_by[]` or a filter on `product`, `rbac_group_id`, or `user_id`.

- `page: optional string`

  Opaque cursor from a previous response's `next_page` field.

- `starting_date: optional string`

  UTC date in YYYY-MM-DD format. Start of a date range (inclusive). Enables rollup mode: one row per entity aggregated over the whole range — addable counters are summed across days, and a distinct count is never summed where summing could double-count (a field's range value is recomputed exactly over the window, approximate with typical error under 2%, null, or — for the creation-event counts, whose per-day values cannot overlap — a per-day sum that is itself exact; each field's own description says which). Use either `date` or `starting_date`, not both. Data is typically available with a 1-day lag (varies by query; the error for a too-recent date names the latest available day) and may be revised by a few percent over the following days. No earlier than 2026-01-01.

  format: date

#### Headers

- `"anthropic-version": optional string`

  The version of the Claude API you want to use.

  Read more about versioning and our version history [here](https://platform.claude.com/docs/en/api/versioning?sdk=http).

#### Returns

- `data: array of AnalyticsSkillActivity`

  - `attributed_list_price: string or null`

    List-price (rate-card) value of the member requests attributed to this skill, as a decimal string in the minor unit of `currency` (cents for USD), from Claude Code, Cowork, and Office Agent request-level attribution — the value of requests that involved the skill, not the skill's incremental cost. Unlike `estimated_overage_spend` this reflects usage value regardless of how it was funded — seat-covered usage counts — but it is undiscounted and does not tie to billed spend or the organization's spend reporting. claude.ai chat usage carries no request-level attribution and contributes nothing: the field is null on `chat` product rows and on `office_agent` product cuts dated before 2026-06-18 (the Office Agent attribution data-start), and on ungrouped rows it covers the Claude Code + Cowork + Office Agent share only (null when no attributable usage exists). Also null under the same conditions as `estimated_overage_spend` (spend reporting not enabled for this organization, `office_agent` product cuts before the 2026-06-18 data-start). "0" means attributable usage existed but none was attributed to this skill. Addable across days: date-range rollup mode returns the window's sum. On `group_by[]` and `filter[]` shapes both amounts can total below the ungrouped value for the same skill over the same date or range: spend attributed to a member–skill pair with no counted usage on that day is excluded from those cuts.

  - `chat_metrics: AnalyticsSkillChatMetrics`

    Claude.ai activity metrics for a single skill on a given day.

    - `distinct_conversation_skill_used_count: number or null`

      Number of distinct conversations in which the skill was used. A skill counts as used only when it is explicitly activated — the model (or the user, via the skill's slash command) invokes it, reading its instructions into context as part of that activation. Skills that are merely installed or listed as available, or whose content reaches the context without an activation (preloaded, hook-injected, or read as a plain file), are not counted. Approximate (typical error <2%) in date-range mode. Null on aggregated rows where a distinct count cannot be computed.

  - `claude_code_metrics: AnalyticsSkillClaudeCodeMetrics`

    Claude Code activity metrics for a single skill on a given day.

    - `distinct_session_skill_used_count: number or null`

      Number of distinct Claude Code sessions in which the skill was used. A skill counts as used only when it is explicitly activated — the model (or the user, via the skill's slash command) invokes it, reading its instructions into context as part of that activation. Skills that are merely installed or listed as available, or whose content reaches the context without an activation (preloaded, hook-injected, or read as a plain file), are not counted. Approximate (typical error <2%) in date-range mode. Null on aggregated rows where a distinct count cannot be computed.

  - `cowork_metrics: AnalyticsSkillCoworkMetrics`

    Cowork activity metrics for a single skill on a given day.

    - `distinct_session_skill_used_count: number or null`

      Number of distinct Cowork sessions in which the skill was used. A skill counts as used only when it is explicitly activated — the model (or the user, via the skill's slash command) invokes it, reading its instructions into context as part of that activation. Skills that are merely installed or listed as available, or whose content reaches the context without an activation (preloaded, hook-injected, or read as a plain file), are not counted. Approximate (typical error <2%) in date-range mode. Null on aggregated rows where a distinct count cannot be computed.

  - `currency: string or null`

    Currency for this row's monetary fields (`estimated_overage_spend` and `attributed_list_price`), as an uppercase ISO-4217 code. Always "USD" when either amount is populated; null whenever both amounts are null.

  - `distinct_user_count: number`

    Number of distinct users who used the skill on the requested day, or, in date-range mode, over the requested window — recomputed as an exact distinct count over the window, never a sum of per-day values. A skill counts as used only when it is explicitly activated — the model (or the user, via the skill's slash command) invokes it, reading its instructions into context as part of that activation. Skills that are merely installed or listed as available, or whose content reaches the context without an activation (preloaded, hook-injected, or read as a plain file), are not counted.

  - `enable_count: number or null`

    Distinct accounts that enabled this skill on the requested day (claude.ai only — the skill analog of plugin `install_count`). The count is org-wide: null when enable reporting is not enabled for this organization, or when the request scopes to `user_id` / `rbac_group_id` / `product` via `group_by[]` or `filter[]` (an org-wide count would be misleading on per-cut rows). A distinct count, not an event count: summing across days double-counts members who enable the skill on more than one day, so it is also null in date-range rollup mode (`starting_date`/`ending_date`).

  - `estimated_overage_spend: string or null`

    Estimated overage spend attributed to this skill, as a decimal string in the minor unit of `currency` (cents for USD; "1250" is $12.50, fractional cents possible) — an allocation of each member's daily post-discount, pre-credit metered overage spend (the same cost basis as the organization's spend reporting and the Cost & Usage API, so per-skill figures are directly comparable; spend with no skill attribution — including any member-day without skill invocations — is not represented, so skill rows sum to at most those totals) across the skills the member used. Overage only: usage covered by included seat allowances bills nothing and allocates $0 here — see `attributed_list_price` for the funding-independent usage-value companion. Claude Code, Cowork, and Office Agent spend use request-level skill attribution; claude.ai chat spend is approximated proportionally to skill-invoking messages. An estimate, not a billing number — and the cost of the requests/messages that involved the skill, not the skill's incremental cost (the same request would still have cost something without the skill active). "0" means no overage spend was attributed; null when spend reporting is not enabled for this organization, on `office_agent` product cuts dated before 2026-06-18 (the Office Agent attribution data-start). Addable across days: date-range rollup mode (`starting_date`/`ending_date`) returns the window's sum. With `group_by[]=user_id` each row carries the user's own attributed spend. On `group_by[]` and `filter[]` shapes both amounts can total below the ungrouped value for the same skill over the same date or range: spend attributed to a member–skill pair with no counted usage on that day is excluded from those cuts.

  - `invocation_count: number or null`

    Total number of times this skill was invoked on the requested day (the skill analog of plugin `invocation_count`). Unlike `distinct_user_count` — which answers '\# of users' — this is the true '# of uses'. A skill counts as used only when it is explicitly activated — the model (or the user, via the skill's slash command) invokes it, reading its instructions into context as part of that activation. Skills that are merely installed or listed as available, or whose content reaches the context without an activation (preloaded, hook-injected, or read as a plain file), are not counted. Null when invocation reporting is not enabled for this organization. Sum across a date range for total uses in the window — date-range rollup mode (`starting_date`/`ending_date`) returns this sum directly.

  - `office_metrics: AnalyticsSkillOfficeMetrics`

    Office Agent activity metrics for a single skill on a given day, broken out by Office product.

    - `excel: AnalyticsSkillOfficeProductMetrics`

      Office Agent activity metrics for a single skill on a given day within one Office product.

      - `distinct_session_skill_used_count: number or null`

        Number of distinct Office Agent sessions in which the skill was used. A skill counts as used only when it is explicitly activated — the model (or the user, via the skill's slash command) invokes it, reading its instructions into context as part of that activation. Skills that are merely installed or listed as available, or whose content reaches the context without an activation (preloaded, hook-injected, or read as a plain file), are not counted. Approximate (typical error <2%) in date-range mode. Null on aggregated rows where a distinct count cannot be computed.

    - `outlook: AnalyticsSkillOfficeProductMetrics`

      Office Agent activity metrics for a single skill on a given day within one Office product.

    - `powerpoint: AnalyticsSkillOfficeProductMetrics`

      Office Agent activity metrics for a single skill on a given day within one Office product.

    - `word: AnalyticsSkillOfficeProductMetrics`

      Office Agent activity metrics for a single skill on a given day within one Office product.

  - `plugin_id: string or null`

    ID of the plugin that the skill came from, as the Plugins API returns it. Null if that isn't known, and for Anthropic's plugins.

  - `share_status: "organization" or "private" or "public" or null`

    Skill share status (claude.ai only): one of `private`, `organization`, or `public`. Null for skills used only in Claude Code or Office (no per-skill share-status concept) and when share-status reporting is not yet available for the organization. Filterable via `filter[]=share_status:{value}`.

    - `"organization"`

    - `"private"`

    - `"public"`

  - `skill_display_name: string or null`

    Human-readable display name for rows whose `skill_name` is an opaque skill id (user/organization skill types and plugin-delivered skills, whose user-defined names usage reports generally withhold). Organization-shared skills and skills delivered by the organization's own plugins (its plugin marketplaces and its library) resolve; plugin skill names are shown without their 'plugin:' prefix. The literal 'unknown' bucket row gets a fixed 'Unknown skill' label. For a member's own skill (private or personal-plugin) it is null, except when the skill's owner used it from Claude Code or Cowork in the requested period: then it shows the name that client reported at the time. Apart from that, the names of members' own skills are not disclosed to analytics-key holders. Also null for Anthropic-provided plugin skills (not resolved), for an organization skill or plugin whose name can no longer be found (for example, one since deleted), when `skill_name` is already a display name, or when display-name resolution is not enabled for this organization.

  - `skill_name: string`

    Name of the skill

  - `chat_cowork_unified_metrics: optional AnalyticsSkillChatCoworkUnifiedMetrics or null`

    Skill use recorded while members had Chat and Cowork unified (Cowork's features inside claude.ai chat) turned on, split into chat conversations and Cowork sessions. A count is null in date-range mode where it cannot be computed. Omitted from the response where Chat and Cowork unified is not available.

    - `chat: AnalyticsSkillChatCoworkUnifiedChatMetrics`

      A skill's use in chat conversations recorded while members had
      Chat and Cowork unified turned on.

      - `distinct_conversation_skill_used_count: number or null`

        Same measure as `chat_metrics.distinct_conversation_skill_used_count`, for activity recorded while members had Chat and Cowork unified turned on. Approximate (typical error <2%) in date-range mode. Null on aggregated rows where a distinct count cannot be computed.

    - `sessions: AnalyticsSkillChatCoworkUnifiedSessionsMetrics`

      A skill's use in Cowork sessions recorded while members had Chat
      and Cowork unified turned on.

      - `distinct_session_skill_used_count: number or null`

        Same measure as `cowork_metrics.distinct_session_skill_used_count`, for activity recorded while members had Chat and Cowork unified turned on. Approximate (typical error <2%) in date-range mode. Null on aggregated rows where a distinct count cannot be computed.

  - `product: optional string or null`

    Product that produced this row's activity: one of `chat`, `claude_code`, `cowork`, `office_agent`, or `chat_cowork_unified` (Chat and Cowork unified). These are the canonical Cost & Usage product names; an `office_agent` row's per-surface breakdown is in its `office_metrics`. On `/plugins` only `cowork`, `claude_code` and `chat_cowork_unified` occur (the only surfaces with plugin attribution); on `/artifacts` only `chat`, `claude_code`, `cowork` and `chat_cowork_unified` occur (the surfaces that create artifacts); `/apps/chat/projects` does not support the product dimension (a `product` entry in `group_by[]` or `filter[]` there is rejected). Present only when the request grouped by `product`.

  - `rbac_group_id: optional string or null`

    Tagged RBAC group identifier (`rbac_group_...`), matching the spend-limits API spelling. Present only when the request grouped by `rbac_group_id`.

  - `rbac_group_name: optional string or null`

    Resolved RBAC group display name, alongside `rbac_group_id` when name resolution is available. Null if the group has been deleted or its name could not be resolved; `rbac_group_id` remains the stable key.

  - `user_id: optional string or null`

    Tagged user identifier (e.g. `user_...`). Present only when the request grouped by `user_id`.

- `next_page: string or null`

  Opaque cursor for the next page, or null if no more results

#### Example

```bash
curl https://api.anthropic.com/v1/organizations/analytics/skills \
    -H 'anthropic-version: 2026-10-21' \
    -H "Authorization: Bearer $ANTHROPIC_API_KEY"
```

##### Response (200)

```json
{
  "data": [
    {
      "attributed_list_price": "attributed_list_price",
      "chat_metrics": {
        "distinct_conversation_skill_used_count": 0
      },
      "claude_code_metrics": {
        "distinct_session_skill_used_count": 0
      },
      "cowork_metrics": {
        "distinct_session_skill_used_count": 0
      },
      "currency": "currency",
      "distinct_user_count": 0,
      "enable_count": 0,
      "estimated_overage_spend": "estimated_overage_spend",
      "invocation_count": 0,
      "office_metrics": {
        "excel": {
          "distinct_session_skill_used_count": 0
        },
        "outlook": {
          "distinct_session_skill_used_count": 0
        },
        "powerpoint": {
          "distinct_session_skill_used_count": 0
        },
        "word": {
          "distinct_session_skill_used_count": 0
        }
      },
      "plugin_id": "plugin_id",
      "share_status": "organization",
      "skill_display_name": "skill_display_name",
      "skill_name": "skill_name",
      "chat_cowork_unified_metrics": {
        "chat": {
          "distinct_conversation_skill_used_count": 0
        },
        "sessions": {
          "distinct_session_skill_used_count": 0
        }
      },
      "product": "product",
      "rbac_group_id": "rbac_group_id",
      "rbac_group_name": "rbac_group_name",
      "user_id": "user_id"
    }
  ],
  "next_page": "next_page"
}
```

## Analytics › Artifacts

### Get Artifact Activity

**GET** `/v1/organizations/analytics/artifacts`

Get artifact-creation activity for a given day, broken out by MIME type.

Returns the full (`artifact_type`, `is_shared`) cube for the organization;
`next_page` is null except for grouped queries, which paginate. The cube
can be broken out per product, per member, or per RBAC group via
`group_by[]`, and scoped via `filter[]`. Requires an API key with the
`read:analytics` scope.

#### Query parameters

- `date: string`

  UTC date in YYYY-MM-DD format. The day to get artifact activity for. Data is typically available with a 1-day lag (varies by query; the error for a too-recent date names the latest available day) and may be revised by a few percent over the following days. No earlier than 2026-01-01.

  format: date

- `"filter[]": optional array of string`

  Filters as `dimension:value`, e.g. `filter[]=rbac_group_id:{id}`. Repeat the param for OR within a dimension and across dimensions for AND. Supported dimensions on this endpoint: `artifact_type`, `is_shared`, `product`, `rbac_group_id`, `user_id`. Value forms: `artifact_type` is a canonical artifact MIME type (e.g. `text/markdown`) or `other`; `is_shared` is `true` or `false`; `product` is `chat_cowork_unified`, `chat`, `claude_code`, or `cowork` (the surfaces that create artifacts); `rbac_group_id` takes the tagged id (`rbac_group_...`, as emitted in responses and by the spend-limits API) or a bare group UUID, and matches users who held the group at any point during each covered UTC day (time-of-usage attribution); `user_id` takes a tagged user id (`user_...`), as emitted in responses. An unsupported dimension returns 400. At most 100 entries. `chat_cowork_unified` is accepted as a `product` value only where Chat and Cowork unified is available.

  maxItems: 100

- `"group_by[]": optional array of AnalyticsArtifactGroupBy`

  Dimensions to break results out by: `product`, `user_id` and/or `rbac_group_id`. The ungrouped artifact-type cube is finite and returned in full; grouped queries multiply the cube and paginate via `next_page`. `product` takes the values `chat_cowork_unified`, `chat`, `claude_code`, or `cowork` (the surfaces that create artifacts). `rbac_group_id` attributes a user to every group they held at any point during the requested UTC day, so grouped rows are not an exclusive partition. At most 100 entries.

  maxItems: 100

  - `"product"`

  - `"rbac_group_id"`

  - `"user_id"`

- `limit: optional number`

  Maximum rows to return (1-1000, default 100). The ungrouped artifact-type cube is finite and returned in full; `limit` is the page size only when `group_by[]` multiplies the cube.

  minimum: 1, maximum: 1000

- `page: optional string`

  Opaque cursor from a previous response's `next_page` field. Only valid with `group_by[]` — the ungrouped cube is never paginated.

#### Headers

- `"anthropic-version": optional string`

  The version of the Claude API you want to use.

  Read more about versioning and our version history [here](https://platform.claude.com/docs/en/api/versioning?sdk=http).

#### Returns

- `data: array of AnalyticsArtifactActivity`

  - `artifact_type: string`

    Canonical artifact MIME type (e.g. `text/markdown`, `application/vnd.ant.react`, `image/svg+xml`), or `other`. Claude Code and Cowork artifacts report as `text/html`.

  - `artifacts_created_count: number`

    Number of artifacts created in this bucket on the requested day

  - `distinct_user_count: number`

    Number of distinct users who created artifacts in this bucket on the requested day

  - `is_shared: boolean`

    Whether the artifacts in this bucket have ever been shared (a Claude Code / Cowork artifact is shared once anyone beyond its creator may open it: named members, the whole organization, or anyone with the link).

  - `published_artifacts_created_count: number`

    Number of those artifacts that have been published (for Claude Code / Cowork artifacts: open to anyone with the link); never exceeds `artifacts_created_count`

  - `product: optional string or null`

    Product that produced this row's activity: one of `chat`, `claude_code`, `cowork`, `office_agent`, or `chat_cowork_unified` (Chat and Cowork unified). These are the canonical Cost & Usage product names; an `office_agent` row's per-surface breakdown is in its `office_metrics`. On `/plugins` only `cowork`, `claude_code` and `chat_cowork_unified` occur (the only surfaces with plugin attribution); on `/artifacts` only `chat`, `claude_code`, `cowork` and `chat_cowork_unified` occur (the surfaces that create artifacts); `/apps/chat/projects` does not support the product dimension (a `product` entry in `group_by[]` or `filter[]` there is rejected). Present only when the request grouped by `product`.

  - `rbac_group_id: optional string or null`

    Tagged RBAC group identifier (`rbac_group_...`), matching the spend-limits API spelling. Present only when the request grouped by `rbac_group_id`.

  - `rbac_group_name: optional string or null`

    Resolved RBAC group display name, alongside `rbac_group_id` when name resolution is available. Null if the group has been deleted or its name could not be resolved; `rbac_group_id` remains the stable key.

  - `user_id: optional string or null`

    Tagged user identifier (e.g. `user_...`). Present only when the request grouped by `user_id`.

- `next_page: string or null`

  Cursor for the next page of a grouped query; always null for the ungrouped artifact-type cube, which is returned in full.

#### Example

```bash
curl -G https://api.anthropic.com/v1/organizations/analytics/artifacts \
    -H 'anthropic-version: 2026-10-21' \
    -H "Authorization: Bearer $ANTHROPIC_API_KEY" \
    -d 'date=2026-09-01'
```

##### Response (200)

```json
{
  "data": [
    {
      "artifact_type": "artifact_type",
      "artifacts_created_count": 0,
      "distinct_user_count": 0,
      "is_shared": true,
      "published_artifacts_created_count": 0,
      "product": "product",
      "rbac_group_id": "rbac_group_id",
      "rbac_group_name": "rbac_group_name",
      "user_id": "user_id"
    }
  ],
  "next_page": "next_page"
}
```