---
title: API Keys
url: https://platform.claude.com/docs/en/api/organization/api_keys
---

# API Keys

## List API Keys

**GET** `/v1/organizations/api_keys`

List API Keys

### Query parameters

- `after_id: optional string`

  ID of the object to use as a cursor for pagination. When provided, returns the page of results immediately after this object.

- `before_id: optional string`

  ID of the object to use as a cursor for pagination. When provided, returns the page of results immediately before this object.

- `created_by_user_id: optional string`

  Filter by the ID of the User who created the object.

- `"key_types[]": optional array of APIKeyType`

  Filter by type of API key. Admin API keys are listed only if you ask for them.

  - `"legacy_admin"`

  - `"legacy_workspace"`

  - `"service_account"`

  - `"user"`

- `limit: optional number`

  Number of items to return per page.

  Defaults to `20`. Ranges from `1` to `1000`.

  default: 20, minimum: 1, maximum: 1000

- `"principal_ids[]": optional array of string`

  Filter by the ID of the user or service account that the API key acts as.
  An empty value matches the API keys that act as neither.

- `status: optional "active" or "archived" or "expired" or "inactive"`

  Filter by API key status.

  - `"active"`

  - `"archived"`

  - `"expired"`

  - `"inactive"`

- `workspace_id: optional string`

  Filter by Workspace ID.

### Headers

- `"anthropic-version": optional string`

  The version of the Claude API you want to use.

  Read more about versioning and our version history [here](https://platform.claude.com/docs/en/api/versioning?sdk=http).

### Returns

- `data: array of APIKey`

  - `type: "api_key"`

    Object type.

    For API Keys, this is always `"api_key"`.

    default: api_key

  - `id: string`

    ID of the API key.

  - `created_at: string`

    RFC 3339 datetime string indicating when the API Key was created.

    format: date-time

  - `created_by: APIKeyCreatedBy or null`

    The ID and type of the actor that created the API key, or `null` when the
    creator is not recorded (legacy, workload-identity-federated, or
    system-created keys).

    - `type: "service_account" or "user"`

      Type of the actor that created the object.

      - `"service_account"`

      - `"user"`

    - `id: string`

      ID of the actor that created the object.

  - `expires_at: string or null`

    RFC 3339 datetime string indicating when the API Key expires, or `null` if it never expires.

    format: date-time

  - `key_type: APIKeyType`

    Type of the API key.

    - `"user"` or `"service_account"`: acts as the user or service account in `principal`.
    - `"legacy_workspace"`: has a Workspace and no `principal`.
    - `"legacy_admin"`: an Admin API key, which has no Workspace and no `principal`.

    No type will ever need more data, because `principal` and `scope` hold it.

    - `"legacy_admin"`

    - `"legacy_workspace"`

    - `"service_account"`

    - `"user"`

  - `name: string`

    Name of the API key.

  - `partial_key_hint: string or null`

    Partially redacted hint for the API key.

  - `principal: APIKeyUserActor or APIKeyServiceAccountActor or null`

    The principal the API key acts as (a User or a Service Account), or `null` if the API key is not bound to a principal.

    - `APIKeyUserActor object`

      - `type: "user_actor"`

        Principal type. Always `"user_actor"` for a User.

        default: user_actor

      - `user_id: string`

        ID of the User the API key acts as.

    - `APIKeyServiceAccountActor object`

      - `type: "service_account_actor"`

        Principal type. Always `"service_account_actor"` for a Service Account.

        default: service_account_actor

      - `service_account_id: string`

        ID of the Service Account the API key acts as.

  - `scope: APIKeyOrganizationScope or APIKeyWorkspaceScope`

    Where the API key belongs: its Workspace (`{"type": "workspace", "workspace_id": "wrkspc_..."}`, with the Workspace's real ID even when it is the organization's default Workspace), or the organization (`{"type": "organization"}`) for an Admin API key or a principal-bound API key that has no Workspace.

    - `APIKeyOrganizationScope object`

      - `type: "organization"`

        Scope type. Always `"organization"`: the API key has no Workspace. Only a principal-bound API key or an Admin API key can have this scope.

        default: organization

    - `APIKeyWorkspaceScope object`

      - `type: "workspace"`

        Scope type. Always `"workspace"`: the API key belongs to one Workspace.

        default: workspace

      - `workspace_id: string`

        ID of the Workspace the API key belongs to, including when it is the organization's default Workspace.

  - `status: "active" or "archived" or "expired" or "inactive"`

    Status of the API key.

    - `"active"`

    - `"archived"`

    - `"expired"`

    - `"inactive"`

- `first_id: string or null`

  First ID in the `data` list. Can be used as the `before_id` for the previous page.

- `has_more: boolean`

  Indicates if there are more results in the requested page direction.

- `last_id: string or null`

  Last ID in the `data` list. Can be used as the `after_id` for the next page.

### Example

```bash
curl https://api.anthropic.com/v1/organizations/api_keys \
    -H 'anthropic-version: 2026-10-21' \
    -H "Authorization: Bearer $ANTHROPIC_API_KEY"
```

#### Response (200)

```json
{
  "data": [
    {
      "id": "apikey_01BcDeFgHjKmNpQrStUvWxYz",
      "created_at": "2024-10-30T23:58:27.427722Z",
      "created_by": {
        "id": "user_01WxYzAbCdEfGhJkMnPqRsTu",
        "type": "user"
      },
      "expires_at": "2024-10-30T23:58:27.427722Z",
      "key_type": "user",
      "name": "Developer Key",
      "partial_key_hint": "sk-ant-api03-R2D...igAA",
      "principal": {
        "type": "user_actor",
        "user_id": "user_01WxYzAbCdEfGhJkMnPqRsTu"
      },
      "scope": {
        "type": "workspace",
        "workspace_id": "wrkspc_01AbCdEfGhJkLmNpQrStUvWx"
      },
      "status": "active",
      "type": "api_key"
    }
  ],
  "first_id": "first_id",
  "has_more": true,
  "last_id": "last_id"
}
```

## Retrieve API Key (Admin API)

**GET** `/v1/organizations/api_keys/{api_key_id}`

Retrieve information about a single API key in your organization, looked up by its ID. This Admin API endpoint requires an Admin API key, is intended for programmatic key management, and never returns the key's secret value. To view or create your own API keys, go to [API keys](https://platform.claude.com/keys/api-keys) in the Claude Console.

### Path parameters

- `api_key_id: string`

  ID of the API key.

### Headers

- `"anthropic-version": optional string`

  The version of the Claude API you want to use.

  Read more about versioning and our version history [here](https://platform.claude.com/docs/en/api/versioning?sdk=http).

### Returns

- `APIKey object`

  - `type: "api_key"`

    Object type.

    For API Keys, this is always `"api_key"`.

    default: api_key

  - `id: string`

    ID of the API key.

  - `created_at: string`

    RFC 3339 datetime string indicating when the API Key was created.

    format: date-time

  - `created_by: APIKeyCreatedBy or null`

    The ID and type of the actor that created the API key, or `null` when the
    creator is not recorded (legacy, workload-identity-federated, or
    system-created keys).

    - `type: "service_account" or "user"`

      Type of the actor that created the object.

      - `"service_account"`

      - `"user"`

    - `id: string`

      ID of the actor that created the object.

  - `expires_at: string or null`

    RFC 3339 datetime string indicating when the API Key expires, or `null` if it never expires.

    format: date-time

  - `key_type: APIKeyType`

    Type of the API key.

    - `"user"` or `"service_account"`: acts as the user or service account in `principal`.
    - `"legacy_workspace"`: has a Workspace and no `principal`.
    - `"legacy_admin"`: an Admin API key, which has no Workspace and no `principal`.

    No type will ever need more data, because `principal` and `scope` hold it.

    - `"legacy_admin"`

    - `"legacy_workspace"`

    - `"service_account"`

    - `"user"`

  - `name: string`

    Name of the API key.

  - `partial_key_hint: string or null`

    Partially redacted hint for the API key.

  - `principal: APIKeyUserActor or APIKeyServiceAccountActor or null`

    The principal the API key acts as (a User or a Service Account), or `null` if the API key is not bound to a principal.

    - `APIKeyUserActor object`

      - `type: "user_actor"`

        Principal type. Always `"user_actor"` for a User.

        default: user_actor

      - `user_id: string`

        ID of the User the API key acts as.

    - `APIKeyServiceAccountActor object`

      - `type: "service_account_actor"`

        Principal type. Always `"service_account_actor"` for a Service Account.

        default: service_account_actor

      - `service_account_id: string`

        ID of the Service Account the API key acts as.

  - `scope: APIKeyOrganizationScope or APIKeyWorkspaceScope`

    Where the API key belongs: its Workspace (`{"type": "workspace", "workspace_id": "wrkspc_..."}`, with the Workspace's real ID even when it is the organization's default Workspace), or the organization (`{"type": "organization"}`) for an Admin API key or a principal-bound API key that has no Workspace.

    - `APIKeyOrganizationScope object`

      - `type: "organization"`

        Scope type. Always `"organization"`: the API key has no Workspace. Only a principal-bound API key or an Admin API key can have this scope.

        default: organization

    - `APIKeyWorkspaceScope object`

      - `type: "workspace"`

        Scope type. Always `"workspace"`: the API key belongs to one Workspace.

        default: workspace

      - `workspace_id: string`

        ID of the Workspace the API key belongs to, including when it is the organization's default Workspace.

  - `status: "active" or "archived" or "expired" or "inactive"`

    Status of the API key.

    - `"active"`

    - `"archived"`

    - `"expired"`

    - `"inactive"`

### Example

```bash
curl https://api.anthropic.com/v1/organizations/api_keys/$API_KEY_ID \
    -H 'anthropic-version: 2026-10-21' \
    -H "Authorization: Bearer $ANTHROPIC_API_KEY"
```

#### Response (200)

```json
{
  "id": "apikey_01BcDeFgHjKmNpQrStUvWxYz",
  "created_at": "2024-10-30T23:58:27.427722Z",
  "created_by": {
    "id": "user_01WxYzAbCdEfGhJkMnPqRsTu",
    "type": "user"
  },
  "expires_at": "2024-10-30T23:58:27.427722Z",
  "key_type": "user",
  "name": "Developer Key",
  "partial_key_hint": "sk-ant-api03-R2D...igAA",
  "principal": {
    "type": "user_actor",
    "user_id": "user_01WxYzAbCdEfGhJkMnPqRsTu"
  },
  "scope": {
    "type": "workspace",
    "workspace_id": "wrkspc_01AbCdEfGhJkLmNpQrStUvWx"
  },
  "status": "active",
  "type": "api_key"
}
```

## Update API Key

**POST** `/v1/organizations/api_keys/{api_key_id}`

Update API Key

### Path parameters

- `api_key_id: string`

  ID of the API key.

### Headers

- `"anthropic-version": optional string`

  The version of the Claude API you want to use.

  Read more about versioning and our version history [here](https://platform.claude.com/docs/en/api/versioning?sdk=http).

### Body parameters

- `name: optional string or null`

  Name of the API key.

  minLength: 1, maxLength: 500

- `status: optional "active" or "archived" or "inactive" or null`

  Status of the API key.

  - `"active"`

  - `"archived"`

  - `"inactive"`

### Returns

- `APIKey object`

  - `type: "api_key"`

    Object type.

    For API Keys, this is always `"api_key"`.

    default: api_key

  - `id: string`

    ID of the API key.

  - `created_at: string`

    RFC 3339 datetime string indicating when the API Key was created.

    format: date-time

  - `created_by: APIKeyCreatedBy or null`

    The ID and type of the actor that created the API key, or `null` when the
    creator is not recorded (legacy, workload-identity-federated, or
    system-created keys).

    - `type: "service_account" or "user"`

      Type of the actor that created the object.

      - `"service_account"`

      - `"user"`

    - `id: string`

      ID of the actor that created the object.

  - `expires_at: string or null`

    RFC 3339 datetime string indicating when the API Key expires, or `null` if it never expires.

    format: date-time

  - `key_type: APIKeyType`

    Type of the API key.

    - `"user"` or `"service_account"`: acts as the user or service account in `principal`.
    - `"legacy_workspace"`: has a Workspace and no `principal`.
    - `"legacy_admin"`: an Admin API key, which has no Workspace and no `principal`.

    No type will ever need more data, because `principal` and `scope` hold it.

    - `"legacy_admin"`

    - `"legacy_workspace"`

    - `"service_account"`

    - `"user"`

  - `name: string`

    Name of the API key.

  - `partial_key_hint: string or null`

    Partially redacted hint for the API key.

  - `principal: APIKeyUserActor or APIKeyServiceAccountActor or null`

    The principal the API key acts as (a User or a Service Account), or `null` if the API key is not bound to a principal.

    - `APIKeyUserActor object`

      - `type: "user_actor"`

        Principal type. Always `"user_actor"` for a User.

        default: user_actor

      - `user_id: string`

        ID of the User the API key acts as.

    - `APIKeyServiceAccountActor object`

      - `type: "service_account_actor"`

        Principal type. Always `"service_account_actor"` for a Service Account.

        default: service_account_actor

      - `service_account_id: string`

        ID of the Service Account the API key acts as.

  - `scope: APIKeyOrganizationScope or APIKeyWorkspaceScope`

    Where the API key belongs: its Workspace (`{"type": "workspace", "workspace_id": "wrkspc_..."}`, with the Workspace's real ID even when it is the organization's default Workspace), or the organization (`{"type": "organization"}`) for an Admin API key or a principal-bound API key that has no Workspace.

    - `APIKeyOrganizationScope object`

      - `type: "organization"`

        Scope type. Always `"organization"`: the API key has no Workspace. Only a principal-bound API key or an Admin API key can have this scope.

        default: organization

    - `APIKeyWorkspaceScope object`

      - `type: "workspace"`

        Scope type. Always `"workspace"`: the API key belongs to one Workspace.

        default: workspace

      - `workspace_id: string`

        ID of the Workspace the API key belongs to, including when it is the organization's default Workspace.

  - `status: "active" or "archived" or "expired" or "inactive"`

    Status of the API key.

    - `"active"`

    - `"archived"`

    - `"expired"`

    - `"inactive"`

### Errors

Any method can also return the general [HTTP errors](https://platform.claude.com/docs/en/api/errors?sdk=http).

Each code below is the value of `error.details.error_code` in the response body.

- `org_api_key_limit_exceeded` (HTTP status 400)

  The organization has reached its limit of active API keys.

- `workspace_api_key_limit_exceeded` (HTTP status 400)

  The workspace has reached its limit of active API keys.

- `api_key_requester_unconfirmed` (HTTP status 403)

  The API could not confirm that this request came from your organization, so it refused a change to an API key. If you were updating an API key, the key did not change. If you were archiving a service account, it is archived, but some of its API keys are not. If you were removing a user, they are still a member, but they may be signed out and some of their API keys may be turned off. It is safe to send the same request again. If the error continues, contact Anthropic support and give them the `request_id` from this response.

- `sandbox_egress_restricted` (HTTP status 403)

  The request came from a Claude sandbox with restricted network access, which is not allowed to make this request. Send it from outside the sandbox, or from a sandbox with unrestricted network access.

### Example

```bash
curl https://api.anthropic.com/v1/organizations/api_keys/$API_KEY_ID \
    -H 'Content-Type: application/json' \
    -H 'anthropic-version: 2026-10-21' \
    -H "Authorization: Bearer $ANTHROPIC_API_KEY" \
    -d '{}'
```

#### Response (200)

```json
{
  "id": "apikey_01BcDeFgHjKmNpQrStUvWxYz",
  "created_at": "2024-10-30T23:58:27.427722Z",
  "created_by": {
    "id": "user_01WxYzAbCdEfGhJkMnPqRsTu",
    "type": "user"
  },
  "expires_at": "2024-10-30T23:58:27.427722Z",
  "key_type": "user",
  "name": "Developer Key",
  "partial_key_hint": "sk-ant-api03-R2D...igAA",
  "principal": {
    "type": "user_actor",
    "user_id": "user_01WxYzAbCdEfGhJkMnPqRsTu"
  },
  "scope": {
    "type": "workspace",
    "workspace_id": "wrkspc_01AbCdEfGhJkLmNpQrStUvWx"
  },
  "status": "active",
  "type": "api_key"
}
```

## Enable API Key

**POST** `/v1/organizations/api_keys/{api_key_id}/enable`

Turn a disabled API key back on.

Its `status` becomes `active`. An archived or expired API key can't be turned back
on, and a disabled Admin API key can be turned back on only in the Console.

### Path parameters

- `api_key_id: string`

  ID of the API key.

### Headers

- `"anthropic-version": optional string`

  The version of the Claude API you want to use.

  Read more about versioning and our version history [here](https://platform.claude.com/docs/en/api/versioning?sdk=http).

### Returns

- `APIKey object`

  - `type: "api_key"`

    Object type.

    For API Keys, this is always `"api_key"`.

    default: api_key

  - `id: string`

    ID of the API key.

  - `created_at: string`

    RFC 3339 datetime string indicating when the API Key was created.

    format: date-time

  - `created_by: APIKeyCreatedBy or null`

    The ID and type of the actor that created the API key, or `null` when the
    creator is not recorded (legacy, workload-identity-federated, or
    system-created keys).

    - `type: "service_account" or "user"`

      Type of the actor that created the object.

      - `"service_account"`

      - `"user"`

    - `id: string`

      ID of the actor that created the object.

  - `expires_at: string or null`

    RFC 3339 datetime string indicating when the API Key expires, or `null` if it never expires.

    format: date-time

  - `key_type: APIKeyType`

    Type of the API key.

    - `"user"` or `"service_account"`: acts as the user or service account in `principal`.
    - `"legacy_workspace"`: has a Workspace and no `principal`.
    - `"legacy_admin"`: an Admin API key, which has no Workspace and no `principal`.

    No type will ever need more data, because `principal` and `scope` hold it.

    - `"legacy_admin"`

    - `"legacy_workspace"`

    - `"service_account"`

    - `"user"`

  - `name: string`

    Name of the API key.

  - `partial_key_hint: string or null`

    Partially redacted hint for the API key.

  - `principal: APIKeyUserActor or APIKeyServiceAccountActor or null`

    The principal the API key acts as (a User or a Service Account), or `null` if the API key is not bound to a principal.

    - `APIKeyUserActor object`

      - `type: "user_actor"`

        Principal type. Always `"user_actor"` for a User.

        default: user_actor

      - `user_id: string`

        ID of the User the API key acts as.

    - `APIKeyServiceAccountActor object`

      - `type: "service_account_actor"`

        Principal type. Always `"service_account_actor"` for a Service Account.

        default: service_account_actor

      - `service_account_id: string`

        ID of the Service Account the API key acts as.

  - `scope: APIKeyOrganizationScope or APIKeyWorkspaceScope`

    Where the API key belongs: its Workspace (`{"type": "workspace", "workspace_id": "wrkspc_..."}`, with the Workspace's real ID even when it is the organization's default Workspace), or the organization (`{"type": "organization"}`) for an Admin API key or a principal-bound API key that has no Workspace.

    - `APIKeyOrganizationScope object`

      - `type: "organization"`

        Scope type. Always `"organization"`: the API key has no Workspace. Only a principal-bound API key or an Admin API key can have this scope.

        default: organization

    - `APIKeyWorkspaceScope object`

      - `type: "workspace"`

        Scope type. Always `"workspace"`: the API key belongs to one Workspace.

        default: workspace

      - `workspace_id: string`

        ID of the Workspace the API key belongs to, including when it is the organization's default Workspace.

  - `status: "active" or "archived" or "expired" or "inactive"`

    Status of the API key.

    - `"active"`

    - `"archived"`

    - `"expired"`

    - `"inactive"`

### Errors

Any method can also return the general [HTTP errors](https://platform.claude.com/docs/en/api/errors?sdk=http).

Each code below is the value of `error.details.error_code` in the response body.

- `org_api_key_limit_exceeded` (HTTP status 400)

  The organization has reached its limit of active API keys.

- `workspace_api_key_limit_exceeded` (HTTP status 400)

  The workspace has reached its limit of active API keys.

- `api_key_requester_unconfirmed` (HTTP status 403)

  The API could not confirm that this request came from your organization, so it refused a change to an API key. If you were updating an API key, the key did not change. If you were archiving a service account, it is archived, but some of its API keys are not. If you were removing a user, they are still a member, but they may be signed out and some of their API keys may be turned off. It is safe to send the same request again. If the error continues, contact Anthropic support and give them the `request_id` from this response.

- `sandbox_egress_restricted` (HTTP status 403)

  The request came from a Claude sandbox with restricted network access, which is not allowed to make this request. Send it from outside the sandbox, or from a sandbox with unrestricted network access.

### Example

```bash
curl https://api.anthropic.com/v1/organizations/api_keys/$API_KEY_ID/enable \
    -X POST \
    -H 'Content-Length: 0' \
    -H 'anthropic-version: 2026-10-21' \
    -H "Authorization: Bearer $ANTHROPIC_API_KEY"
```

#### Response (200)

```json
{
  "id": "apikey_01BcDeFgHjKmNpQrStUvWxYz",
  "created_at": "2024-10-30T23:58:27.427722Z",
  "created_by": {
    "id": "user_01WxYzAbCdEfGhJkMnPqRsTu",
    "type": "user"
  },
  "expires_at": "2024-10-30T23:58:27.427722Z",
  "key_type": "user",
  "name": "Developer Key",
  "partial_key_hint": "sk-ant-api03-R2D...igAA",
  "principal": {
    "type": "user_actor",
    "user_id": "user_01WxYzAbCdEfGhJkMnPqRsTu"
  },
  "scope": {
    "type": "workspace",
    "workspace_id": "wrkspc_01AbCdEfGhJkLmNpQrStUvWx"
  },
  "status": "active",
  "type": "api_key"
}
```

## Disable API Key

**POST** `/v1/organizations/api_keys/{api_key_id}/disable`

Turn an API key off until it's enabled again.

Its `status` becomes `inactive`, and requests that use it are refused.

### Path parameters

- `api_key_id: string`

  ID of the API key.

### Headers

- `"anthropic-version": optional string`

  The version of the Claude API you want to use.

  Read more about versioning and our version history [here](https://platform.claude.com/docs/en/api/versioning?sdk=http).

### Returns

- `APIKey object`

  - `type: "api_key"`

    Object type.

    For API Keys, this is always `"api_key"`.

    default: api_key

  - `id: string`

    ID of the API key.

  - `created_at: string`

    RFC 3339 datetime string indicating when the API Key was created.

    format: date-time

  - `created_by: APIKeyCreatedBy or null`

    The ID and type of the actor that created the API key, or `null` when the
    creator is not recorded (legacy, workload-identity-federated, or
    system-created keys).

    - `type: "service_account" or "user"`

      Type of the actor that created the object.

      - `"service_account"`

      - `"user"`

    - `id: string`

      ID of the actor that created the object.

  - `expires_at: string or null`

    RFC 3339 datetime string indicating when the API Key expires, or `null` if it never expires.

    format: date-time

  - `key_type: APIKeyType`

    Type of the API key.

    - `"user"` or `"service_account"`: acts as the user or service account in `principal`.
    - `"legacy_workspace"`: has a Workspace and no `principal`.
    - `"legacy_admin"`: an Admin API key, which has no Workspace and no `principal`.

    No type will ever need more data, because `principal` and `scope` hold it.

    - `"legacy_admin"`

    - `"legacy_workspace"`

    - `"service_account"`

    - `"user"`

  - `name: string`

    Name of the API key.

  - `partial_key_hint: string or null`

    Partially redacted hint for the API key.

  - `principal: APIKeyUserActor or APIKeyServiceAccountActor or null`

    The principal the API key acts as (a User or a Service Account), or `null` if the API key is not bound to a principal.

    - `APIKeyUserActor object`

      - `type: "user_actor"`

        Principal type. Always `"user_actor"` for a User.

        default: user_actor

      - `user_id: string`

        ID of the User the API key acts as.

    - `APIKeyServiceAccountActor object`

      - `type: "service_account_actor"`

        Principal type. Always `"service_account_actor"` for a Service Account.

        default: service_account_actor

      - `service_account_id: string`

        ID of the Service Account the API key acts as.

  - `scope: APIKeyOrganizationScope or APIKeyWorkspaceScope`

    Where the API key belongs: its Workspace (`{"type": "workspace", "workspace_id": "wrkspc_..."}`, with the Workspace's real ID even when it is the organization's default Workspace), or the organization (`{"type": "organization"}`) for an Admin API key or a principal-bound API key that has no Workspace.

    - `APIKeyOrganizationScope object`

      - `type: "organization"`

        Scope type. Always `"organization"`: the API key has no Workspace. Only a principal-bound API key or an Admin API key can have this scope.

        default: organization

    - `APIKeyWorkspaceScope object`

      - `type: "workspace"`

        Scope type. Always `"workspace"`: the API key belongs to one Workspace.

        default: workspace

      - `workspace_id: string`

        ID of the Workspace the API key belongs to, including when it is the organization's default Workspace.

  - `status: "active" or "archived" or "expired" or "inactive"`

    Status of the API key.

    - `"active"`

    - `"archived"`

    - `"expired"`

    - `"inactive"`

### Errors

Any method can also return the general [HTTP errors](https://platform.claude.com/docs/en/api/errors?sdk=http).

Each code below is the value of `error.details.error_code` in the response body.

- `api_key_requester_unconfirmed` (HTTP status 403)

  The API could not confirm that this request came from your organization, so it refused a change to an API key. If you were updating an API key, the key did not change. If you were archiving a service account, it is archived, but some of its API keys are not. If you were removing a user, they are still a member, but they may be signed out and some of their API keys may be turned off. It is safe to send the same request again. If the error continues, contact Anthropic support and give them the `request_id` from this response.

- `sandbox_egress_restricted` (HTTP status 403)

  The request came from a Claude sandbox with restricted network access, which is not allowed to make this request. Send it from outside the sandbox, or from a sandbox with unrestricted network access.

### Example

```bash
curl https://api.anthropic.com/v1/organizations/api_keys/$API_KEY_ID/disable \
    -X POST \
    -H 'Content-Length: 0' \
    -H 'anthropic-version: 2026-10-21' \
    -H "Authorization: Bearer $ANTHROPIC_API_KEY"
```

#### Response (200)

```json
{
  "id": "apikey_01BcDeFgHjKmNpQrStUvWxYz",
  "created_at": "2024-10-30T23:58:27.427722Z",
  "created_by": {
    "id": "user_01WxYzAbCdEfGhJkMnPqRsTu",
    "type": "user"
  },
  "expires_at": "2024-10-30T23:58:27.427722Z",
  "key_type": "user",
  "name": "Developer Key",
  "partial_key_hint": "sk-ant-api03-R2D...igAA",
  "principal": {
    "type": "user_actor",
    "user_id": "user_01WxYzAbCdEfGhJkMnPqRsTu"
  },
  "scope": {
    "type": "workspace",
    "workspace_id": "wrkspc_01AbCdEfGhJkLmNpQrStUvWx"
  },
  "status": "active",
  "type": "api_key"
}
```

## Revoke API Key

**POST** `/v1/organizations/api_keys/{api_key_id}/revoke`

Turn an API key off for good. This can't be undone.

Its `status` becomes `archived`, and requests that use it are refused. If this
returns a 5xx error, the API key might still work, so send the request again.

### Path parameters

- `api_key_id: string`

  ID of the API key.

### Headers

- `"anthropic-version": optional string`

  The version of the Claude API you want to use.

  Read more about versioning and our version history [here](https://platform.claude.com/docs/en/api/versioning?sdk=http).

### Returns

- `APIKey object`

  - `type: "api_key"`

    Object type.

    For API Keys, this is always `"api_key"`.

    default: api_key

  - `id: string`

    ID of the API key.

  - `created_at: string`

    RFC 3339 datetime string indicating when the API Key was created.

    format: date-time

  - `created_by: APIKeyCreatedBy or null`

    The ID and type of the actor that created the API key, or `null` when the
    creator is not recorded (legacy, workload-identity-federated, or
    system-created keys).

    - `type: "service_account" or "user"`

      Type of the actor that created the object.

      - `"service_account"`

      - `"user"`

    - `id: string`

      ID of the actor that created the object.

  - `expires_at: string or null`

    RFC 3339 datetime string indicating when the API Key expires, or `null` if it never expires.

    format: date-time

  - `key_type: APIKeyType`

    Type of the API key.

    - `"user"` or `"service_account"`: acts as the user or service account in `principal`.
    - `"legacy_workspace"`: has a Workspace and no `principal`.
    - `"legacy_admin"`: an Admin API key, which has no Workspace and no `principal`.

    No type will ever need more data, because `principal` and `scope` hold it.

    - `"legacy_admin"`

    - `"legacy_workspace"`

    - `"service_account"`

    - `"user"`

  - `name: string`

    Name of the API key.

  - `partial_key_hint: string or null`

    Partially redacted hint for the API key.

  - `principal: APIKeyUserActor or APIKeyServiceAccountActor or null`

    The principal the API key acts as (a User or a Service Account), or `null` if the API key is not bound to a principal.

    - `APIKeyUserActor object`

      - `type: "user_actor"`

        Principal type. Always `"user_actor"` for a User.

        default: user_actor

      - `user_id: string`

        ID of the User the API key acts as.

    - `APIKeyServiceAccountActor object`

      - `type: "service_account_actor"`

        Principal type. Always `"service_account_actor"` for a Service Account.

        default: service_account_actor

      - `service_account_id: string`

        ID of the Service Account the API key acts as.

  - `scope: APIKeyOrganizationScope or APIKeyWorkspaceScope`

    Where the API key belongs: its Workspace (`{"type": "workspace", "workspace_id": "wrkspc_..."}`, with the Workspace's real ID even when it is the organization's default Workspace), or the organization (`{"type": "organization"}`) for an Admin API key or a principal-bound API key that has no Workspace.

    - `APIKeyOrganizationScope object`

      - `type: "organization"`

        Scope type. Always `"organization"`: the API key has no Workspace. Only a principal-bound API key or an Admin API key can have this scope.

        default: organization

    - `APIKeyWorkspaceScope object`

      - `type: "workspace"`

        Scope type. Always `"workspace"`: the API key belongs to one Workspace.

        default: workspace

      - `workspace_id: string`

        ID of the Workspace the API key belongs to, including when it is the organization's default Workspace.

  - `status: "active" or "archived" or "expired" or "inactive"`

    Status of the API key.

    - `"active"`

    - `"archived"`

    - `"expired"`

    - `"inactive"`

### Errors

Any method can also return the general [HTTP errors](https://platform.claude.com/docs/en/api/errors?sdk=http).

Each code below is the value of `error.details.error_code` in the response body.

- `api_key_requester_unconfirmed` (HTTP status 403)

  The API could not confirm that this request came from your organization, so it refused a change to an API key. If you were updating an API key, the key did not change. If you were archiving a service account, it is archived, but some of its API keys are not. If you were removing a user, they are still a member, but they may be signed out and some of their API keys may be turned off. It is safe to send the same request again. If the error continues, contact Anthropic support and give them the `request_id` from this response.

- `sandbox_egress_restricted` (HTTP status 403)

  The request came from a Claude sandbox with restricted network access, which is not allowed to make this request. Send it from outside the sandbox, or from a sandbox with unrestricted network access.

### Example

```bash
curl https://api.anthropic.com/v1/organizations/api_keys/$API_KEY_ID/revoke \
    -X POST \
    -H 'Content-Length: 0' \
    -H 'anthropic-version: 2026-10-21' \
    -H "Authorization: Bearer $ANTHROPIC_API_KEY"
```

#### Response (200)

```json
{
  "id": "apikey_01BcDeFgHjKmNpQrStUvWxYz",
  "created_at": "2024-10-30T23:58:27.427722Z",
  "created_by": {
    "id": "user_01WxYzAbCdEfGhJkMnPqRsTu",
    "type": "user"
  },
  "expires_at": "2024-10-30T23:58:27.427722Z",
  "key_type": "user",
  "name": "Developer Key",
  "partial_key_hint": "sk-ant-api03-R2D...igAA",
  "principal": {
    "type": "user_actor",
    "user_id": "user_01WxYzAbCdEfGhJkMnPqRsTu"
  },
  "scope": {
    "type": "workspace",
    "workspace_id": "wrkspc_01AbCdEfGhJkLmNpQrStUvWx"
  },
  "status": "active",
  "type": "api_key"
}
```

## Domain types

### API Key

- `APIKey object`

  - `type: "api_key"`

    Object type.

    For API Keys, this is always `"api_key"`.

    default: api_key

  - `id: string`

    ID of the API key.

  - `created_at: string`

    RFC 3339 datetime string indicating when the API Key was created.

    format: date-time

  - `created_by: APIKeyCreatedBy or null`

    The ID and type of the actor that created the API key, or `null` when the
    creator is not recorded (legacy, workload-identity-federated, or
    system-created keys).

    - `type: "service_account" or "user"`

      Type of the actor that created the object.

      - `"service_account"`

      - `"user"`

    - `id: string`

      ID of the actor that created the object.

  - `expires_at: string or null`

    RFC 3339 datetime string indicating when the API Key expires, or `null` if it never expires.

    format: date-time

  - `key_type: APIKeyType`

    Type of the API key.

    - `"user"` or `"service_account"`: acts as the user or service account in `principal`.
    - `"legacy_workspace"`: has a Workspace and no `principal`.
    - `"legacy_admin"`: an Admin API key, which has no Workspace and no `principal`.

    No type will ever need more data, because `principal` and `scope` hold it.

    - `"legacy_admin"`

    - `"legacy_workspace"`

    - `"service_account"`

    - `"user"`

  - `name: string`

    Name of the API key.

  - `partial_key_hint: string or null`

    Partially redacted hint for the API key.

  - `principal: APIKeyUserActor or APIKeyServiceAccountActor or null`

    The principal the API key acts as (a User or a Service Account), or `null` if the API key is not bound to a principal.

    - `APIKeyUserActor object`

      - `type: "user_actor"`

        Principal type. Always `"user_actor"` for a User.

        default: user_actor

      - `user_id: string`

        ID of the User the API key acts as.

    - `APIKeyServiceAccountActor object`

      - `type: "service_account_actor"`

        Principal type. Always `"service_account_actor"` for a Service Account.

        default: service_account_actor

      - `service_account_id: string`

        ID of the Service Account the API key acts as.

  - `scope: APIKeyOrganizationScope or APIKeyWorkspaceScope`

    Where the API key belongs: its Workspace (`{"type": "workspace", "workspace_id": "wrkspc_..."}`, with the Workspace's real ID even when it is the organization's default Workspace), or the organization (`{"type": "organization"}`) for an Admin API key or a principal-bound API key that has no Workspace.

    - `APIKeyOrganizationScope object`

      - `type: "organization"`

        Scope type. Always `"organization"`: the API key has no Workspace. Only a principal-bound API key or an Admin API key can have this scope.

        default: organization

    - `APIKeyWorkspaceScope object`

      - `type: "workspace"`

        Scope type. Always `"workspace"`: the API key belongs to one Workspace.

        default: workspace

      - `workspace_id: string`

        ID of the Workspace the API key belongs to, including when it is the organization's default Workspace.

  - `status: "active" or "archived" or "expired" or "inactive"`

    Status of the API key.

    - `"active"`

    - `"archived"`

    - `"expired"`

    - `"inactive"`

### API Key Created By

- `APIKeyCreatedBy object`

  - `type: "service_account" or "user"`

    Type of the actor that created the object.

    - `"service_account"`

    - `"user"`

  - `id: string`

    ID of the actor that created the object.

### API Key Organization Scope

- `APIKeyOrganizationScope object`

  - `type: "organization"`

    Scope type. Always `"organization"`: the API key has no Workspace. Only a principal-bound API key or an Admin API key can have this scope.

    default: organization

### API Key Service Account Actor

- `APIKeyServiceAccountActor object`

  - `type: "service_account_actor"`

    Principal type. Always `"service_account_actor"` for a Service Account.

    default: service_account_actor

  - `service_account_id: string`

    ID of the Service Account the API key acts as.

### API Key Type

- `APIKeyType = "legacy_admin" or "legacy_workspace" or "service_account" or "user"`

  Type of an API key.

  - `"legacy_admin"`

  - `"legacy_workspace"`

  - `"service_account"`

  - `"user"`

### API Key User Actor

- `APIKeyUserActor object`

  - `type: "user_actor"`

    Principal type. Always `"user_actor"` for a User.

    default: user_actor

  - `user_id: string`

    ID of the User the API key acts as.

### API Key Workspace Scope

- `APIKeyWorkspaceScope object`

  - `type: "workspace"`

    Scope type. Always `"workspace"`: the API key belongs to one Workspace.

    default: workspace

  - `workspace_id: string`

    ID of the Workspace the API key belongs to, including when it is the organization's default Workspace.

### Org API Key Limit Exceeded Error Details

- `OrgAPIKeyLimitExceededErrorDetails object`

  - `error_code: "org_api_key_limit_exceeded"`

### Workspace API Key Limit Exceeded Error Details

- `WorkspaceAPIKeyLimitExceededErrorDetails object`

  - `error_code: "workspace_api_key_limit_exceeded"`

## Errors

### org_api_key_limit_exceeded

HTTP status 400

- `error_code: "org_api_key_limit_exceeded"`

  The organization has reached its limit of active API keys.

  - `details: OrgAPIKeyLimitExceededErrorDetails`

    - `error_code: "org_api_key_limit_exceeded"`

### workspace_api_key_limit_exceeded

HTTP status 400

- `error_code: "workspace_api_key_limit_exceeded"`

  The workspace has reached its limit of active API keys.

  - `details: WorkspaceAPIKeyLimitExceededErrorDetails`

    - `error_code: "workspace_api_key_limit_exceeded"`