---
title: Approve Spend Limit Increase Request
url: https://platform.claude.com/docs/en/api/organization/spend_limits/increase_requests/approve
---

# Approve Spend Limit Increase Request

**POST** `/v1/organizations/spend_limit_increase_requests/{spend_limit_increase_request_id}/approve`

Approve a pending spend limit increase request.

Writes a per-user spend limit at `amount` for the requester and
transitions the request to `approved`. `period` defaults to the period
the member was blocked on. Anthropic emails the requester unless
`suppress_notification` is set.

## Path parameters

- `spend_limit_increase_request_id: string`

  ID of the spend limit increase request.

## Headers

- `"anthropic-version": optional string`

  The version of the Claude API you want to use.

  Read more about versioning and our version history [here](https://platform.claude.com/docs/en/api/versioning?sdk=http).

## Body parameters

- `amount: string`

  New per-user spend limit as a non-negative integer decimal string (minor units).

- `period: optional SpendLimitPeriod or null`

  - `"daily"`

  - `"monthly"`

  - `"weekly"`

- `suppress_notification: optional boolean`

## Returns

- `type: "spend_limit_increase_request"`

  default: spend_limit_increase_request

- `id: string`

- `actor: SpendLimitIncreaseRequestActor`

  Who submitted the increase request.

  - `SpendLimitUserActor object`

    A user within the organization. `name` and `email_address` are
    null when the underlying account is unavailable or has been deleted;
    `deleted` is true only for deleted accounts.

    - `type: "user_actor"`

      Actor type. Always `user_actor`.

      default: user_actor

    - `deleted: boolean`

      True only when the underlying account has been deleted.

      default: false

    - `email_address: string or null`

      The user's email address. Null when the account is unavailable or has been deleted.

    - `name: string or null`

      The user's current display name. Null when the account is unavailable, has been deleted, or has no name set.

    - `user_id: string`

      Tagged ID of the user.

  - `SpendLimitScopedAPIKeyActor object`

    A scoped Admin API key acting on behalf of the organization.

    - `type: "scoped_api_key_actor"`

      default: scoped_api_key_actor

    - `scoped_api_key_id: string`

- `created_at: string`

  format: date-time

- `period: SpendLimitPeriod`

  - `"daily"`

  - `"monthly"`

  - `"weekly"`

- `resolution: SpendLimitIncreaseRequestResolution or null`

  How the request was resolved, or `null` while it is pending.

  - `SpendLimitIncreaseRequestDecisionResolution object`

    The request was resolved in some way other than automatic approval: an
    approve or deny call to this API, an admin's action in claude.ai, or an
    action by Anthropic.

    - `type: "decision"`

      Always `decision` for this variant.

      default: decision

  - `SpendLimitIncreaseRequestAutoApprovalResolution object`

    The request was approved automatically under the organization's
    auto-approval setting. The member's per-user limit for the request's
    `period` was raised by a fixed amount for the rest of that period. While
    the raise is in place, that limit's `auto_raise` field says when it
    expires.

    - `type: "auto_approval"`

      Always `auto_approval` for this variant.

      default: auto_approval

    - `amount: string`

      The per-user limit the approval set, as a non-negative integer decimal string in the minor unit of `currency`.

    - `currency: string`

      ISO 4217 code of the currency of `amount` and `increase_amount`.

    - `increase_amount: string`

      What the approval added to the limit that stopped the member, as a non-negative integer decimal string in the minor unit of `currency`.

- `resolved_at: string or null`

  format: date-time

- `resolved_by: SpendLimitIncreaseRequestResolvedBy or null`

  Who approved or denied the increase request.

  - `SpendLimitUserActor object`

    A user within the organization. `name` and `email_address` are
    null when the underlying account is unavailable or has been deleted;
    `deleted` is true only for deleted accounts.

  - `SpendLimitScopedAPIKeyActor object`

    A scoped Admin API key acting on behalf of the organization.

- `spend_limit: SpendLimit or null`

  A configured spend limit: a cap on metered spend for one scope and period.

  - `type: "spend_limit"`

    Object type. Always `spend_limit`.

    default: spend_limit

  - `id: string`

    Unique tagged ID of the spend limit (`spl_...`).

  - `amount: string or null`

    Limit amount as a non-negative integer decimal string in the minor unit of `currency` (cents for USD): "50000" is $500.00. `null` means no numeric cap is configured at this scope — see the effective report for whether a limit applies.

  - `auto_raise: SpendLimitAutoRaise or null`

    Read-only. The automatic raise on this limit, or `null` if it has none. Only a Claude Enterprise member's per-user limit can have one. The raise is set when the member's spend-limit increase request is approved automatically, and Anthropic reverts the limit some time after the raise's `expires_at`. Setting the limit to a different amount before the revert, through this API or in claude.ai, ends the raise for good: this field becomes `null` and the limit is not reverted, even if a later write sets the raised amount again. Setting the same amount leaves the raise in place, and the limit still reverts. A later period's automatic approval can start a new raise on the same limit.

    - `expires_at: string`

      RFC 3339 datetime at which the raise expires: the start of the limit's next period. The limit keeps the raised amount until Anthropic reverts it some time later, so this can be in the past.

      format: date-time

    - `reverts_to: SpendLimitAutoRaiseRevertsTo`

      What the revert does: restore the member's earlier per-user amount, or remove this limit so an inherited one applies again.

      - `SpendLimitAutoRaiseRevertsToAmount object`

        The member had a per-user limit before the raise. The revert restores
        this amount.

        - `type: "amount"`

          Always `amount` for this variant.

          default: amount

        - `amount: string`

          The per-user limit the member had before the raise, as a non-negative integer decimal string in the minor unit of the limit's `currency`.

      - `SpendLimitAutoRaiseRevertsToInherited object`

        The member had no per-user limit for this period before the raise. The
        revert removes this limit, and any inherited limit applies again.

        - `type: "inherited"`

          Always `inherited` for this variant.

          default: inherited

    - `spend_limit_increase_request_id: string`

      Tagged ID (`slir_...`) of the spend-limit increase request whose automatic approval set this limit.

  - `created_at: string`

    RFC 3339 datetime at which the spend limit was created.

    format: date-time

  - `currency: string`

    ISO 4217 code of the organization's billing currency; the unit for `amount`.

  - `is_enabled: boolean`

    Read-only. `false` when extra usage is switched off for this organization (`organization` limit); `amount` is kept and applies again when it's switched back on. Always `true` for other limits.

  - `period: SpendLimitPeriod`

    Length of the window the limit resets over. `amount` caps spend within each period.

  - `scope: SpendLimitUserScope or SpendLimitSeatTierScope or SpendLimitRBACGroupScope or 4 more`

    What the limit applies to. A tagged union on `type`; each variant carries the identifier for its scope.

    - `SpendLimitUserScope object`

      Scope selecting a single member of the organization.

      - `type: "user"`

        Scope type. Always `user` for this scope.

        default: user

      - `user_id: string`

        Tagged ID of the member the spend limit applies to.

    - `SpendLimitSeatTierScope object`

      - `type: "seat_tier"`

        default: seat_tier

      - `seat_tier: string`

    - `SpendLimitRBACGroupScope object`

      - `type: "rbac_group"`

        default: rbac_group

      - `rbac_group_id: string`

    - `SpendLimitOrganizationServiceScope object`

      - `type: "organization_service"`

        default: organization_service

      - `service: string`

    - `SpendLimitOrganizationScope object`

      - `type: "organization"`

        default: organization

    - `SpendLimitWorkspaceScope object`

      Scope selecting one workspace of a Claude Console organization.

      - `type: "workspace"`

        Scope type. Always `workspace` for this scope.

        default: workspace

      - `workspace_id: string`

        Tagged ID of the workspace the spend limit applies to.

    - `SpendLimitUsageTierScope object`

      Scope of the monthly spend cap Anthropic sets for a Claude Console
      organization from its usage tier, or a higher cap Anthropic granted the
      organization. Read-only; its `created_at` and `updated_at` are the
      organization's creation time, so `amount` can change while `updated_at` stays
      the same.

      - `type: "usage_tier"`

        Scope type. Always `usage_tier` for this scope.

        default: usage_tier

  - `updated_at: string`

    RFC 3339 datetime at which the spend limit was last modified.

    format: date-time

- `spend_summary: SpendSummary or null`

  Per-member effective-limit report row (`GET /spend_limits/effective`).

  - `actor: SpendLimitUserActor or SpendLimitScopedAPIKeyActor`

    - `SpendLimitUserActor object`

      A user within the organization. `name` and `email_address` are
      null when the underlying account is unavailable or has been deleted;
      `deleted` is true only for deleted accounts.

    - `SpendLimitScopedAPIKeyActor object`

      A scoped Admin API key acting on behalf of the organization.

  - `amount: string or null`

    Effective limit amount as a non-negative integer decimal string in the minor unit of `currency` (cents for USD). `null` means no limit applies for this row's `period` — each period resolves independently, so another period may still cap this member.

  - `auto_raise: SpendLimitAutoRaise or null`

    The `auto_raise` of the limit that `spend_limit_id` identifies: `null` unless `source` is the member's own per-user limit (type `user`) and that limit has an automatic raise.

  - `currency: string`

    ISO 4217 code of the organization's billing currency; the unit for `amount` and `period_to_date_spend`.

  - `period: SpendLimitPeriod`

    Period this row's effective limit and spend are reported for.

  - `period_to_date_spend: string`

    The member's spend so far in the current period, as a non-negative decimal string in the minor unit of `currency` (cents for USD). May carry fractional minor units up to three decimal places (e.g. `"12050.5"`) — metered usage is not rounded to whole cents. Reads as `"0"` when the spend reading is temporarily unavailable.

  - `scope: SpendLimitUserScope or SpendLimitSeatTierScope or SpendLimitRBACGroupScope or 4 more`

    - `SpendLimitUserScope object`

      Scope selecting a single member of the organization.

    - `SpendLimitSeatTierScope object`

    - `SpendLimitRBACGroupScope object`

    - `SpendLimitOrganizationServiceScope object`

    - `SpendLimitOrganizationScope object`

    - `SpendLimitWorkspaceScope object`

      Scope selecting one workspace of a Claude Console organization.

    - `SpendLimitUsageTierScope object`

      Scope of the monthly spend cap Anthropic sets for a Claude Console
      organization from its usage tier, or a higher cap Anthropic granted the
      organization. Read-only; its `created_at` and `updated_at` are the
      organization's creation time, so `amount` can change while `updated_at` stays
      the same.

  - `source: SpendLimitUserScope or SpendLimitSeatTierScope or SpendLimitRBACGroupScope or 4 more`

    - `SpendLimitUserScope object`

      Scope selecting a single member of the organization.

    - `SpendLimitSeatTierScope object`

    - `SpendLimitRBACGroupScope object`

    - `SpendLimitOrganizationServiceScope object`

    - `SpendLimitOrganizationScope object`

    - `SpendLimitWorkspaceScope object`

      Scope selecting one workspace of a Claude Console organization.

    - `SpendLimitUsageTierScope object`

      Scope of the monthly spend cap Anthropic sets for a Claude Console
      organization from its usage tier, or a higher cap Anthropic granted the
      organization. Read-only; its `created_at` and `updated_at` are the
      organization's creation time, so `amount` can change while `updated_at` stays
      the same.

  - `spend_limit_id: string`

- `status: SpendLimitIncreaseRequestStatus`

  - `"approved"`

  - `"denied"`

  - `"pending"`

## Errors

Any method can also return the general [HTTP errors](https://platform.claude.com/docs/en/api/errors?sdk=http).

Each code below is the value of `error.details.error_code` in the response body.

- `sandbox_egress_restricted` (HTTP status 403)

  The request came from a Claude sandbox with restricted network access, which is not allowed to make this request. Send it from outside the sandbox, or from a sandbox with unrestricted network access.

## Example

```bash
curl https://api.anthropic.com/v1/organizations/spend_limit_increase_requests/$SPEND_LIMIT_INCREASE_REQUEST_ID/approve \
    -H 'Content-Type: application/json' \
    -H 'anthropic-version: 2026-10-21' \
    -H "Authorization: Bearer $ANTHROPIC_API_KEY" \
    -d '{
          "amount": "50000",
          "period": "monthly"
        }'
```

### Response (200)

```json
{
  "id": "id",
  "actor": {
    "deleted": true,
    "email_address": "email_address",
    "name": "name",
    "type": "user_actor",
    "user_id": "user_01WxYzAbCdEfGhJkMnPqRsTu"
  },
  "created_at": "2019-12-27T18:11:19.117Z",
  "period": "daily",
  "resolution": {
    "type": "decision"
  },
  "resolved_at": "2019-12-27T18:11:19.117Z",
  "resolved_by": {
    "deleted": true,
    "email_address": "email_address",
    "name": "name",
    "type": "user_actor",
    "user_id": "user_01WxYzAbCdEfGhJkMnPqRsTu"
  },
  "spend_limit": {
    "id": "id",
    "amount": "50000",
    "auto_raise": {
      "expires_at": "2019-12-27T18:11:19.117Z",
      "reverts_to": {
        "amount": "50000",
        "type": "amount"
      },
      "spend_limit_increase_request_id": "spend_limit_increase_request_id"
    },
    "created_at": "2019-12-27T18:11:19.117Z",
    "currency": "USD",
    "is_enabled": true,
    "period": "daily",
    "scope": {
      "type": "user",
      "user_id": "user_01WxYzAbCdEfGhJkMnPqRsTu"
    },
    "type": "spend_limit",
    "updated_at": "2019-12-27T18:11:19.117Z"
  },
  "spend_summary": {
    "actor": {
      "deleted": true,
      "email_address": "email_address",
      "name": "name",
      "type": "user_actor",
      "user_id": "user_01WxYzAbCdEfGhJkMnPqRsTu"
    },
    "amount": "50000",
    "auto_raise": {
      "expires_at": "2019-12-27T18:11:19.117Z",
      "reverts_to": {
        "amount": "50000",
        "type": "amount"
      },
      "spend_limit_increase_request_id": "spend_limit_increase_request_id"
    },
    "currency": "USD",
    "period": "daily",
    "period_to_date_spend": "12050.5",
    "scope": {
      "type": "user",
      "user_id": "user_01WxYzAbCdEfGhJkMnPqRsTu"
    },
    "source": {
      "type": "user",
      "user_id": "user_01WxYzAbCdEfGhJkMnPqRsTu"
    },
    "spend_limit_id": "spend_limit_id"
  },
  "status": "approved",
  "type": "spend_limit_increase_request"
}
```