---
title: Apps
url: https://platform.claude.com/docs/en/api/organization/analytics/apps
---

# Apps

## Apps › Chat › Projects

### Get Chat Project Usage

**GET** `/v1/organizations/analytics/apps/chat/projects`

Get per-project activity for a given day, with cursor-based pagination.

Returns activity metrics for each project in the organization, sorted by
project ID. Use `group_by[]` to break projects out per member or per RBAC
group, and `filter[]` to scope results; the parameter descriptions list the
supported dimensions. Available to organizations on a Claude Enterprise
plan. Requires an API key with the `read:analytics` scope.

#### Query parameters

- `date: optional string`

  UTC date in YYYY-MM-DD format. The day to get project activity for. Data is typically available with a 1-day lag (varies by query; the error for a too-recent date names the latest available day) and may be revised by a few percent over the following days. No earlier than 2026-01-01.

  format: date

- `ending_date: optional string`

  UTC date in YYYY-MM-DD format. End of the date range (exclusive); only valid with `starting_date`. Data is typically available with a 1-day lag (varies by query; the error for a too-recent date names the latest available day), so this can be at most today — which is also the default when omitted, resolved once when the first page is served and reused for the rest of the pagination sequence. At most 366 days after `starting_date`.

  format: date

- `"filter[]": optional array of string`

  Filters as `dimension:value`, e.g. `filter[]=rbac_group_id:{id}`. Repeat the param for OR within a dimension and across dimensions for AND. Supported dimensions on this endpoint: `project_id`, `rbac_group_id`, `user_id`. Value forms: `project_id` takes a tagged project id (`claude_proj_...`); `rbac_group_id` takes the tagged id (`rbac_group_...`, as emitted in responses and by the spend-limits API) or a bare group UUID, and matches users who held the group at any point during each covered UTC day (time-of-usage attribution); `user_id` takes a tagged user id (`user_...`), as emitted in responses. An unsupported dimension returns 400. At most 100 entries.

  maxItems: 100

- `"group_by[]": optional array of AnalyticsProjectGroupBy`

  Dimensions to break results out by (e.g. `group_by[]=user_id`). Supported on this endpoint: `rbac_group_id`, `user_id`. Grouped rows carry the requested dimension values as additional fields and paginate like ungrouped responses via `next_page`; an unsupported dimension returns 400. `rbac_group_id` attributes a user to every group they held at any point during each covered UTC day, so grouped rows are not an exclusive partition and can sum above org-level totals. At most 100 entries.

  maxItems: 100

  - `"rbac_group_id"`

  - `"user_id"`

- `limit: optional number`

  Number of results per page (1-1000, default 100).

  minimum: 1, maximum: 1000

- `order: optional AnalyticsOrder`

  Sort direction: `asc` or `desc`. Defaults to `asc` for the endpoint's sort column and to `desc` when `order_by` names a metric (a top-N ranking). Applies to `order_by`, or to the endpoint's default sort field when `order_by` is omitted.

  - `"asc"`

  - `"desc"`

- `order_by: optional string`

  Sort field. Supported on this endpoint: `project_id`. An unsupported value returns 400. The default is `project_id`. Sending it, or `order` without `order_by`, returns 400 if the request also has `group_by[]` or a filter on `rbac_group_id` or `user_id`.

- `page: optional string`

  Opaque cursor from a previous response's `next_page` field.

- `starting_date: optional string`

  UTC date in YYYY-MM-DD format. Start of a date range (inclusive). Enables rollup mode: one row per entity aggregated over the whole range — addable counters are summed across days, and a distinct count is never summed where summing could double-count (a field's range value is recomputed exactly over the window, approximate with typical error under 2%, null, or — for the creation-event counts, whose per-day values cannot overlap — a per-day sum that is itself exact; each field's own description says which). Use either `date` or `starting_date`, not both. Data is typically available with a 1-day lag (varies by query; the error for a too-recent date names the latest available day) and may be revised by a few percent over the following days. No earlier than 2026-01-01.

  format: date

#### Headers

- `"anthropic-version": optional string`

  The version of the Claude API you want to use.

  Read more about versioning and our version history [here](https://platform.claude.com/docs/en/api/versioning?sdk=http).

#### Returns

- `data: array of AnalyticsProjectActivity`

  - `created_at: string or null`

    Project creation timestamp in RFC 3339 format. Null if the project was deleted before attribution was recorded.

    format: date-time

  - `created_by: AnalyticsUser or null`

    User who created the project. Null if the project was deleted before attribution was recorded, or if the creator's account no longer exists.

    - `type: "user"`

      Object type. Always `user`.

      default: user

    - `id: string`

      Tagged user identifier (e.g. `user_...`)

    - `email_address: string`

      Email address of the user

  - `distinct_conversation_count: number or null`

    Number of distinct conversations in the project. Null on aggregated rows where a distinct count cannot be computed.

  - `distinct_user_count: number`

    Number of distinct users who used the project on the requested day, or, in date-range mode, over the requested window — recomputed as an exact distinct count over the window, never a sum of per-day values.

  - `message_count: number`

    Number of messages sent in the project on the requested day

  - `project_id: string`

    Tagged project identifier (e.g. `claude_proj_...`)

  - `project_name: string`

    Name of the project

  - `rbac_group_id: optional string or null`

    Tagged RBAC group identifier (`rbac_group_...`), matching the spend-limits API spelling. Present only when the request grouped by `rbac_group_id`.

  - `rbac_group_name: optional string or null`

    Resolved RBAC group display name, alongside `rbac_group_id` when name resolution is available. Null if the group has been deleted or its name could not be resolved; `rbac_group_id` remains the stable key.

  - `user_id: optional string or null`

    Tagged user identifier (e.g. `user_...`). Present only when the request grouped by `user_id`.

- `next_page: string or null`

  Opaque cursor for the next page, or null if no more results

#### Example

```bash
curl https://api.anthropic.com/v1/organizations/analytics/apps/chat/projects \
    -H 'anthropic-version: 2026-10-21' \
    -H "Authorization: Bearer $ANTHROPIC_API_KEY"
```

##### Response (200)

```json
{
  "data": [
    {
      "created_at": "2019-12-27T18:11:19.117Z",
      "created_by": {
        "id": "id",
        "email_address": "email_address",
        "type": "user"
      },
      "distinct_conversation_count": 0,
      "distinct_user_count": 0,
      "message_count": 0,
      "project_id": "project_id",
      "project_name": "project_name",
      "rbac_group_id": "rbac_group_id",
      "rbac_group_name": "rbac_group_name",
      "user_id": "user_id"
    }
  ],
  "next_page": "next_page"
}
```