---
title: Archive Federation Issuer
url: https://platform.claude.com/docs/en/api/organization/federation/issuers/archive
---

# Archive Federation Issuer

**POST** `/v1/organizations/federation_issuers/{federation_issuer_id}/archive`

**Requires an OAuth access token with the `org:admin` scope**, from `ant auth login --scope org:admin` or a workload identity federation rule; Admin API keys are not accepted. See [Manage WIF with the Admin API](https://platform.claude.com/docs/en/manage-claude/wif-admin-api?sdk=http).

Archive a federation issuer.

Idempotent; re-archiving returns the issuer with its original
`archived_at`. Rejected with 400 if any live (non-archived) federation
rule still references the issuer; archive those rules first (a rule's
issuer cannot be changed), or recreate them against another issuer.

## Path parameters

- `federation_issuer_id: string`

  ID of the federation issuer to archive.

## Headers

- `"anthropic-version": optional string`

  The version of the Claude API you want to use.

  Read more about versioning and our version history [here](https://platform.claude.com/docs/en/api/versioning?sdk=http).

## Returns

- `FederationIssuer object`

  Registered external OIDC identity provider.

  Records an external IdP the organization trusts for the RFC 7523
  jwt-bearer grant. The `issuer_url` must match the JWT `iss` claim exactly.

  - `type: "federation_issuer"`

    default: federation_issuer

  - `id: string`

    Tagged ID of the federation issuer.

  - `archived_at: string or null`

    If set, all rules referencing this issuer reject token exchange.

    format: date-time

  - `archived_by_actor_id: string or null`

    Tagged ID (`user_`/`svac_`) of the actor that archived this issuer.

  - `check_jti: boolean`

    Whether the jwt-bearer exchange enforces JTI single-use (replay protection) for tokens from this issuer. Applies only to assertions carrying a `jti` claim; tokens without one are accepted without single-use enforcement.

  - `created_at: string`

    When this issuer was created.

    format: date-time

  - `created_by_actor_id: string or null`

    Tagged ID (`user_`/`svac_`) of the actor that created this issuer.

  - `issuer_url: string`

    The `iss` claim value. Incoming JWTs must match exactly.

  - `jwks: JWKSDiscovery or JWKSExplicitURL or JWKSInline`

    How signing keys are obtained for signature verification.

    - `JWKSDiscovery object`

      JWKS via the issuer's OIDC discovery document.

      - `type: "discovery"`

      - `ca_cert_pem: optional string or null`

        Optional custom CA (PEM) for TLS verification of the JWKS fetch.

        maxLength: 8192

      - `discovery_base: optional string or null`

        Set when the discovery URL differs from `issuer_url`.

    - `JWKSExplicitURL object`

      JWKS fetched from a fixed endpoint.

      - `type: "explicit_url"`

      - `url: string`

        JWKS endpoint.

        minLength: 1

      - `ca_cert_pem: optional string or null`

        Optional custom CA (PEM) for TLS verification of the JWKS fetch.

        maxLength: 8192

    - `JWKSInline object`

      JWKS supplied directly; no network fetch.

      - `type: "inline"`

      - `keys: array of map[unknown]`

        Inline JWK objects.

        minItems: 1

  - `jwks_polling_disabled_at: string or null`

    If set, Anthropic's JWKS poller has paused polling for this issuer after repeated fetch failures. Re-enable by sending `jwks_polling_disabled: false` via the issuer update endpoint (POST) once the upstream JWKS endpoint is fixed. You may need a Console session for this if the issuer backs a rule with any scope other than `workspace:developer` or `workspace:inference`. See [Permissions and constraints](https://platform.claude.com/docs/en/manage-claude/wif-admin-api?sdk=http#permissions-and-constraints).

    format: date-time

  - `max_jwt_lifetime_seconds: number`

    Maximum allowed iat→exp spread for assertions from this issuer (1-176400 seconds, i.e. up to 49h). Assertions must carry both `iat` and `exp`; a missing `iat` is rejected.

  - `name: string`

    Admin-chosen slug identifier.

  - `poll_status: FederationIssuerPollStatus or null`

    Live state of Anthropic's JWKS polling for this issuer. Populated on both single-issuer retrieval and list responses, including archived issuers. Typically null for inline-key issuers (no polling), or when poll status is temporarily unavailable or polling has not started yet.

    - `consecutive_failures: number`

      Consecutive fetch failures since the last success.

    - `last_fetched_at: string or null`

      When the last successful fetch completed.

      format: date-time

    - `next_poll_at: string or null`

      When the next fetch is scheduled. Null if paused.

      format: date-time

  - `updated_at: string`

    When this issuer was last updated.

    format: date-time

  - `updated_by_actor_id: string or null`

    Tagged ID (`user_`/`svac_`) of the actor that last updated this issuer.

## Errors

Any method can also return the general [HTTP errors](https://platform.claude.com/docs/en/api/errors?sdk=http).

Each code below is the value of `error.details.error_code` in the response body.

- `sandbox_egress_restricted` (HTTP status 403)

  The request came from a Claude sandbox with restricted network access, which is not allowed to make this request. Send it from outside the sandbox, or from a sandbox with unrestricted network access.

## Example

```bash
curl https://api.anthropic.com/v1/organizations/federation_issuers/$FEDERATION_ISSUER_ID/archive \
    -X POST \
    -H 'Content-Length: 0' \
    -H 'anthropic-version: 2026-10-21' \
    -H "Authorization: Bearer $ANTHROPIC_API_KEY"
```

### Response (200)

```json
{
  "id": "fdis_01SDCCSbTxrXDpWc1phhtcfK",
  "archived_at": "2019-12-27T18:11:19.117Z",
  "archived_by_actor_id": "archived_by_actor_id",
  "check_jti": true,
  "created_at": "2024-10-30T23:58:27.427722Z",
  "created_by_actor_id": "created_by_actor_id",
  "issuer_url": "https://token.actions.githubusercontent.com",
  "jwks": {
    "type": "discovery",
    "ca_cert_pem": "ca_cert_pem",
    "discovery_base": "discovery_base"
  },
  "jwks_polling_disabled_at": "2019-12-27T18:11:19.117Z",
  "max_jwt_lifetime_seconds": 0,
  "name": "github-actions",
  "poll_status": {
    "consecutive_failures": 0,
    "last_fetched_at": "2019-12-27T18:11:19.117Z",
    "next_poll_at": "2019-12-27T18:11:19.117Z"
  },
  "type": "federation_issuer",
  "updated_at": "2024-10-30T23:58:27.427722Z",
  "updated_by_actor_id": "updated_by_actor_id"
}
```