---
title: Archive Federation Rule
url: https://platform.claude.com/docs/en/api/organization/federation/rules/archive
---

# Archive Federation Rule

**POST** `/v1/organizations/federation_rules/{federation_rule_id}/archive`

**Requires an OAuth access token with the `org:admin` scope**, from `ant auth login --scope org:admin` or a workload identity federation rule; Admin API keys are not accepted. See [Manage WIF with the Admin API](https://platform.claude.com/docs/en/manage-claude/wif-admin-api?sdk=http).

Archive a federation rule.

Token exchange through this rule stops immediately. Idempotent;
re-archiving returns the rule with its original `archived_at`. Archiving
clears the rule's workspace targeting (`workspace_id` and
`workspace_ids` are emptied). Tokens already minted before archive
remain valid until they expire. With an OAuth token, you can
manage rules whose `oauth_scope` is `workspace:developer` or
`workspace:inference`. For other scopes, you may need a Console session. See
[Permissions and
constraints](https://platform.claude.com/docs/en/manage-claude/wif-admin-api?sdk=http#permissions-and-constraints).

## Path parameters

- `federation_rule_id: string`

  ID of the federation rule to archive.

## Headers

- `"anthropic-version": optional string`

  The version of the Claude API you want to use.

  Read more about versioning and our version history [here](https://platform.claude.com/docs/en/api/versioning?sdk=http).

## Returns

- `FederationRule object`

  Authorization rule binding an external OIDC identity to Anthropic.

  Evaluates the match conditions and mints an OAuth access token for the
  resolved target, scoped to a single workspace where the rule is enabled
  (chosen by the caller at exchange time when the rule is enabled for more
  than one). For rules enabled via `workspace_ids` or
  `applies_to_all_workspaces`, the target service account must be a member
  of that workspace (it is implicitly a member of the default workspace);
  rules carrying only the legacy `workspace_id` binding do not enforce
  this.

  - `type: "federation_rule"`

    default: federation_rule

  - `id: string`

    Tagged ID of the federation rule.

  - `applies_to_all_workspaces: boolean`

    When true, this rule is enabled for every workspace in the org (including ones created after the rule). `workspace_ids` is ignored at exchange time.

  - `archived_at: string or null`

    If set, this rule is archived and rejects token exchange.

    format: date-time

  - `archived_by_actor_id: string or null`

    Tagged ID (`user_`/`svac_`) of the actor that archived this rule.

  - `attributes: map[string] or null`

    CEL expressions extracting named values from claims. Not yet supported; always null.

  - `created_at: string`

    When this rule was created.

    format: date-time

  - `created_by_actor_id: string or null`

    Tagged ID (`user_`/`svac_`) of the actor that created this rule.

  - `description: string or null`

    Optional free-text description.

  - `issuer_id: string`

    Tagged ID of the issuer whose tokens this rule accepts.

  - `issuer_name: string or null`

    Issuer's display name at read time.

  - `match: FederationRuleMatch`

    Conditions the verified JWT must satisfy for this rule to apply. All populated matcher fields must pass.

    - `audience: optional string or null`

      Exact match against the `aud` claim (any element if array). When omitted, the JWT's `aud` must still equal Anthropic's expected audience for the issuer; setting this field overrides that default.

      maxLength: 1024

    - `claims: optional map[string] or null`

      Exact-match `{claim: value}` pairs against top-level claims. Only string-valued claims can be matched; use `condition` for non-string claims.

    - `condition: optional string or null`

      CEL expression over claims for logic the structural fields can't express. Must evaluate to a boolean and may reference only the `claims` variable; a constant-true expression (such as `true`) is rejected with 400.

      maxLength: 4096

    - `subject_prefix: optional string or null`

      Match the verified JWT `sub` claim. Exact match unless the value ends with `*`, in which case it is a prefix match. Example: `repo:my-org/my-repo:ref:refs/heads/main`.

      maxLength: 1024

  - `name: string`

    Admin-chosen slug identifier.

  - `oauth_scope: string`

    Space-separated OAuth scopes granted on the minted token.

  - `target: ServiceAccountTarget`

    What this rule targets. Check `type` before reading the other fields. Tokens minted via a rule whose target `type` is `service_account` act as that service account.

    - `type: "service_account"`

    - `service_account_id: string`

      Tagged ID of the service account to mint tokens for.

    - `service_account_name: optional string or null`

      Service account's display name at read time. Ignored on writes.

  - `token_lifetime_seconds: number`

    Lifetime in seconds of access tokens minted via this rule. Minted tokens are capped at `max(60, min(this value, 2 × remaining assertion validity))` seconds.

  - `updated_at: string`

    When this rule was last updated.

    format: date-time

  - `updated_by_actor_id: string or null`

    Tagged ID (`user_`/`svac_`) of the actor that last updated this rule.

  - `workspace_id: string or null`

    Legacy single-workspace binding. Prefer `workspace_ids` and the `/federation_rules/{federation_rule_id}/workspaces` sub-resource for managing workspace enablement.

  - `workspace_ids: array of string`

    Tagged IDs of the workspaces this rule is enabled for. May be empty for older rules that only carry the legacy `workspace_id` binding. Ignored at exchange time when `applies_to_all_workspaces` is true (the list may still be non-empty).

## Errors

Any method can also return the general [HTTP errors](https://platform.claude.com/docs/en/api/errors?sdk=http).

Each code below is the value of `error.details.error_code` in the response body.

- `sandbox_egress_restricted` (HTTP status 403)

  The request came from a Claude sandbox with restricted network access, which is not allowed to make this request. Send it from outside the sandbox, or from a sandbox with unrestricted network access.

## Example

```bash
curl https://api.anthropic.com/v1/organizations/federation_rules/$FEDERATION_RULE_ID/archive \
    -X POST \
    -H 'Content-Length: 0' \
    -H 'anthropic-version: 2026-10-21' \
    -H "Authorization: Bearer $ANTHROPIC_API_KEY"
```

### Response (200)

```json
{
  "id": "fdrl_01SDCCSbTxrXDpWc1phhtcfK",
  "applies_to_all_workspaces": true,
  "archived_at": "2019-12-27T18:11:19.117Z",
  "archived_by_actor_id": "archived_by_actor_id",
  "attributes": {
    "foo": "string"
  },
  "created_at": "2024-10-30T23:58:27.427722Z",
  "created_by_actor_id": "created_by_actor_id",
  "description": "description",
  "issuer_id": "issuer_id",
  "issuer_name": "issuer_name",
  "match": {
    "audience": "audience",
    "claims": {
      "foo": "string"
    },
    "condition": "condition",
    "subject_prefix": "subject_prefix"
  },
  "name": "prod-deploy-pipeline",
  "oauth_scope": "oauth_scope",
  "target": {
    "service_account_id": "svac_01SDCCSbTxrXDpWc1phhtcfK",
    "type": "service_account",
    "service_account_name": "service_account_name"
  },
  "token_lifetime_seconds": 0,
  "type": "federation_rule",
  "updated_at": "2024-10-30T23:58:27.427722Z",
  "updated_by_actor_id": "updated_by_actor_id",
  "workspace_id": "workspace_id",
  "workspace_ids": [
    "string"
  ]
}
```