---
title: Archive Service Account
url: https://platform.claude.com/docs/en/api/organization/service_accounts/archive
---

# Archive Service Account

**POST** `/v1/organizations/service_accounts/{service_account_id}/archive`

**Requires an OAuth access token with the `org:admin` scope**, from `ant auth login --scope org:admin` or a workload identity federation rule; Admin API keys are not accepted. See [Manage WIF with the Admin API](https://platform.claude.com/docs/en/manage-claude/wif-admin-api?sdk=http).

Archive a service account.

Idempotent; re-archiving returns the service account with its original
`archived_at`. Rejected with 400 if any live (non-archived) federation
rule still targets this service account, same as issuer archival; archive
those rules first or change their target to another service account.

## Path parameters

- `service_account_id: string`

  ID of the service account to archive.

## Headers

- `"anthropic-version": optional string`

  The version of the Claude API you want to use.

  Read more about versioning and our version history [here](https://platform.claude.com/docs/en/api/versioning?sdk=http).

## Returns

- `ServiceAccount object`

  Named non-human identity within the caller's organization.

  A service account is a pure identity: name + org. Authorization lives on
  whatever references it (federation rules).

  - `type: "service_account"`

    default: service_account

  - `id: string`

    Tagged ID of the service account.

  - `archived_at: string or null`

    If set, this service account is archived.

    format: date-time

  - `archived_by_actor_id: string or null`

    Tagged ID (`user_`/`svac_`) of the actor that archived this service account.

  - `created_at: string`

    When this service account was created.

    format: date-time

  - `created_by_actor_id: string or null`

    Tagged ID (`user_`/`svac_`) of the actor that created this service account.

  - `description: string or null`

    Optional free-text description.

  - `name: string`

    Admin-chosen slug identifier.

  - `organization_role: "admin" or "developer"`

    Org-level role. A token with `org:admin` scope can do only what the service account's roles allow. Rules granting `org:admin` are managed in the Console.

    - `"admin"`

    - `"developer"`

  - `updated_at: string`

    When this service account was last updated.

    format: date-time

  - `updated_by_actor_id: string or null`

    Tagged ID (`user_`/`svac_`) of the actor that last updated this service account.

## Errors

Any method can also return the general [HTTP errors](https://platform.claude.com/docs/en/api/errors?sdk=http).

Each code below is the value of `error.details.error_code` in the response body.

- `api_key_requester_unconfirmed` (HTTP status 403)

  The API could not confirm that this request came from your organization, so it refused a change to an API key. If you were updating an API key, the key did not change. If you were archiving a service account, it is archived, but some of its API keys are not. If you were removing a user, they are still a member, but they may be signed out and some of their API keys may be turned off. It is safe to send the same request again. If the error continues, contact Anthropic support and give them the `request_id` from this response.

- `sandbox_egress_restricted` (HTTP status 403)

  The request came from a Claude sandbox with restricted network access, which is not allowed to make this request. Send it from outside the sandbox, or from a sandbox with unrestricted network access.

## Example

```bash
curl https://api.anthropic.com/v1/organizations/service_accounts/$SERVICE_ACCOUNT_ID/archive \
    -X POST \
    -H 'Content-Length: 0' \
    -H 'anthropic-version: 2026-10-21' \
    -H "Authorization: Bearer $ANTHROPIC_API_KEY"
```

### Response (200)

```json
{
  "id": "svac_01SDCCSbTxrXDpWc1phhtcfK",
  "archived_at": "2019-12-27T18:11:19.117Z",
  "archived_by_actor_id": "archived_by_actor_id",
  "created_at": "2024-10-30T23:58:27.427722Z",
  "created_by_actor_id": "created_by_actor_id",
  "description": "description",
  "name": "ci-deploy-bot",
  "organization_role": "admin",
  "type": "service_account",
  "updated_at": "2024-10-30T23:58:27.427722Z",
  "updated_by_actor_id": "updated_by_actor_id"
}
```