---
title: Archive Workspace
url: https://platform.claude.com/docs/en/api/organization/workspaces/archive
---

# Archive Workspace

**POST** `/v1/organizations/workspaces/{workspace_id}/archive`

Archive Workspace

## Path parameters

- `workspace_id: string`

## Headers

- `"anthropic-version": optional string`

  The version of the Claude API you want to use.

  Read more about versioning and our version history [here](https://platform.claude.com/docs/en/api/versioning?sdk=http).

## Returns

- `Workspace object`

  - `type: "workspace"`

    Object type.

    For Workspaces, this is always `"workspace"`.

    default: workspace

  - `id: string`

    ID of the Workspace.

  - `archived_at: string or null`

    RFC 3339 datetime string indicating when the Workspace was archived, or `null` if the Workspace is not archived.

    format: date-time

  - `compartment_id: string`

    Identifier for this Workspace's encryption compartment. When you configure an
    AWS KMS customer-managed encryption key (CMEK) that isn't bound to a user
    profile, reference this value in your KMS key-policy condition so the key is
    scoped to this compartment. On GCP and Azure, Anthropic enforces the compartment
    binding automatically; you do not need to reference this value in your key
    configuration. See the CMEK integration guide for the required key
    configuration; unless your organization is on Claude Platform on AWS, it
    includes a separate value used during key validation. On Claude Platform on AWS
    there is no separate validation value: your organization's own key is validated
    against this Workspace's own value when it is attached, so if its key policy
    uses the compartment condition, add this value to it before attaching the key.

  - `created_at: string`

    RFC 3339 datetime string indicating when the Workspace was created.

    format: date-time

  - `data_residency: DataResidency`

    Data residency configuration.

    - `allowed_inference_geos: array of AllowedInferenceGeo or "unrestricted"`

      Permitted inference geo values. 'unrestricted' means all geos are allowed.

      - `Geos = array of AllowedInferenceGeo`

        - `"global"`

        - `"us"`

      - `"unrestricted"`

    - `default_inference_geo: "global" or "us"`

      Default inference geo applied when requests omit the parameter.

      - `"global"`

      - `"us"`

    - `workspace_geo: "us"`

      Geographic region for workspace data storage. Immutable after creation.

  - `display_color: string`

    Hex color code representing the Workspace in the Anthropic Console.

  - `external_key_id: string or null`

    ID of the customer-managed encryption key (CMEK) configuration to use for this
    Workspace. Setting this field requires CMEK to be enabled for your
    organization. When set, data stored for this Workspace is encrypted with the
    referenced key. Create key configurations with the External Keys API. On
    Claude Platform on AWS the value for an AWS KMS key is the key's ARN, and your
    organization's own key must be a single-Region key in the same Region as the
    Workspace. If that key is outside the Workspace's AWS account, it can be attached
    only by updating an active Workspace. On that platform the key is validated
    against this Workspace when it is attached, so a key-policy problem is reported
    as an error on this request. This field is write-once: once a key is attached to
    a Workspace it cannot be detached or replaced. To rotate key material, rotate
    the underlying key on your cloud KMS; the `external_key_id` stays the same.

  - `name: string`

    Name of the Workspace.

  - `tags: map[string]`

    User-defined tags as string key-value pairs. Keys may not begin with `anthropic`.

  - `user_profile_id: string or null`

    ID of the user profile attached to the Workspace, or null if it has none. Every inference request through a Workspace that has a user profile must name that profile.

## Errors

Any method can also return the general [HTTP errors](https://platform.claude.com/docs/en/api/errors?sdk=http).

Each code below is the value of `error.details.error_code` in the response body.

- `sandbox_egress_restricted` (HTTP status 403)

  The request came from a Claude sandbox with restricted network access, which is not allowed to make this request. Send it from outside the sandbox, or from a sandbox with unrestricted network access.

- `storage_attached_during_archive` (HTTP status 409)

  The Workspace was archived, but External Storage was attached to it during the archive and is still attached. To detach it, archive the Workspace again as a caller with the `data-controls:external-storage:attach` permission.

## Example

```bash
curl https://api.anthropic.com/v1/organizations/workspaces/$WORKSPACE_ID/archive \
    -X POST \
    -H 'Content-Length: 0' \
    -H 'anthropic-version: 2026-10-21' \
    -H "Authorization: Bearer $ANTHROPIC_API_KEY"
```

### Response (200)

```json
{
  "id": "wrkspc_01AbCdEfGhJkLmNpQrStUvWx",
  "archived_at": "2024-11-01T23:59:27.427722Z",
  "compartment_id": "f8a7b6c5-4d3e-4f1a-8b9c-0d1e2f3a4b5c",
  "created_at": "2024-10-30T23:58:27.427722Z",
  "data_residency": {
    "allowed_inference_geos": "unrestricted",
    "default_inference_geo": "global",
    "workspace_geo": "us"
  },
  "display_color": "#6C5BB9",
  "external_key_id": "ekey_01SDCCSbTxrXDpWc1phhtcfK",
  "name": "Workspace Name",
  "tags": {
    "env": "prod",
    "team": "platform"
  },
  "type": "workspace",
  "user_profile_id": "uprof_01SDCCSbTxrXDpWc1phhtcfK"
}
```

## Example (Claude Platform on AWS)

```bash
curl https://aws-external-anthropic.$AWS_REGION.api.aws/v1/organizations/workspaces/$WORKSPACE_ID/archive \
    -X POST \
    -H 'anthropic-version: 2026-10-21' \
    --aws-sigv4 "aws:amz:$AWS_REGION:aws-external-anthropic" \
    --user "$AWS_ACCESS_KEY_ID:$AWS_SECRET_ACCESS_KEY" \
    -H "x-amz-security-token: $AWS_SESSION_TOKEN" \
    -H "anthropic-workspace-id: $ANTHROPIC_AWS_WORKSPACE_ID"
```

## Example (Google Cloud, Anthropic managed)

```bash
curl https://claude.googleapis.com/v1/projects/$ANTHROPIC_GOOGLE_CLOUD_PROJECT/locations/global/claudeOrganization/invoke/v1/organizations/workspaces/$WORKSPACE_ID/archive \
    -X POST \
    -H 'Content-Length: 0' \
    -H 'anthropic-version: 2026-10-21' \
    -H "Authorization: Bearer $(gcloud auth application-default print-access-token)"
```