---
title: Artifacts
url: https://platform.claude.com/docs/en/api/organization/analytics/artifacts
---

# Artifacts

## Get Artifact Activity

**GET** `/v1/organizations/analytics/artifacts`

Get artifact-creation activity for a given day, broken out by MIME type.

Returns the full (`artifact_type`, `is_shared`) cube for the organization;
`next_page` is null except for grouped queries, which paginate. The cube
can be broken out per product, per member, or per RBAC group via
`group_by[]`, and scoped via `filter[]`. Requires an API key with the
`read:analytics` scope.

### Query parameters

- `date: string`

  UTC date in YYYY-MM-DD format. The day to get artifact activity for. Data is typically available with a 1-day lag (varies by query; the error for a too-recent date names the latest available day) and may be revised by a few percent over the following days. No earlier than 2026-01-01.

  format: date

- `"filter[]": optional array of string`

  Filters as `dimension:value`, e.g. `filter[]=rbac_group_id:{id}`. Repeat the param for OR within a dimension and across dimensions for AND. Supported dimensions on this endpoint: `artifact_type`, `is_shared`, `product`, `rbac_group_id`, `user_id`. Value forms: `artifact_type` is a canonical artifact MIME type (e.g. `text/markdown`) or `other`; `is_shared` is `true` or `false`; `product` is `chat_cowork_unified`, `chat`, `claude_code`, or `cowork` (the surfaces that create artifacts); `rbac_group_id` takes the tagged id (`rbac_group_...`, as emitted in responses and by the spend-limits API) or a bare group UUID, and matches users who held the group at any point during each covered UTC day (time-of-usage attribution); `user_id` takes a tagged user id (`user_...`), as emitted in responses. An unsupported dimension returns 400. At most 100 entries. `chat_cowork_unified` is accepted as a `product` value only where Chat and Cowork unified is available.

  maxItems: 100

- `"group_by[]": optional array of AnalyticsArtifactGroupBy`

  Dimensions to break results out by: `product`, `user_id` and/or `rbac_group_id`. The ungrouped artifact-type cube is finite and returned in full; grouped queries multiply the cube and paginate via `next_page`. `product` takes the values `chat_cowork_unified`, `chat`, `claude_code`, or `cowork` (the surfaces that create artifacts). `rbac_group_id` attributes a user to every group they held at any point during the requested UTC day, so grouped rows are not an exclusive partition. At most 100 entries.

  maxItems: 100

  - `"product"`

  - `"rbac_group_id"`

  - `"user_id"`

- `limit: optional number`

  Maximum rows to return (1-1000, default 100). The ungrouped artifact-type cube is finite and returned in full; `limit` is the page size only when `group_by[]` multiplies the cube.

  minimum: 1, maximum: 1000

- `page: optional string`

  Opaque cursor from a previous response's `next_page` field. Only valid with `group_by[]` — the ungrouped cube is never paginated.

### Headers

- `"anthropic-version": optional string`

  The version of the Claude API you want to use.

  Read more about versioning and our version history [here](https://platform.claude.com/docs/en/api/versioning?sdk=http).

### Returns

- `data: array of AnalyticsArtifactActivity`

  - `artifact_type: string`

    Canonical artifact MIME type (e.g. `text/markdown`, `application/vnd.ant.react`, `image/svg+xml`), or `other`. Claude Code and Cowork artifacts report as `text/html`.

  - `artifacts_created_count: number`

    Number of artifacts created in this bucket on the requested day

  - `distinct_user_count: number`

    Number of distinct users who created artifacts in this bucket on the requested day

  - `is_shared: boolean`

    Whether the artifacts in this bucket have ever been shared (a Claude Code / Cowork artifact is shared once anyone beyond its creator may open it: named members, the whole organization, or anyone with the link).

  - `published_artifacts_created_count: number`

    Number of those artifacts that have been published (for Claude Code / Cowork artifacts: open to anyone with the link); never exceeds `artifacts_created_count`

  - `product: optional string or null`

    Product that produced this row's activity: one of `chat`, `claude_code`, `cowork`, `office_agent`, or `chat_cowork_unified` (Chat and Cowork unified). These are the canonical Cost & Usage product names; an `office_agent` row's per-surface breakdown is in its `office_metrics`. On `/plugins` only `cowork`, `claude_code` and `chat_cowork_unified` occur (the only surfaces with plugin attribution); on `/artifacts` only `chat`, `claude_code`, `cowork` and `chat_cowork_unified` occur (the surfaces that create artifacts); `/apps/chat/projects` does not support the product dimension (a `product` entry in `group_by[]` or `filter[]` there is rejected). Present only when the request grouped by `product`.

  - `rbac_group_id: optional string or null`

    Tagged RBAC group identifier (`rbac_group_...`), matching the spend-limits API spelling. Present only when the request grouped by `rbac_group_id`.

  - `rbac_group_name: optional string or null`

    Resolved RBAC group display name, alongside `rbac_group_id` when name resolution is available. Null if the group has been deleted or its name could not be resolved; `rbac_group_id` remains the stable key.

  - `user_id: optional string or null`

    Tagged user identifier (e.g. `user_...`). Present only when the request grouped by `user_id`.

- `next_page: string or null`

  Cursor for the next page of a grouped query; always null for the ungrouped artifact-type cube, which is returned in full.

### Example

```bash
curl -G https://api.anthropic.com/v1/organizations/analytics/artifacts \
    -H 'anthropic-version: 2026-10-21' \
    -H "Authorization: Bearer $ANTHROPIC_API_KEY" \
    -d 'date=2026-09-01'
```

#### Response (200)

```json
{
  "data": [
    {
      "artifact_type": "artifact_type",
      "artifacts_created_count": 0,
      "distinct_user_count": 0,
      "is_shared": true,
      "published_artifacts_created_count": 0,
      "product": "product",
      "rbac_group_id": "rbac_group_id",
      "rbac_group_name": "rbac_group_name",
      "user_id": "user_id"
    }
  ],
  "next_page": "next_page"
}
```