---
title: Chat
url: https://platform.claude.com/docs/en/api/organization/analytics/apps/chat
---

# Chat

## Chat › Projects

### Get Chat Project Usage

**GET** `/v1/organizations/analytics/apps/chat/projects`

Get per-project activity for a given day, with cursor-based pagination.

Returns activity metrics for each project in the organization, sorted by
project ID. Use `group_by[]` to break projects out per member or per RBAC
group, and `filter[]` to scope results; the parameter descriptions list the
supported dimensions. Available to organizations on a Claude Enterprise
plan. Requires an API key with the `read:analytics` scope.

#### Query parameters

- `date: optional string`

  UTC date in YYYY-MM-DD format. The day to get project activity for. Data is typically available with a 1-day lag (varies by query; the error for a too-recent date names the latest available day) and may be revised by a few percent over the following days. No earlier than 2026-01-01.

  format: date

- `ending_date: optional string`

  UTC date in YYYY-MM-DD format. End of the date range (exclusive); only valid with `starting_date`. Data is typically available with a 1-day lag (varies by query; the error for a too-recent date names the latest available day), so this can be at most today — which is also the default when omitted, resolved once when the first page is served and reused for the rest of the pagination sequence. At most 366 days after `starting_date`.

  format: date

- `"filter[]": optional array of string`

  Filters as `dimension:value`, e.g. `filter[]=rbac_group_id:{id}`. Repeat the param for OR within a dimension and across dimensions for AND. Supported dimensions on this endpoint: `project_id`, `rbac_group_id`, `user_id`. Value forms: `project_id` takes a tagged project id (`claude_proj_...`); `rbac_group_id` takes the tagged id (`rbac_group_...`, as emitted in responses and by the spend-limits API) or a bare group UUID, and matches users who held the group at any point during each covered UTC day (time-of-usage attribution); `user_id` takes a tagged user id (`user_...`), as emitted in responses. An unsupported dimension returns 400. At most 100 entries.

  maxItems: 100

- `"group_by[]": optional array of AnalyticsProjectGroupBy`

  Dimensions to break results out by (e.g. `group_by[]=user_id`). Supported on this endpoint: `rbac_group_id`, `user_id`. Grouped rows carry the requested dimension values as additional fields and paginate like ungrouped responses via `next_page`; an unsupported dimension returns 400. `rbac_group_id` attributes a user to every group they held at any point during each covered UTC day, so grouped rows are not an exclusive partition and can sum above org-level totals. At most 100 entries.

  maxItems: 100

  - `"rbac_group_id"`

  - `"user_id"`

- `limit: optional number`

  Number of results per page (1-1000, default 100).

  minimum: 1, maximum: 1000

- `order: optional AnalyticsOrder`

  Sort direction: `asc` or `desc`. Defaults to `asc` for the endpoint's sort column and to `desc` when `order_by` names a metric (a top-N ranking). Applies to `order_by`, or to the endpoint's default sort field when `order_by` is omitted.

  - `"asc"`

  - `"desc"`

- `order_by: optional string`

  Sort field. Supported on this endpoint: `project_id`. An unsupported value returns 400. The default is `project_id`. Sending it, or `order` without `order_by`, returns 400 if the request also has `group_by[]` or a filter on `rbac_group_id` or `user_id`.

- `page: optional string`

  Opaque cursor from a previous response's `next_page` field.

- `starting_date: optional string`

  UTC date in YYYY-MM-DD format. Start of a date range (inclusive). Enables rollup mode: one row per entity aggregated over the whole range — addable counters are summed across days, and a distinct count is never summed where summing could double-count (a field's range value is recomputed exactly over the window, approximate with typical error under 2%, null, or — for the creation-event counts, whose per-day values cannot overlap — a per-day sum that is itself exact; each field's own description says which). Use either `date` or `starting_date`, not both. Data is typically available with a 1-day lag (varies by query; the error for a too-recent date names the latest available day) and may be revised by a few percent over the following days. No earlier than 2026-01-01.

  format: date

#### Headers

- `"anthropic-version": optional string`

  The version of the Claude API you want to use.

  Read more about versioning and our version history [here](https://platform.claude.com/docs/en/api/versioning?sdk=http).

#### Returns

- `data: array of AnalyticsProjectActivity`

  - `created_at: string or null`

    Project creation timestamp in RFC 3339 format. Null if the project was deleted before attribution was recorded.

    format: date-time

  - `created_by: AnalyticsUser or null`

    User who created the project. Null if the project was deleted before attribution was recorded, or if the creator's account no longer exists.

    - `type: "user"`

      Object type. Always `user`.

      default: user

    - `id: string`

      Tagged user identifier (e.g. `user_...`)

    - `email_address: string`

      Email address of the user

  - `distinct_conversation_count: number or null`

    Number of distinct conversations in the project. Null on aggregated rows where a distinct count cannot be computed.

  - `distinct_user_count: number`

    Number of distinct users who used the project on the requested day, or, in date-range mode, over the requested window — recomputed as an exact distinct count over the window, never a sum of per-day values.

  - `message_count: number`

    Number of messages sent in the project on the requested day

  - `project_id: string`

    Tagged project identifier (e.g. `claude_proj_...`)

  - `project_name: string`

    Name of the project

  - `rbac_group_id: optional string or null`

    Tagged RBAC group identifier (`rbac_group_...`), matching the spend-limits API spelling. Present only when the request grouped by `rbac_group_id`.

  - `rbac_group_name: optional string or null`

    Resolved RBAC group display name, alongside `rbac_group_id` when name resolution is available. Null if the group has been deleted or its name could not be resolved; `rbac_group_id` remains the stable key.

  - `user_id: optional string or null`

    Tagged user identifier (e.g. `user_...`). Present only when the request grouped by `user_id`.

- `next_page: string or null`

  Opaque cursor for the next page, or null if no more results

#### Example

```bash
curl https://api.anthropic.com/v1/organizations/analytics/apps/chat/projects \
    -H 'anthropic-version: 2026-10-21' \
    -H "Authorization: Bearer $ANTHROPIC_API_KEY"
```

##### Response (200)

```json
{
  "data": [
    {
      "created_at": "2019-12-27T18:11:19.117Z",
      "created_by": {
        "id": "id",
        "email_address": "email_address",
        "type": "user"
      },
      "distinct_conversation_count": 0,
      "distinct_user_count": 0,
      "message_count": 0,
      "project_id": "project_id",
      "project_name": "project_name",
      "rbac_group_id": "rbac_group_id",
      "rbac_group_name": "rbac_group_name",
      "user_id": "user_id"
    }
  ],
  "next_page": "next_page"
}
```