---
title: Compliance Settings
url: https://platform.claude.com/docs/en/api/organization/compliance_settings
---

# Compliance Settings

## Get Compliance Settings

**GET** `/v1/organizations/compliance_settings`

Retrieve your organization's Compliance Settings.

Compliance Settings is a singleton resource: there is exactly one per
organization, addressed without an identifier. The `state` field reflects
whether the Compliance API is enabled. An organization with a parent
organization reads the state inherited from the parent's configuration, or
`enabled` if the Compliance API is on for that organization by itself.

### Headers

- `"anthropic-version": optional string`

  The version of the Claude API you want to use.

  Read more about versioning and our version history [here](https://platform.claude.com/docs/en/api/versioning?sdk=http).

### Returns

- `OrganizationComplianceSettings object`

  - `type: "compliance_settings"`

    default: compliance_settings

  - `state: ComplianceSettingsState`

    Whether the Compliance API is enabled for this organization.

    - `ComplianceSettingsStateEnabled object`

      - `type: "enabled"`

        default: enabled

    - `ComplianceSettingsStateDisabled object`

      - `type: "disabled"`

        default: disabled

### Example

```bash
curl https://api.anthropic.com/v1/organizations/compliance_settings \
    -H 'anthropic-version: 2026-10-21' \
    -H "Authorization: Bearer $ANTHROPIC_API_KEY"
```

#### Response (200)

```json
{
  "state": {
    "type": "enabled"
  },
  "type": "compliance_settings"
}
```

### Example (Claude Platform on AWS)

```bash
curl https://aws-external-anthropic.$AWS_REGION.api.aws/v1/organizations/compliance_settings \
    -H 'anthropic-version: 2026-10-21' \
    --aws-sigv4 "aws:amz:$AWS_REGION:aws-external-anthropic" \
    --user "$AWS_ACCESS_KEY_ID:$AWS_SECRET_ACCESS_KEY" \
    -H "x-amz-security-token: $AWS_SESSION_TOKEN" \
    -H "anthropic-workspace-id: $ANTHROPIC_AWS_WORKSPACE_ID"
```

## Update Compliance Settings

**POST** `/v1/organizations/compliance_settings`

Update your organization's Compliance Settings.

Setting `state` to `enabled` turns on the Compliance API and begins
capturing organization activity events. Setting it to `disabled` turns
both off. Access Transparency events are an exception: they are still
captured while the Compliance API is disabled, and the Compliance API
activity feed returns them once it is enabled again. `state` reflects
whether the Compliance API is enabled.

A request that sets `state` to its current value succeeds and leaves the
resource unchanged. Automated provisioning never disables compliance
settings.

A `disabled` request that would turn the Compliance API off can be refused
with a 400 error (`error_code` `compliance_api_in_use`) if the organization
has a feature that requires it. The error message says which feature.

### Headers

- `"anthropic-version": optional string`

  The version of the Claude API you want to use.

  Read more about versioning and our version history [here](https://platform.claude.com/docs/en/api/versioning?sdk=http).

### Body parameters

- `state: ComplianceSettingsStateParam`

  Desired state. Accepts the string shorthand "enabled" or "disabled" in place of the object form; the response always returns the canonical object form.

  - `ComplianceSettingsStateEnabledParam object`

    - `type: "enabled"`

  - `ComplianceSettingsStateDisabledParam object`

    - `type: "disabled"`

### Returns

- `OrganizationComplianceSettings object`

  - `type: "compliance_settings"`

    default: compliance_settings

  - `state: ComplianceSettingsState`

    Whether the Compliance API is enabled for this organization.

    - `ComplianceSettingsStateEnabled object`

      - `type: "enabled"`

        default: enabled

    - `ComplianceSettingsStateDisabled object`

      - `type: "disabled"`

        default: disabled

### Errors

Any method can also return the general [HTTP errors](https://platform.claude.com/docs/en/api/errors?sdk=http).

Each code below is the value of `error.details.error_code` in the response body.

- `compliance_api_in_use` (HTTP status 400)

  The Compliance API can't be disabled because the organization has a feature that requires it. The error message says which feature. For help, contact Anthropic support.

- `sandbox_egress_restricted` (HTTP status 403)

  The request came from a Claude sandbox with restricted network access, which is not allowed to make this request. Send it from outside the sandbox, or from a sandbox with unrestricted network access.

### Example

```bash
curl https://api.anthropic.com/v1/organizations/compliance_settings \
    -H 'Content-Type: application/json' \
    -H 'anthropic-version: 2026-10-21' \
    -H "Authorization: Bearer $ANTHROPIC_API_KEY" \
    -d '{
          "state": {
            "type": "enabled"
          }
        }'
```

#### Response (200)

```json
{
  "state": {
    "type": "enabled"
  },
  "type": "compliance_settings"
}
```

### Example (Claude Platform on AWS)

```bash
curl https://aws-external-anthropic.$AWS_REGION.api.aws/v1/organizations/compliance_settings \
    -H 'Content-Type: application/json' \
    -H 'anthropic-version: 2026-10-21' \
    --aws-sigv4 "aws:amz:$AWS_REGION:aws-external-anthropic" \
    --user "$AWS_ACCESS_KEY_ID:$AWS_SECRET_ACCESS_KEY" \
    -H "x-amz-security-token: $AWS_SESSION_TOKEN" \
    -H "anthropic-workspace-id: $ANTHROPIC_AWS_WORKSPACE_ID" \
    -d '{
          "state": {
            "type": "enabled"
          }
        }'
```

## Domain types

### Compliance API In Use Error Details

- `ComplianceAPIInUseErrorDetails object`

  - `error_code: "compliance_api_in_use"`

### Compliance Settings State

- `ComplianceSettingsState = ComplianceSettingsStateEnabled or ComplianceSettingsStateDisabled`

  - `ComplianceSettingsStateEnabled object`

    - `type: "enabled"`

      default: enabled

  - `ComplianceSettingsStateDisabled object`

    - `type: "disabled"`

      default: disabled

### Compliance Settings State Disabled

- `ComplianceSettingsStateDisabled object`

  - `type: "disabled"`

    default: disabled

### Compliance Settings State Disabled Param

- `ComplianceSettingsStateDisabledParam object`

  - `type: "disabled"`

### Compliance Settings State Enabled

- `ComplianceSettingsStateEnabled object`

  - `type: "enabled"`

    default: enabled

### Compliance Settings State Enabled Param

- `ComplianceSettingsStateEnabledParam object`

  - `type: "enabled"`

### Compliance Settings State Param

- `ComplianceSettingsStateParam = ComplianceSettingsStateEnabledParam or ComplianceSettingsStateDisabledParam`

  - `ComplianceSettingsStateEnabledParam object`

    - `type: "enabled"`

  - `ComplianceSettingsStateDisabledParam object`

    - `type: "disabled"`

### Organization Compliance Settings

- `OrganizationComplianceSettings object`

  - `type: "compliance_settings"`

    default: compliance_settings

  - `state: ComplianceSettingsState`

    Whether the Compliance API is enabled for this organization.

    - `ComplianceSettingsStateEnabled object`

      - `type: "enabled"`

        default: enabled

    - `ComplianceSettingsStateDisabled object`

      - `type: "disabled"`

        default: disabled

## Errors

### compliance_api_in_use

HTTP status 400

- `error_code: "compliance_api_in_use"`

  The Compliance API can't be disabled because the organization has a feature that requires it. The error message says which feature. For help, contact Anthropic support.

  - `details: ComplianceAPIInUseErrorDetails`

    - `error_code: "compliance_api_in_use"`