---
title: Connectors
url: https://platform.claude.com/docs/en/api/organization/analytics/connectors
---

# Connectors

## Get Connector Usage

**GET** `/v1/organizations/analytics/connectors`

Get per-connector usage for a given day, with cursor-based pagination.

Returns connector usage metrics for the organization, sorted by connector
name. Connector names are normalized from their various sources — for
example, "Atlassian MCP server" and "mcp-atlassian" both appear as
"atlassian". Use `group_by[]` to break usage out per member, per RBAC
group, or per product surface, and `filter[]` to scope results; the
parameter descriptions list the supported dimensions. Available to
organizations on a Claude Enterprise plan. Requires an API key with the
`read:analytics` scope.

### Query parameters

- `date: optional string`

  UTC date in YYYY-MM-DD format. The day to get connector usage for. Data is typically available with a 1-day lag (varies by query; the error for a too-recent date names the latest available day) and may be revised by a few percent over the following days. No earlier than 2026-01-01.

  format: date

- `ending_date: optional string`

  UTC date in YYYY-MM-DD format. End of the date range (exclusive); only valid with `starting_date`. Data is typically available with a 1-day lag (varies by query; the error for a too-recent date names the latest available day), so this can be at most today — which is also the default when omitted, resolved once when the first page is served and reused for the rest of the pagination sequence. At most 366 days after `starting_date`.

  format: date

- `"filter[]": optional array of string`

  Filters as `dimension:value`, e.g. `filter[]=rbac_group_id:{id}`. Repeat the param for OR within a dimension and across dimensions for AND. Supported dimensions on this endpoint: `connector_name`, `product`, `rbac_group_id`, `user_id`. Value forms: `connector_name` matches case-insensitively, a display name such as 'GitHub MCP' also matches its normalized stored form ('github'), and for rows whose `connector_name` is an opaque connector id the connector's display name (`connector_display_name`) also matches; `product` is one of `chat_cowork_unified`, `chat`, `claude_code`, `cowork`, or `office_agent`; `rbac_group_id` takes the tagged id (`rbac_group_...`, as emitted in responses and by the spend-limits API) or a bare group UUID, and matches users who held the group at any point during each covered UTC day (time-of-usage attribution); `user_id` takes a tagged user id (`user_...`), as emitted in responses. An unsupported dimension returns 400. At most 100 entries. `chat_cowork_unified` is accepted as a `product` value only where Chat and Cowork unified is available.

  maxItems: 100

- `"group_by[]": optional array of AnalyticsConnectorGroupBy`

  Dimensions to break results out by (e.g. `group_by[]=user_id`). Supported on this endpoint: `product`, `rbac_group_id`, `user_id`. Grouped rows carry the requested dimension values as additional fields and paginate like ungrouped responses via `next_page`; an unsupported dimension returns 400. `rbac_group_id` attributes a user to every group they held at any point during each covered UTC day, so grouped rows are not an exclusive partition and can sum above org-level totals. At most 100 entries.

  maxItems: 100

  - `"product"`

  - `"rbac_group_id"`

  - `"user_id"`

- `limit: optional number`

  Number of results per page (1-1000, default 100).

  minimum: 1, maximum: 1000

- `order: optional AnalyticsOrder`

  Sort direction: `asc` or `desc`. Defaults to `asc` for the endpoint's sort column and to `desc` when `order_by` names a metric (a top-N ranking). Applies to `order_by`, or to the endpoint's default sort field when `order_by` is omitted.

  - `"asc"`

  - `"desc"`

- `order_by: optional string`

  Sort field. Supported on this endpoint: `connector_name`, `distinct_user_count`, `read_call_count`, `unclassified_call_count`, `write_call_count`. An unsupported value returns 400. The default is `connector_name`. Sending it, or `order` without `order_by`, returns 400 if the request also has `group_by[]` or a filter on `product`, `rbac_group_id`, or `user_id`. `read_call_count`, `write_call_count`, and `unclassified_call_count` return 400 when the requested dates include a day before 2026-05-29.

- `page: optional string`

  Opaque cursor from a previous response's `next_page` field.

- `starting_date: optional string`

  UTC date in YYYY-MM-DD format. Start of a date range (inclusive). Enables rollup mode: one row per entity aggregated over the whole range — addable counters are summed across days, and a distinct count is never summed where summing could double-count (a field's range value is recomputed exactly over the window, approximate with typical error under 2%, null, or — for the creation-event counts, whose per-day values cannot overlap — a per-day sum that is itself exact; each field's own description says which). Use either `date` or `starting_date`, not both. Data is typically available with a 1-day lag (varies by query; the error for a too-recent date names the latest available day) and may be revised by a few percent over the following days. No earlier than 2026-01-01.

  format: date

### Headers

- `"anthropic-version": optional string`

  The version of the Claude API you want to use.

  Read more about versioning and our version history [here](https://platform.claude.com/docs/en/api/versioning?sdk=http).

### Returns

- `data: array of AnalyticsConnectorActivity`

  - `chat_metrics: AnalyticsConnectorChatMetrics`

    Claude.ai activity metrics for a single connector on a given day.

    - `distinct_conversation_connector_used_count: number or null`

      Number of distinct conversations in which the connector was used. Approximate (typical error <2%) in date-range mode. Null on aggregated rows where a distinct count cannot be computed.

  - `claude_code_metrics: AnalyticsConnectorClaudeCodeMetrics`

    Claude Code activity metrics for a single connector on a given day.

    - `distinct_session_connector_used_count: number or null`

      Number of distinct Claude Code sessions in which the connector was used. Approximate (typical error <2%) in date-range mode. Null on aggregated rows where a distinct count cannot be computed.

  - `connector_display_name: string or null`

    Human-readable display name for rows whose `connector_name` is an opaque connector id rather than a readable name, resolved at request time from the organization's connectors (including connectors that have since been removed). `connector_name` remains the row's stable key for sorting and pagination, and `filter[]=connector_name:{value}` also matches these rows by display name. Display names are not unique, and the same connector's claude.ai usage can appear under a separate row with a readable `connector_name`. Null when `connector_name` is already a readable name, when the id cannot be resolved to one of the organization's connectors, or when display-name resolution is not enabled for this organization.

  - `connector_name: string`

    Name of the connector. Some rows carry an opaque connector id here instead of a readable name; `connector_display_name` holds the resolved name for those rows.

  - `cowork_metrics: AnalyticsConnectorCoworkMetrics`

    Cowork activity metrics for a single connector on a given day.

    - `distinct_session_connector_used_count: number or null`

      Number of distinct Cowork sessions in which the connector was used. Approximate (typical error <2%) in date-range mode. Null on aggregated rows where a distinct count cannot be computed.

  - `distinct_user_count: number`

    Number of distinct users who used the connector on the requested day, or, in date-range mode, over the requested window — recomputed as an exact distinct count over the window, never a sum of per-day values.

  - `individual_auth_distinct_user_count: number or null`

    Number of distinct users whose use of this connector on the requested day ran on their own individual credential, connected through their own consent flow. Companion bucket to `managed_auth_distinct_user_count`, which carries the measurement, attribution, and null rules. Users whose requests used no stored credential count in neither bucket.

  - `managed_auth_distinct_user_count: number or null`

    Number of distinct users whose use of this connector on the requested day ran on Enterprise Managed Auth (an organization-managed credential provisioned through the organization's identity provider), read from the token record each request used. Null, never 0, when managed-auth reporting is not enabled for the organization, the value cannot be attributed to the row, no credentialed requests and no managed-token mint events (a managed credential being provisioned for a user's use of the connector) were observed that day, or the day predates 2026-07-01, the first day the backing data exists (forward-only data, no backfill). When credentialed requests or mint events were observed and attributed, both managed-auth fields populate, reporting 0 for a bucket with no users; the two counts are independent, not a partition — a user whose requests that day used both kinds of credential counts in both. Mint events carry user but not surface attribution, so they count as observed auth activity on `user_id` and `rbac_group_id` cuts — attributed to the user the credential was provisioned for — but never on a cut that references `product` (group or filter). Date-range rollup mode (`starting_date`/`ending_date`) computes both fields exactly over the window — distinct users with at least one qualifying day — when the whole window starts on or after 2026-07-01, with the null-versus-0 and mint-event rules applying with the window in place of the day; a range starting earlier reports every managed-auth field as null, never a partial-window value.

  - `office_metrics: AnalyticsConnectorOfficeMetrics`

    Office Agent activity metrics for a single connector on a given day, broken out by Office product.

    - `excel: AnalyticsConnectorOfficeProductMetrics`

      Office Agent activity metrics for a single connector on a given day within one Office product.

      - `distinct_session_connector_used_count: number or null`

        Number of distinct Office Agent sessions in which the connector was used. Approximate (typical error <2%) in date-range mode. Null on aggregated rows where a distinct count cannot be computed.

    - `outlook: AnalyticsConnectorOfficeProductMetrics`

      Office Agent activity metrics for a single connector on a given day within one Office product.

    - `powerpoint: AnalyticsConnectorOfficeProductMetrics`

      Office Agent activity metrics for a single connector on a given day within one Office product.

    - `word: AnalyticsConnectorOfficeProductMetrics`

      Office Agent activity metrics for a single connector on a given day within one Office product.

  - `read_call_count: number or null`

    Number of connector tool calls on the requested day whose trusted read-only annotation marked them read-only. Call count, not distinct users. Every call recorded on a classified surface lands in exactly one of `read_call_count`, `write_call_count`, or `unclassified_call_count`, so the three sum to the day's classified calls. Classification is forward-only per surface: claude.ai from 2026-06-01, Claude Code from 2026-05-30, Claude in Office from 2026-05-29, Cowork from 2026-06-02 (Cowork clients predating annotation forwarding land in `unclassified_call_count`). Null, never 0, when the value cannot be stated: the read/write split is not enabled for this organization, or the day predates 2026-05-29. For a date-range total, sum the per-day values, but treat a window that extends before 2026-05-29 as null rather than summing only its covered days — date-range rollup mode (`starting_date`/`ending_date`) applies both rules server-side.

  - `unclassified_call_count: number or null`

    Number of connector tool calls on the requested day with no trusted read-only annotation — the annotation is optional in the MCP spec and is discarded when connector access controls are active, so unclassified calls are common. This field shows how much of the day's classified activity the read/write split actually covers. Call count, not distinct users. One of the three call-classification buckets; see `read_call_count` for the per-surface data-start dates, null conditions, and date-range guidance.

  - `write_call_count: number or null`

    Number of connector tool calls on the requested day whose trusted read-only annotation marked them not read-only. Call count, not distinct users. One of the three call-classification buckets; see `read_call_count` for the per-surface data-start dates, null conditions, and date-range guidance.

  - `chat_cowork_unified_metrics: optional AnalyticsConnectorChatCoworkUnifiedMetrics or null`

    Connector use recorded while members had Chat and Cowork unified (Cowork's features inside claude.ai chat) turned on, split into chat conversations and Cowork sessions. A count is null in date-range mode where it cannot be computed. Omitted from the response where Chat and Cowork unified is not available.

    - `chat: AnalyticsConnectorChatCoworkUnifiedChatMetrics`

      A connector's use in chat conversations recorded while members had
      Chat and Cowork unified turned on.

      - `distinct_conversation_connector_used_count: number or null`

        Same measure as `chat_metrics.distinct_conversation_connector_used_count`, for activity recorded while members had Chat and Cowork unified turned on. Approximate (typical error <2%) in date-range mode. Null on aggregated rows where a distinct count cannot be computed.

    - `sessions: AnalyticsConnectorChatCoworkUnifiedSessionsMetrics`

      A connector's use in Cowork sessions recorded while members had
      Chat and Cowork unified turned on.

      - `distinct_session_connector_used_count: number or null`

        Same measure as `cowork_metrics.distinct_session_connector_used_count`, for activity recorded while members had Chat and Cowork unified turned on. Approximate (typical error <2%) in date-range mode. Null on aggregated rows where a distinct count cannot be computed.

  - `product: optional string or null`

    Product that produced this row's activity: one of `chat`, `claude_code`, `cowork`, `office_agent`, or `chat_cowork_unified` (Chat and Cowork unified). These are the canonical Cost & Usage product names; an `office_agent` row's per-surface breakdown is in its `office_metrics`. On `/plugins` only `cowork`, `claude_code` and `chat_cowork_unified` occur (the only surfaces with plugin attribution); on `/artifacts` only `chat`, `claude_code`, `cowork` and `chat_cowork_unified` occur (the surfaces that create artifacts); `/apps/chat/projects` does not support the product dimension (a `product` entry in `group_by[]` or `filter[]` there is rejected). Present only when the request grouped by `product`.

  - `rbac_group_id: optional string or null`

    Tagged RBAC group identifier (`rbac_group_...`), matching the spend-limits API spelling. Present only when the request grouped by `rbac_group_id`.

  - `rbac_group_name: optional string or null`

    Resolved RBAC group display name, alongside `rbac_group_id` when name resolution is available. Null if the group has been deleted or its name could not be resolved; `rbac_group_id` remains the stable key.

  - `user_id: optional string or null`

    Tagged user identifier (e.g. `user_...`). Present only when the request grouped by `user_id`.

- `next_page: string or null`

  Opaque cursor for the next page, or null if no more results

### Example

```bash
curl https://api.anthropic.com/v1/organizations/analytics/connectors \
    -H 'anthropic-version: 2026-10-21' \
    -H "Authorization: Bearer $ANTHROPIC_API_KEY"
```

#### Response (200)

```json
{
  "data": [
    {
      "chat_metrics": {
        "distinct_conversation_connector_used_count": 0
      },
      "claude_code_metrics": {
        "distinct_session_connector_used_count": 0
      },
      "connector_display_name": "connector_display_name",
      "connector_name": "connector_name",
      "cowork_metrics": {
        "distinct_session_connector_used_count": 0
      },
      "distinct_user_count": 0,
      "individual_auth_distinct_user_count": 0,
      "managed_auth_distinct_user_count": 0,
      "office_metrics": {
        "excel": {
          "distinct_session_connector_used_count": 0
        },
        "outlook": {
          "distinct_session_connector_used_count": 0
        },
        "powerpoint": {
          "distinct_session_connector_used_count": 0
        },
        "word": {
          "distinct_session_connector_used_count": 0
        }
      },
      "read_call_count": 0,
      "unclassified_call_count": 0,
      "write_call_count": 0,
      "chat_cowork_unified_metrics": {
        "chat": {
          "distinct_conversation_connector_used_count": 0
        },
        "sessions": {
          "distinct_session_connector_used_count": 0
        }
      },
      "product": "product",
      "rbac_group_id": "rbac_group_id",
      "rbac_group_name": "rbac_group_name",
      "user_id": "user_id"
    }
  ],
  "next_page": "next_page"
}
```