---
title: Create a Telemetry Destination
url: https://platform.claude.com/docs/en/api/organization/telemetry_destinations/create
---

# Create a Telemetry Destination

**POST** `/v1/organizations/telemetry_destinations`

Register an OpenTelemetry destination for the organization.

The destination starts in state `enabled`. An organization can have at most 10 destinations, including disabled ones.

See the [OpenTelemetry export guide](https://platform.claude.com/docs/en/manage-claude/opentelemetry/api?sdk=http#add-a-destination) to learn more about adding a destination.

## Headers

- `"anthropic-version": optional string`

  The version of the Claude API you want to use.

  Read more about versioning and our version history [here](https://platform.claude.com/docs/en/api/versioning?sdk=http).

## Body parameters

- `endpoint_url: string`

  The base URL of your collector's OTLP/HTTP endpoint, for example `https://gateway.example.com`.

  The URL must use `https` and a hostname, not an IP address. The port, if given, must be 443. The URL must not contain a query string, a fragment, or a username and password. At most 2,048 characters.

  A path prefix, such as `/otlp`, is allowed. Don't include the per-signal path (`/v1/traces`), because the API appends it on delivery. If your collector takes traces on another path, also set `traces.endpoint_url`.

  minLength: 1, maxLength: 2048

- `workspaces: TelemetryDestinationWorkspacesParams`

  Which of the organization's workspaces the destination covers.

  - `TelemetryDestinationWorkspacesAllParams object`

    Cover every workspace of the organization. Doesn't take `workspace_ids`.

    An update that sets `all` empties the destination's workspace list.

    - `type: "all"`

  - `TelemetryDestinationWorkspacesIncludeParams object`

    Cover only the workspaces on the list.

    - `type: "include"`

    - `workspace_ids: optional array of string`

      The IDs of the workspaces on the destination's list (`wrkspc_...`). At most 100 per request.

      On create, these workspaces become the destination's list. If you leave `workspace_ids` out, the list starts empty. If the API refuses one of the IDs, it doesn't create the destination.

      On update, `workspace_ids` replaces the whole list. A workspace that stays on the list keeps its entry and its `created_at`. An empty array empties the list. If you leave `workspace_ids` out and the type stays the same, the list doesn't change. If you leave it out and the type changes, the new list starts empty. After a change to `include` without `workspace_ids`, the destination doesn't cover any workspace until one is added. After a change to `exclude` without `workspace_ids`, it covers every workspace.

      An ID sent more than once is added once. An archived workspace can't be added to a list. An update can keep an archived workspace that is already on the list.

  - `TelemetryDestinationWorkspacesExcludeParams object`

    Cover every workspace of the organization except the workspaces on the list.

    - `type: "exclude"`

    - `workspace_ids: optional array of string`

      The IDs of the workspaces on the destination's list (`wrkspc_...`). At most 100 per request.

      On create, these workspaces become the destination's list. If you leave `workspace_ids` out, the list starts empty. If the API refuses one of the IDs, it doesn't create the destination.

      On update, `workspace_ids` replaces the whole list. A workspace that stays on the list keeps its entry and its `created_at`. An empty array empties the list. If you leave `workspace_ids` out and the type stays the same, the list doesn't change. If you leave it out and the type changes, the new list starts empty. After a change to `include` without `workspace_ids`, the destination doesn't cover any workspace until one is added. After a change to `exclude` without `workspace_ids`, it covers every workspace.

      An ID sent more than once is added once. An archived workspace can't be added to a list. An update can keep an archived workspace that is already on the list.

- `display_name: optional string or null`

  Human-readable name for the destination. Optional. 1 to 255 characters.

- `headers: optional map[string]`

  Request headers that the API sends with every delivery, typically your collector's authentication header (for example `authorization`).

  The API never returns the values. Reads show only `header_names`.

  At most 20 headers. Names are at most 128 characters. Two names can't differ only in case. Values are printable ASCII, at most 4,096 characters, and can't begin or end with a space. Names and values together are at most 16,384 bytes.

  Reserved names are rejected, for example `host`, `cookie`, `user-agent`, and names that start with `content-`, `proxy-`, `x-forwarded-`, or `anthropic-`. For this check, `_` in a name counts as `-`.

- `traces: optional TelemetryDestinationTracesParams or null`

  The settings for the traces that the destination receives. If you leave it out, every setting takes its default.

  - `content_mode: optional TelemetryDestinationContentMode or null`

    What the exported spans contain. Defaults to `metadata_only` on create.

    On update, `null` sets `metadata_only`.

    - `"metadata_only"`

      The spans contain identifiers, timing, status, token counts, and similar metadata. They don't contain prompt text, completion text, or tool inputs and outputs.

    - `"content"`

      The spans contain the same metadata as `metadata_only`, plus message and tool content.

      An organization with a data-handling restriction, such as under HIPAA, can't choose this mode. The API exports only metadata for such an organization, even to a destination that already has `content`.

  - `enabled: optional boolean`

    Whether the destination receives traces. Defaults to true on create. It cannot be null.

  - `endpoint_url: optional string or null`

    The full URL of your collector's traces endpoint, for a collector that takes traces on a path other than `/v1/traces`. The API posts traces to it exactly as given and appends nothing.

    The same rules as for the destination's `endpoint_url` apply, except that any path is allowed. It must have the same scheme, host, and port as the destination's `endpoint_url`. At most 2,048 characters.

    On create, `null` is the same as leaving it out. On update, `null` removes it. The API then posts traces to the destination's `endpoint_url` with `/v1/traces` appended. A change of this URL alone keeps the registered headers.

    maxLength: 2048

  - `max_content_bytes: optional number or null`

    The most bytes of content that one exported span can contain, from 1 up to the API's maximum. `null` sets no bound, so only the API's maximum applies.

    On create, leaving it out is the same as `null`. The error for a value above the maximum states the maximum.

    format: int32

## Returns

- `TelemetryDestination object`

  An OpenTelemetry destination: an OTLP/HTTP endpoint, the request headers sent with every delivery to it, what the exported spans contain, and which workspaces it covers. A destination belongs to an organization. A workspace's spans go to every enabled destination that covers it.

  - `type: "telemetry_destination"`

  - `id: string`

    The unique ID of the destination (`tdst_...`).

  - `created_at: string`

    Time the destination was created.

    format: date-time

  - `delivery_health: TelemetryDestinationDeliveryHealth`

    The most recent delivery results for this destination.

    - `traces: TelemetryDestinationSignalDeliveryHealth`

      The most recent results of the deliveries of spans to this destination.

      - `last_error: string or null`

        A message that describes the most recent failed delivery to the destination, or `null` if no delivery has failed yet.

        Examples are `temporary DNS failure`, `TLS failure`, `timeout`, `connection failure`, `invalid address`, `HTTP error (status 503)`, and `redirect (status 301)`. The message is `invalid address` both for a hostname that doesn't exist and for an address that isn't publicly routable. It never contains the endpoint's response body, a header value, a network address, or TLS details.

        `last_error` and `last_error_at` always change together. A later successful delivery doesn't clear them. If `last_success_at` is later than `last_error_at`, a delivery has succeeded since this failure.

        See the [OpenTelemetry export guide](https://platform.claude.com/docs/en/manage-claude/opentelemetry/api?sdk=http#delivery-errors) to learn the likely cause of each error.

      - `last_error_at: string or null`

        Time of the failure that `last_error` describes. Changes together with `last_error`. Null until a delivery first fails.

        format: date-time

      - `last_success_at: string or null`

        Time of the most recent successful delivery to the destination, or `null` if no delivery has succeeded yet.

        format: date-time

  - `display_name: string or null`

    Human-readable name for the destination. Null when none was set.

  - `endpoint_url: string`

    The base URL of the destination's OTLP/HTTP endpoint, exactly as registered.

    The API appends the per-signal path, such as `/v1/traces`, on delivery, unless `traces.endpoint_url` is set.

  - `header_names: array of string`

    Names of the registered request headers. Header values are write-only and are never returned.

  - `state: TelemetryDestinationState`

    Whether the destination receives deliveries.

    - `TelemetryDestinationStateEnabled object`

      The telemetry destination receives the spans of the workspaces that it covers.

      - `type: "enabled"`

    - `TelemetryDestinationStateDisabled object`

      The API doesn't deliver anything to the telemetry destination.

      Spans produced while it is disabled aren't delivered later.

      - `type: "disabled"`

      - `reason: TelemetryDestinationDisabledReason`

        Whether a caller or the API disabled the destination and, when the API did, why. Read-only.

        - `TelemetryDestinationDisabledReasonCaller object`

          A caller disabled the destination with an update that set `state` to `disabled`.

          - `type: "caller"`

        - `TelemetryDestinationDisabledReasonSustainedFailure object`

          The API disabled the destination because deliveries to it failed, with no successful delivery in between, for longer than a threshold that Anthropic configures and that is not part of this contract. The reason is `invalid_address` instead when the most recent failed delivery failed with an invalid address.

          - `type: "sustained_failure"`

        - `TelemetryDestinationDisabledReasonInvalidAddress object`

          The API disabled the destination because deliveries to it failed for longer than the same threshold as for `sustained_failure`, and the most recent failed delivery failed with an invalid address: the DNS answer says that the endpoint's hostname doesn't exist or doesn't have an address, or the address that the API would connect to isn't publicly routable or is reserved, for example a loopback, link-local, private-network, or cloud-metadata address. The API doesn't connect to such an address, and retries the delivery a bounded number of times as it does after a timeout. A timeout or a server failure of the DNS lookup is a temporary DNS failure instead, not an invalid address.

          - `type: "invalid_address"`

        - `TelemetryDestinationDisabledReasonRedirect object`

          The API disabled the destination because the endpoint answered a delivery with a 3xx status. Redirects are never followed, and one such answer disables the destination at once.

          - `type: "redirect"`

  - `traces: TelemetryDestinationTraces`

    The destination's settings for the traces it receives.

    - `content_mode: TelemetryDestinationContentMode`

      What the exported spans contain.

      - `"metadata_only"`

        The spans contain identifiers, timing, status, token counts, and similar metadata. They don't contain prompt text, completion text, or tool inputs and outputs.

      - `"content"`

        The spans contain the same metadata as `metadata_only`, plus message and tool content.

        An organization with a data-handling restriction, such as under HIPAA, can't choose this mode. The API exports only metadata for such an organization, even to a destination that already has `content`.

    - `enabled: boolean`

      Whether the destination receives traces. A destination whose `enabled` is false keeps its other settings.

    - `endpoint_url: string or null`

      The full URL that the API posts traces to, exactly as registered, or `null` if the destination doesn't have one.

      When it is `null`, the API posts traces to the destination's `endpoint_url` with `/v1/traces` appended.

    - `max_content_bytes: number or null`

      The most bytes of content that one exported span can contain, or `null` if only the API's maximum applies.

      Content means model prompts and responses, and tool inputs and outputs. The API shortens longer content to this size before it delivers the span. A destination whose `content_mode` is `metadata_only` keeps this value. It applies once `content_mode` is `content`.

      format: int32

  - `updated_at: string`

    Time of the last change to the destination's configuration or state. Changes to `delivery_health` don't change it.

    An update that sets a header value always changes it, even when the value is the same as before. Adding or removing a single workspace on the destination's list doesn't change it. An update that changes the list does.

    format: date-time

  - `workspaces: TelemetryDestinationWorkspaces`

    Which of the organization's workspaces the destination covers.

    - `TelemetryDestinationWorkspacesAll object`

      The destination covers every workspace of the organization, including the default workspace, archived workspaces, and workspaces created later. It doesn't have a list.

      - `type: "all"`

    - `TelemetryDestinationWorkspacesInclude object`

      The destination covers the workspaces on its list, and no others.

      - `type: "include"`

    - `TelemetryDestinationWorkspacesExclude object`

      The destination covers every workspace of the organization except the workspaces on its list. A workspace created later is covered until it is added to the list.

      - `type: "exclude"`

## Example

```bash
curl https://api.anthropic.com/v1/organizations/telemetry_destinations \
    -H 'Content-Type: application/json' \
    -H 'anthropic-version: 2026-10-21' \
    -H "Authorization: Bearer $ANTHROPIC_API_KEY" \
    -d '{
          "endpoint_url": "https://gateway.example.com",
          "workspaces": {
            "type": "all"
          }
        }'
```

### Response (200)

```json
{
  "id": "id",
  "created_at": "2019-12-27T18:11:19.117Z",
  "delivery_health": {
    "traces": {
      "last_error": "last_error",
      "last_error_at": "2019-12-27T18:11:19.117Z",
      "last_success_at": "2019-12-27T18:11:19.117Z"
    }
  },
  "display_name": "display_name",
  "endpoint_url": "endpoint_url",
  "header_names": [
    "string"
  ],
  "state": {
    "type": "enabled"
  },
  "traces": {
    "content_mode": "metadata_only",
    "enabled": true,
    "endpoint_url": "endpoint_url",
    "max_content_bytes": 0
  },
  "type": "telemetry_destination",
  "updated_at": "2019-12-27T18:11:19.117Z",
  "workspaces": {
    "type": "all"
  }
}
```

## Example (Claude Platform on AWS)

```bash
curl https://aws-external-anthropic.$AWS_REGION.api.aws/v1/organizations/telemetry_destinations \
    -H 'Content-Type: application/json' \
    -H 'anthropic-version: 2026-10-21' \
    --aws-sigv4 "aws:amz:$AWS_REGION:aws-external-anthropic" \
    --user "$AWS_ACCESS_KEY_ID:$AWS_SECRET_ACCESS_KEY" \
    -H "x-amz-security-token: $AWS_SESSION_TOKEN" \
    -H "anthropic-workspace-id: $ANTHROPIC_AWS_WORKSPACE_ID" \
    -d '{
          "endpoint_url": "https://gateway.example.com",
          "workspaces": {
            "type": "all"
          }
        }'
```

## Example (Google Cloud, Anthropic managed)

```bash
curl https://claude.googleapis.com/v1/projects/$ANTHROPIC_GOOGLE_CLOUD_PROJECT/locations/global/claudeOrganization/invoke/v1/organizations/telemetry_destinations \
    -H 'Content-Type: application/json' \
    -H 'anthropic-version: 2026-10-21' \
    -H "Authorization: Bearer $(gcloud auth application-default print-access-token)" \
    -d '{
          "endpoint_url": "https://gateway.example.com",
          "workspaces": {
            "type": "all"
          }
        }'
```