---
title: Create External Key
url: https://platform.claude.com/docs/en/api/organization/external_keys/create
---

# Create External Key

**POST** `/v1/organizations/external_keys`

Create an external key config owned by the caller's organization.

## Headers

- `"anthropic-version": optional string`

  The version of the Claude API you want to use.

  Read more about versioning and our version history [here](https://platform.claude.com/docs/en/api/versioning?sdk=http).

## Body parameters

- `provider_config: AWSExternalKeyConfig or GCPExternalKeyConfig or AzureExternalKeyConfigParam`

  KMS provider identity and auth coordinates.

  - `AWSExternalKeyConfig object`

    - `type: "aws"`

    - `kms_arn: string`

      Full ARN of the AWS KMS key. On Claude Platform on AWS, alias ARNs are rejected, and your organization's own key must be a single-Region key.

      maxLength: 2048

    - `region: optional string or null`

      AWS region. Derived from `kms_arn` if omitted.

    - `role_arn: optional string or null`

      **Deprecated**: Leave this field out.

      IAM role ARN. This field is ignored.

  - `GCPExternalKeyConfig object`

    - `type: "gcp"`

    - `key_name: string`

      Full resource name of the Cloud KMS key.

  - `AzureExternalKeyConfigParam object`

    Azure Key Vault provider configuration.

    - `type: "azure"`

    - `key_name: string`

      Name of the key within the vault.

    - `tenant_id: string`

      Azure AD tenant ID.

    - `vault_uri: string`

      Key Vault data-plane URI — `https://{vault-name}.vault.azure.net` or `https://{hsm-name}.managedhsm.azure.net`.

    - `client_id: optional string or null`

      Azure AD application (client) ID. Omit to use Anthropic's multitenant app. Provide only if using a single-tenant app registration in the customer's directory.

- `display_name: optional string or null`

  Human-friendly display name.

  minLength: 1, maxLength: 255

- `geo: optional "us"`

  Data residency geo. Only `us` is supported.

- `user_profile_id: optional string or null`

  ID of a user profile to bind the key to. A user profile represents one of your customers: bind a customer's key to that customer's user profile. A key bound to a user profile can only be attached to a Workspace that has the same user profile, and the binding cannot be changed later. Omit this field only for your organization's own key, never a customer's. A key created without a user profile ID can't be attached to a Workspace that has a user profile, and you can't add one to the key later.

## Returns

- `ExternalKey object`

  CMEK external key config belonging to the caller's organization.

  Configs are organization-scoped. Workspaces attach to a config; once any
  workspace references it, the provider fields become effectively immutable
  (existing encrypted data needs the config for decrypt).

  - `type: "external_key"`

    default: external_key

  - `id: string`

    Identifier of the external key config: a tagged ID prefixed `ekey_`, or, on Claude Platform on AWS, an AWS KMS key's ARN.

  - `attachment: ExternalKeyAttachedAttachment or ExternalKeyUnattachedAttachment`

    Whether any workspace uses this config to encrypt its data — counting live and archived workspaces (an archived workspace's data remains encrypted under the config), excluding deleted ones. Only an attached config is used by the encryption path; an `unattached` config is inert and can be deleted.

    - `ExternalKeyAttachedAttachment object`

      - `type: "attached"`

        default: attached

    - `ExternalKeyUnattachedAttachment object`

      - `type: "unattached"`

        default: unattached

  - `created_at: string`

    format: date-time

  - `display_name: string or null`

    Human-friendly display name. Null if none was set.

  - `geo: string`

    Data residency geo. Selects the region this key is used in.

  - `provider_config: AWSExternalKeyConfig or GCPExternalKeyConfig or AzureExternalKeyConfig`

    KMS provider identity and auth coordinates.

    - `AWSExternalKeyConfig object`

      - `type: "aws"`

      - `kms_arn: string`

        Full ARN of the AWS KMS key. On Claude Platform on AWS, alias ARNs are rejected, and your organization's own key must be a single-Region key.

        maxLength: 2048

      - `region: optional string or null`

        AWS region. Derived from `kms_arn` if omitted.

      - `role_arn: optional string or null`

        **Deprecated**: Leave this field out.

        IAM role ARN. This field is ignored.

    - `GCPExternalKeyConfig object`

      - `type: "gcp"`

      - `key_name: string`

        Full resource name of the Cloud KMS key.

    - `AzureExternalKeyConfig object`

      - `type: "azure"`

      - `key_name: string`

        Name of the key within the vault.

      - `tenant_id: string`

        Azure AD tenant ID.

      - `vault_uri: string`

        Key Vault data-plane URI — `https://{vault-name}.vault.azure.net` or `https://{hsm-name}.managedhsm.azure.net`.

      - `client_id: optional string or null`

        Azure AD application (client) ID. Omit to use Anthropic's multitenant app. Provide only if using a single-tenant app registration in the customer's directory.

  - `updated_at: string`

    format: date-time

  - `user_profile_id: string or null`

    ID of the user profile the key is bound to, or null if the key is not bound to one. A key bound to a user profile can only be attached to a Workspace that has the same user profile. A key that isn't bound can only be attached to a Workspace that has no user profile.

## Errors

Any method can also return the general [HTTP errors](https://platform.claude.com/docs/en/api/errors?sdk=http).

Each code below is the value of `error.details.error_code` in the response body.

- `user_profile_not_found` (HTTP status 400)

  The request depends on a user profile that does not exist in the organization or is no longer active. The request either names this user profile by ID, or names a resource, such as an External Key, that is bound to it.

- `sandbox_egress_restricted` (HTTP status 403)

  The request came from a Claude sandbox with restricted network access, which is not allowed to make this request. Send it from outside the sandbox, or from a sandbox with unrestricted network access.

## Example

```bash
curl https://api.anthropic.com/v1/organizations/external_keys \
    -H 'Content-Type: application/json' \
    -H 'anthropic-version: 2026-10-21' \
    -H "Authorization: Bearer $ANTHROPIC_API_KEY" \
    -d '{
          "provider_config": {
            "kms_arn": "arn:aws:kms:us-east-1:111122223333:key/abcd1234-5678-90ab-cdef-000011112222",
            "type": "aws"
          },
          "user_profile_id": "uprof_01SDCCSbTxrXDpWc1phhtcfK"
        }'
```

### Response (200)

```json
{
  "id": "ekey_01SDCCSbTxrXDpWc1phhtcfK",
  "attachment": {
    "type": "attached"
  },
  "created_at": "2024-10-30T23:58:27.427722Z",
  "display_name": "prod-us-key",
  "geo": "us",
  "provider_config": {
    "kms_arn": "arn:aws:kms:us-east-1:111122223333:key/abcd1234-5678-90ab-cdef-000011112222",
    "type": "aws",
    "region": "us-east-1",
    "role_arn": "arn:aws:iam::111122223333:role/anthropic-cmek"
  },
  "type": "external_key",
  "updated_at": "2024-10-30T23:58:27.427722Z",
  "user_profile_id": "uprof_01SDCCSbTxrXDpWc1phhtcfK"
}
```

## Example (Claude Platform on AWS)

```bash
curl https://aws-external-anthropic.$AWS_REGION.api.aws/v1/organizations/external_keys \
    -H 'Content-Type: application/json' \
    -H 'anthropic-version: 2026-10-21' \
    --aws-sigv4 "aws:amz:$AWS_REGION:aws-external-anthropic" \
    --user "$AWS_ACCESS_KEY_ID:$AWS_SECRET_ACCESS_KEY" \
    -H "x-amz-security-token: $AWS_SESSION_TOKEN" \
    -H "anthropic-workspace-id: $ANTHROPIC_AWS_WORKSPACE_ID" \
    -d '{
          "provider_config": {
            "kms_arn": "arn:aws:kms:us-east-1:111122223333:key/abcd1234-5678-90ab-cdef-000011112222",
            "type": "aws"
          },
          "user_profile_id": "uprof_01SDCCSbTxrXDpWc1phhtcfK"
        }'
```

## Example (Google Cloud, Anthropic managed)

```bash
curl https://claude.googleapis.com/v1/projects/$ANTHROPIC_GOOGLE_CLOUD_PROJECT/locations/global/claudeOrganization/invoke/v1/organizations/external_keys \
    -H 'Content-Type: application/json' \
    -H 'anthropic-version: 2026-10-21' \
    -H "Authorization: Bearer $(gcloud auth application-default print-access-token)" \
    -d '{
          "provider_config": {
            "kms_arn": "arn:aws:kms:us-east-1:111122223333:key/abcd1234-5678-90ab-cdef-000011112222",
            "type": "aws"
          },
          "user_profile_id": "uprof_01SDCCSbTxrXDpWc1phhtcfK"
        }'
```