---
title: Create Federation Issuer
url: https://platform.claude.com/docs/en/api/organization/federation/issuers/create
---

# Create Federation Issuer

**POST** `/v1/organizations/federation_issuers`

**Requires an OAuth access token with the `org:admin` scope**, from `ant auth login --scope org:admin` or a workload identity federation rule; Admin API keys are not accepted. See [Manage WIF with the Admin API](https://platform.claude.com/docs/en/manage-claude/wif-admin-api?sdk=http).

Register an OIDC issuer that Anthropic will trust for workload identity
federation in your organization.

The `jwks` field controls how the issuer's signing keys are obtained and
takes one of three shapes selected by `type`: `discovery` (resolve keys
through OIDC discovery), `explicit_url` (fetch keys from a fixed JWKS
URL), or `inline` (provide a static key set). When `jwks.type` is
`discovery` and no `discovery_base` is set, the issuer URL must be
publicly reachable over HTTPS so Anthropic can fetch the discovery
document; for `explicit_url` and `inline` modes the issuer URL is only
matched as the JWT's `iss` claim and is not fetched.

## Headers

- `"anthropic-version": optional string`

  The version of the Claude API you want to use.

  Read more about versioning and our version history [here](https://platform.claude.com/docs/en/api/versioning?sdk=http).

## Body parameters

- `issuer_url: string`

  The `iss` claim value to match against.

  minLength: 1

- `name: string`

  Slug identifier (lowercase, digits, hyphens). Unique within the organization; a duplicate name returns 409.

  minLength: 1, maxLength: 255

- `check_jti: optional boolean or null`

  Whether the jwt-bearer exchange enforces JTI single-use (replay protection) for tokens from this issuer. Defaults to true. Applies only to assertions carrying a `jti` claim; tokens without one are accepted without single-use enforcement.

- `jwks: optional JWKSDiscovery or JWKSExplicitURL or JWKSInline`

  How signing keys are obtained. Defaults to OIDC discovery.

  - `JWKSDiscovery object`

    JWKS via the issuer's OIDC discovery document.

    - `type: "discovery"`

    - `ca_cert_pem: optional string or null`

      Optional custom CA (PEM) for TLS verification of the JWKS fetch.

      maxLength: 8192

    - `discovery_base: optional string or null`

      Set when the discovery URL differs from `issuer_url`.

  - `JWKSExplicitURL object`

    JWKS fetched from a fixed endpoint.

    - `type: "explicit_url"`

    - `url: string`

      JWKS endpoint.

      minLength: 1

    - `ca_cert_pem: optional string or null`

      Optional custom CA (PEM) for TLS verification of the JWKS fetch.

      maxLength: 8192

  - `JWKSInline object`

    JWKS supplied directly; no network fetch.

    - `type: "inline"`

    - `keys: array of map[unknown]`

      Inline JWK objects.

      minItems: 1

- `max_jwt_lifetime_seconds: optional number or null`

  Maximum allowed iat→exp spread for assertions from this issuer (1-176400 seconds, i.e. up to 49h). Defaults to 3600 (1h). Assertions must carry both `iat` and `exp`; a missing `iat` is rejected.

  minimum: 1, maximum: 176400

## Returns

- `FederationIssuer object`

  Registered external OIDC identity provider.

  Records an external IdP the organization trusts for the RFC 7523
  jwt-bearer grant. The `issuer_url` must match the JWT `iss` claim exactly.

  - `type: "federation_issuer"`

    default: federation_issuer

  - `id: string`

    Tagged ID of the federation issuer.

  - `archived_at: string or null`

    If set, all rules referencing this issuer reject token exchange.

    format: date-time

  - `archived_by_actor_id: string or null`

    Tagged ID (`user_`/`svac_`) of the actor that archived this issuer.

  - `check_jti: boolean`

    Whether the jwt-bearer exchange enforces JTI single-use (replay protection) for tokens from this issuer. Applies only to assertions carrying a `jti` claim; tokens without one are accepted without single-use enforcement.

  - `created_at: string`

    When this issuer was created.

    format: date-time

  - `created_by_actor_id: string or null`

    Tagged ID (`user_`/`svac_`) of the actor that created this issuer.

  - `issuer_url: string`

    The `iss` claim value. Incoming JWTs must match exactly.

  - `jwks: JWKSDiscovery or JWKSExplicitURL or JWKSInline`

    How signing keys are obtained for signature verification.

    - `JWKSDiscovery object`

      JWKS via the issuer's OIDC discovery document.

      - `type: "discovery"`

      - `ca_cert_pem: optional string or null`

        Optional custom CA (PEM) for TLS verification of the JWKS fetch.

        maxLength: 8192

      - `discovery_base: optional string or null`

        Set when the discovery URL differs from `issuer_url`.

    - `JWKSExplicitURL object`

      JWKS fetched from a fixed endpoint.

      - `type: "explicit_url"`

      - `url: string`

        JWKS endpoint.

        minLength: 1

      - `ca_cert_pem: optional string or null`

        Optional custom CA (PEM) for TLS verification of the JWKS fetch.

        maxLength: 8192

    - `JWKSInline object`

      JWKS supplied directly; no network fetch.

      - `type: "inline"`

      - `keys: array of map[unknown]`

        Inline JWK objects.

        minItems: 1

  - `jwks_polling_disabled_at: string or null`

    If set, Anthropic's JWKS poller has paused polling for this issuer after repeated fetch failures. Re-enable by sending `jwks_polling_disabled: false` via the issuer update endpoint (POST) once the upstream JWKS endpoint is fixed. You may need a Console session for this if the issuer backs a rule with any scope other than `workspace:developer` or `workspace:inference`. See [Permissions and constraints](https://platform.claude.com/docs/en/manage-claude/wif-admin-api?sdk=http#permissions-and-constraints).

    format: date-time

  - `max_jwt_lifetime_seconds: number`

    Maximum allowed iat→exp spread for assertions from this issuer (1-176400 seconds, i.e. up to 49h). Assertions must carry both `iat` and `exp`; a missing `iat` is rejected.

  - `name: string`

    Admin-chosen slug identifier.

  - `poll_status: FederationIssuerPollStatus or null`

    Live state of Anthropic's JWKS polling for this issuer. Populated on both single-issuer retrieval and list responses, including archived issuers. Typically null for inline-key issuers (no polling), or when poll status is temporarily unavailable or polling has not started yet.

    - `consecutive_failures: number`

      Consecutive fetch failures since the last success.

    - `last_fetched_at: string or null`

      When the last successful fetch completed.

      format: date-time

    - `next_poll_at: string or null`

      When the next fetch is scheduled. Null if paused.

      format: date-time

  - `updated_at: string`

    When this issuer was last updated.

    format: date-time

  - `updated_by_actor_id: string or null`

    Tagged ID (`user_`/`svac_`) of the actor that last updated this issuer.

## Errors

Any method can also return the general [HTTP errors](https://platform.claude.com/docs/en/api/errors?sdk=http).

Each code below is the value of `error.details.error_code` in the response body.

- `sandbox_egress_restricted` (HTTP status 403)

  The request came from a Claude sandbox with restricted network access, which is not allowed to make this request. Send it from outside the sandbox, or from a sandbox with unrestricted network access.

## Example

```bash
curl https://api.anthropic.com/v1/organizations/federation_issuers \
    -H 'Content-Type: application/json' \
    -H 'anthropic-version: 2026-10-21' \
    -H "Authorization: Bearer $ANTHROPIC_API_KEY" \
    -d '{
          "issuer_url": "https://token.actions.githubusercontent.com",
          "name": "github-actions"
        }'
```

### Response (200)

```json
{
  "id": "fdis_01SDCCSbTxrXDpWc1phhtcfK",
  "archived_at": "2019-12-27T18:11:19.117Z",
  "archived_by_actor_id": "archived_by_actor_id",
  "check_jti": true,
  "created_at": "2024-10-30T23:58:27.427722Z",
  "created_by_actor_id": "created_by_actor_id",
  "issuer_url": "https://token.actions.githubusercontent.com",
  "jwks": {
    "type": "discovery",
    "ca_cert_pem": "ca_cert_pem",
    "discovery_base": "discovery_base"
  },
  "jwks_polling_disabled_at": "2019-12-27T18:11:19.117Z",
  "max_jwt_lifetime_seconds": 0,
  "name": "github-actions",
  "poll_status": {
    "consecutive_failures": 0,
    "last_fetched_at": "2019-12-27T18:11:19.117Z",
    "next_poll_at": "2019-12-27T18:11:19.117Z"
  },
  "type": "federation_issuer",
  "updated_at": "2024-10-30T23:58:27.427722Z",
  "updated_by_actor_id": "updated_by_actor_id"
}
```