---
title: Create Federation Rule
url: https://platform.claude.com/docs/en/api/organization/federation/rules/create
---

# Create Federation Rule

**POST** `/v1/organizations/federation_rules`

**Requires an OAuth access token with the `org:admin` scope**, from `ant auth login --scope org:admin` or a workload identity federation rule; Admin API keys are not accepted. See [Manage WIF with the Admin API](https://platform.claude.com/docs/en/manage-claude/wif-admin-api?sdk=http).

Create a federation rule owned by your organization.

The referenced issuer and the target service account must already exist
in the same organization; invalid references are rejected with a 400
error. The workspace reference is validated. Membership is not checked
at rule creation: token exchange resolves a single enabled workspace per
call and is rejected unless the target service account is a member of
that workspace (it is implicitly a member of the default workspace).
Rules on well-known shared issuers (GitHub Actions, GitLab, Buildkite,
Terraform Cloud, Google) must constrain tenant identity via an
identity-bearing claim, a tenant-pinning subject prefix (such as
`repo:YOUR_ORG/...`), or a CEL condition referencing one of those
identity claims (e.g. `claims.repository_owner`). With an OAuth token, you can
manage rules whose `oauth_scope` is `workspace:developer` or
`workspace:inference`. For other scopes, you may need a Console session. See
[Permissions and
constraints](https://platform.claude.com/docs/en/manage-claude/wif-admin-api?sdk=http#permissions-and-constraints).

## Headers

- `"anthropic-version": optional string`

  The version of the Claude API you want to use.

  Read more about versioning and our version history [here](https://platform.claude.com/docs/en/api/versioning?sdk=http).

## Body parameters

- `issuer_id: string`

  Tagged ID of the federation issuer.

- `match: FederationRuleMatch`

  Conditions the verified JWT must satisfy for this rule to apply. At least one of `subject_prefix` (other than a wildcard-only value like `*`), `claims`, or `condition` is required; `audience` alone is not sufficient, and neither is an `iss` entry in `claims` that equals the issuer's own `issuer_url`.

  - `audience: optional string or null`

    Exact match against the `aud` claim (any element if array). When omitted, the JWT's `aud` must still equal Anthropic's expected audience for the issuer; setting this field overrides that default.

    maxLength: 1024

  - `claims: optional map[string] or null`

    Exact-match `{claim: value}` pairs against top-level claims. Only string-valued claims can be matched; use `condition` for non-string claims.

  - `condition: optional string or null`

    CEL expression over claims for logic the structural fields can't express. Must evaluate to a boolean and may reference only the `claims` variable; a constant-true expression (such as `true`) is rejected with 400.

    maxLength: 4096

  - `subject_prefix: optional string or null`

    Match the verified JWT `sub` claim. Exact match unless the value ends with `*`, in which case it is a prefix match. Example: `repo:my-org/my-repo:ref:refs/heads/main`.

    maxLength: 1024

- `name: string`

  Slug identifier (lowercase, digits, hyphens). Unique within the organization; a duplicate name returns 409.

  minLength: 1, maxLength: 255

- `oauth_scope: string`

  Space-separated OAuth scopes. With an OAuth token, you can set `workspace:developer` or `workspace:inference`. To set other scopes, such as `org:admin`, you may need a Console session. See [Permissions and constraints](https://platform.claude.com/docs/en/manage-claude/wif-admin-api?sdk=http#permissions-and-constraints).

  minLength: 1

- `target: ServiceAccountTarget`

  Identity that tokens minted via this rule act as. Currently always a `service_account` target.

  - `type: "service_account"`

  - `service_account_id: string`

    Tagged ID of the service account to mint tokens for.

  - `service_account_name: optional string or null`

    Service account's display name at read time. Ignored on writes.

- `applies_to_all_workspaces: optional boolean`

  When true, enable this rule for every workspace in the org (including workspaces created later).

- `attributes: optional map[string] or null`

  CEL expressions `{name: expr}` extracting named values from claims. Not yet supported; any non-empty value is rejected with 400.

- `description: optional string or null`

  Optional free-text description.

  maxLength: 2000

- `token_lifetime_seconds: optional number`

  Lifetime in seconds for access tokens minted via this rule (60-86400). Defaults to 3600 (1h). Minted tokens are capped at `max(60, min(this value, 2 × remaining assertion validity))` seconds.

  minimum: 60, maximum: 86400

- `workspace_id: optional string or null`

  Tagged ID of the workspace to enable this rule for. Required unless `applies_to_all_workspaces` is true. Additional workspaces can be added via the `/federation_rules/{federation_rule_id}/workspaces` sub-resource.

## Returns

- `FederationRule object`

  Authorization rule binding an external OIDC identity to Anthropic.

  Evaluates the match conditions and mints an OAuth access token for the
  resolved target, scoped to a single workspace where the rule is enabled
  (chosen by the caller at exchange time when the rule is enabled for more
  than one). For rules enabled via `workspace_ids` or
  `applies_to_all_workspaces`, the target service account must be a member
  of that workspace (it is implicitly a member of the default workspace);
  rules carrying only the legacy `workspace_id` binding do not enforce
  this.

  - `type: "federation_rule"`

    default: federation_rule

  - `id: string`

    Tagged ID of the federation rule.

  - `applies_to_all_workspaces: boolean`

    When true, this rule is enabled for every workspace in the org (including ones created after the rule). `workspace_ids` is ignored at exchange time.

  - `archived_at: string or null`

    If set, this rule is archived and rejects token exchange.

    format: date-time

  - `archived_by_actor_id: string or null`

    Tagged ID (`user_`/`svac_`) of the actor that archived this rule.

  - `attributes: map[string] or null`

    CEL expressions extracting named values from claims. Not yet supported; always null.

  - `created_at: string`

    When this rule was created.

    format: date-time

  - `created_by_actor_id: string or null`

    Tagged ID (`user_`/`svac_`) of the actor that created this rule.

  - `description: string or null`

    Optional free-text description.

  - `issuer_id: string`

    Tagged ID of the issuer whose tokens this rule accepts.

  - `issuer_name: string or null`

    Issuer's display name at read time.

  - `match: FederationRuleMatch`

    Conditions the verified JWT must satisfy for this rule to apply. All populated matcher fields must pass.

    - `audience: optional string or null`

      Exact match against the `aud` claim (any element if array). When omitted, the JWT's `aud` must still equal Anthropic's expected audience for the issuer; setting this field overrides that default.

      maxLength: 1024

    - `claims: optional map[string] or null`

      Exact-match `{claim: value}` pairs against top-level claims. Only string-valued claims can be matched; use `condition` for non-string claims.

    - `condition: optional string or null`

      CEL expression over claims for logic the structural fields can't express. Must evaluate to a boolean and may reference only the `claims` variable; a constant-true expression (such as `true`) is rejected with 400.

      maxLength: 4096

    - `subject_prefix: optional string or null`

      Match the verified JWT `sub` claim. Exact match unless the value ends with `*`, in which case it is a prefix match. Example: `repo:my-org/my-repo:ref:refs/heads/main`.

      maxLength: 1024

  - `name: string`

    Admin-chosen slug identifier.

  - `oauth_scope: string`

    Space-separated OAuth scopes granted on the minted token.

  - `target: ServiceAccountTarget`

    What this rule targets. Check `type` before reading the other fields. Tokens minted via a rule whose target `type` is `service_account` act as that service account.

    - `type: "service_account"`

    - `service_account_id: string`

      Tagged ID of the service account to mint tokens for.

    - `service_account_name: optional string or null`

      Service account's display name at read time. Ignored on writes.

  - `token_lifetime_seconds: number`

    Lifetime in seconds of access tokens minted via this rule. Minted tokens are capped at `max(60, min(this value, 2 × remaining assertion validity))` seconds.

  - `updated_at: string`

    When this rule was last updated.

    format: date-time

  - `updated_by_actor_id: string or null`

    Tagged ID (`user_`/`svac_`) of the actor that last updated this rule.

  - `workspace_id: string or null`

    Legacy single-workspace binding. Prefer `workspace_ids` and the `/federation_rules/{federation_rule_id}/workspaces` sub-resource for managing workspace enablement.

  - `workspace_ids: array of string`

    Tagged IDs of the workspaces this rule is enabled for. May be empty for older rules that only carry the legacy `workspace_id` binding. Ignored at exchange time when `applies_to_all_workspaces` is true (the list may still be non-empty).

## Errors

Any method can also return the general [HTTP errors](https://platform.claude.com/docs/en/api/errors?sdk=http).

Each code below is the value of `error.details.error_code` in the response body.

- `sandbox_egress_restricted` (HTTP status 403)

  The request came from a Claude sandbox with restricted network access, which is not allowed to make this request. Send it from outside the sandbox, or from a sandbox with unrestricted network access.

## Example

```bash
curl https://api.anthropic.com/v1/organizations/federation_rules \
    -H 'Content-Type: application/json' \
    -H 'anthropic-version: 2026-10-21' \
    -H "Authorization: Bearer $ANTHROPIC_API_KEY" \
    -d '{
          "issuer_id": "fdis_01SDCCSbTxrXDpWc1phhtcfK",
          "match": {
            "claims": {
              "event_name": "push",
              "ref": "refs/heads/main",
              "repository_id": "123456789",
              "repository_owner_id": "987654321"
            }
          },
          "name": "prod-deploy-pipeline",
          "oauth_scope": "workspace:developer",
          "target": {
            "service_account_id": "svac_01SDCCSbTxrXDpWc1phhtcfK",
            "type": "service_account"
          },
          "workspace_id": "wrkspc_01AbCdEfGhJkLmNpQrStUvWx"
        }'
```

### Response (200)

```json
{
  "id": "fdrl_01SDCCSbTxrXDpWc1phhtcfK",
  "applies_to_all_workspaces": true,
  "archived_at": "2019-12-27T18:11:19.117Z",
  "archived_by_actor_id": "archived_by_actor_id",
  "attributes": {
    "foo": "string"
  },
  "created_at": "2024-10-30T23:58:27.427722Z",
  "created_by_actor_id": "created_by_actor_id",
  "description": "description",
  "issuer_id": "issuer_id",
  "issuer_name": "issuer_name",
  "match": {
    "audience": "audience",
    "claims": {
      "foo": "string"
    },
    "condition": "condition",
    "subject_prefix": "subject_prefix"
  },
  "name": "prod-deploy-pipeline",
  "oauth_scope": "oauth_scope",
  "target": {
    "service_account_id": "svac_01SDCCSbTxrXDpWc1phhtcfK",
    "type": "service_account",
    "service_account_name": "service_account_name"
  },
  "token_lifetime_seconds": 0,
  "type": "federation_rule",
  "updated_at": "2024-10-30T23:58:27.427722Z",
  "updated_by_actor_id": "updated_by_actor_id",
  "workspace_id": "workspace_id",
  "workspace_ids": [
    "string"
  ]
}
```