---
title: Create Invite
url: https://platform.claude.com/docs/en/api/organization/invites/create
---

# Create Invite

**POST** `/v1/organizations/invites`

Invite a user to join the organization by email.

On plans that draw members from a finite pool of purchased seats, the invite automatically consumes a seat from the lowest tier with availability; there is no seat-tier parameter. When no seat is free the request fails with a 400 error rather than purchasing a seat.

## Headers

- `"anthropic-version": optional string`

  The version of the Claude API you want to use.

  Read more about versioning and our version history [here](https://platform.claude.com/docs/en/api/versioning?sdk=http).

## Body parameters

- `email: string`

  Email of the User.

  format: email

- `role: "billing" or "claude_code_user" or "developer" or 2 more`

  Role for the invited User.

  The accepted values depend on the organization type. Console and API organizations accept `user`, `developer`, `billing`, and `claude_code_user`; `admin` cannot be assigned through the API. Claude Enterprise organizations accept `user` and `managed`; inviting with the `managed` role requires the `write:rbac_groups` scope in addition to `write:members`.

  - `"billing"`

  - `"claude_code_user"`

  - `"developer"`

  - `"managed"`

  - `"user"`

- `rbac_group_ids: optional array of string`

  RBAC group IDs to assign to the User when the Invite is accepted. A non-empty array is accepted only for a Claude Enterprise organization with RBAC groups, and requires the key to carry the `write:rbac_groups` scope.

  maxItems: 100

## Returns

- `OrganizationInvite object`

  - `type: "invite"`

    Object type.

    For Invites, this is always `"invite"`.

    default: invite

  - `id: string`

    ID of the Invite.

  - `accepted_at: string or null`

    RFC 3339 datetime string indicating when the Invite was accepted, or null.

    format: date-time

  - `created_by: OrganizationInviteActor or null`

    Who sent the Invite: a User, a service account, an API key or Anthropic. Null if the sender isn't recorded.

    - `OrganizationInviteUserActor object`

      - `type: "user_actor"`

        Actor type. Always `"user_actor"` for a User.

        default: user_actor

      - `user_id: string`

        ID of the User who sent the Invite.

    - `OrganizationInviteServiceAccountActor object`

      - `type: "service_account_actor"`

        Actor type. Always `"service_account_actor"` for a service account.

        default: service_account_actor

      - `service_account_id: string`

        ID of the service account that sent the Invite.

    - `OrganizationInviteAdminAPIKeyActor object`

      - `type: "admin_api_key_actor"`

        Actor type. Always `"admin_api_key_actor"` for an Admin API key.

        default: admin_api_key_actor

      - `admin_api_key_id: string`

        ID of the Admin API key that sent the Invite.

    - `OrganizationInviteAPIActor object`

      - `type: "api_actor"`

        Actor type. Always `"api_actor"` for an API key.

        default: api_actor

      - `api_key_id: string`

        ID of the API key that sent the Invite.

    - `OrganizationInviteAnthropicActor object`

      - `type: "anthropic_actor"`

        Actor type. Always `"anthropic_actor"` for Anthropic staff.

        default: anthropic_actor

      - `email_address: unknown or null`

        Always null. Anthropic staff aren't named.

  - `email: string`

    Email of the User being invited.

  - `expires_at: string`

    RFC 3339 datetime string indicating when the Invite expires.

    format: date-time

  - `invited_at: string`

    RFC 3339 datetime string indicating when the Invite was created.

    format: date-time

  - `rbac_group_ids: array of string`

    RBAC group IDs recorded on the Invite (Claude Enterprise organizations), to be assigned to the User when the Invite is accepted. `[]` when none.

  - `role: OrganizationRole`

    Organization role of the User.

    - `"admin"`

    - `"billing"`

    - `"claude_code_user"`

    - `"developer"`

    - `"managed"`

    - `"membership_admin"`

    - `"owner"`

    - `"primary_owner"`

    - `"user"`

  - `status: "accepted" or "deleted" or "expired" or "pending"`

    Status of the Invite.

    - `"accepted"`

    - `"deleted"`

    - `"expired"`

    - `"pending"`

## Errors

Any method can also return the general [HTTP errors](https://platform.claude.com/docs/en/api/errors?sdk=http).

Each code below is the value of `error.details.error_code` in the response body.

- `already_member` (HTTP status 400)

  The email address already belongs to a user in the organization. The message names the user.

- `cannot_invite_emails_with_unverified_domains` (HTTP status 400)

  The email address's domain is not one of the verified domains of the organization's parent organization.

- `email_domain_not_allowed` (HTTP status 400)

  The organization restricts invites to an allowed list of email domains, and the list is empty or does not include the email address's domain.

- `invite_already_exists` (HTTP status 400)

  A pending invite already exists for the email address. The message names the invite.

- `org_member_limit_exceeded` (HTTP status 400)

  The organization has reached the member limit that Anthropic set for it. Pending invites count toward the limit.

- `rbac_group_grants_owner_access` (HTTP status 400)

  A role attached to an RBAC Group in the request grants owner access, so this API does not add members to that group (directly or through an invite), remove its members, or delete it. Make the change in the organization's admin settings in Claude.

- `rbac_group_owner_access_unconfirmed` (HTTP status 400)

  The API could not finish checking whether an RBAC Group in the request grants owner access, so it made no change. Retrying the same request will not help. Make the change in the organization's admin settings in Claude.

- `sandbox_egress_restricted` (HTTP status 403)

  The request came from a Claude sandbox with restricted network access, which is not allowed to make this request. Send it from outside the sandbox, or from a sandbox with unrestricted network access.

## Example

```bash
curl https://api.anthropic.com/v1/organizations/invites \
    -H 'Content-Type: application/json' \
    -H 'anthropic-version: 2026-10-21' \
    -H "Authorization: Bearer $ANTHROPIC_API_KEY" \
    -d '{
          "email": "user@example.com",
          "role": "user"
        }'
```

### Response (200)

```json
{
  "id": "invite_015gWxCN9Hfg2QhZwTK7Mdeu",
  "accepted_at": "2019-12-27T18:11:19.117Z",
  "created_by": {
    "type": "user_actor",
    "user_id": "user_01WxYzAbCdEfGhJkMnPqRsTu"
  },
  "email": "user@example.com",
  "expires_at": "2024-11-20T23:58:27.427722Z",
  "invited_at": "2024-10-30T23:58:27.427722Z",
  "rbac_group_ids": [
    "string"
  ],
  "role": "admin",
  "status": "pending",
  "type": "invite"
}
```