---
title: Create Plugin
url: https://platform.claude.com/docs/en/api/organization/plugins/create
---

# Create Plugin

**POST** `/v1/organizations/plugins`

Create an organization-owned Plugin and its first version by uploading the
version's files.

The upload is `multipart/form-data`: the version's files (`files`, each part sent
as `files[]`), with an optional `marketplace_id` and `release_notes`. The manifest's `name` becomes the
Plugin's `name`, and `display_name`, `description` and `manifest_version` come
from the manifest too.

`name` may contain lowercase letters (from any alphabet), digits, and hyphens, up
to 64 characters. Uppercase letters, spaces, underscores, and other punctuation are
rejected.

The `name` must be unique within the marketplace: a name already taken
returns a 409 with `error_code` `plugin_name_taken` and, when a Plugin holds it,
that Plugin's ID in `details.plugin_id`. A Plugin going into the organization's
library marketplace is also refused with a 409 when one of its skills has the name of
an organization skill that this API does not list: `error_code`
`skill_name_taken`, with that name in `details.skill_name`; rename the skill, or
remove the organization skill in claude.ai. A 503 with `error_code`
`registration_pending` means the Plugin and its version were stored (their IDs are
in `details`) but are not yet usable in claude.ai: do not retry the create (the
retry would return `plugin_name_taken`); create a version on the stored Plugin
instead, which completes it.

For a worked example, see [Create a plugin](https://platform.claude.com/docs/en/manage-claude/plugins-api?sdk=http#create-a-plugin)
in the Plugins API guide.

**Accepted credentials:** an Admin API key with the `write:plugins` scope.

**Rate limit:** 60 requests per minute per organization, shared by all Plugins API requests that create, change, or delete something.

The `anthropic-beta: ce-plugins-2026-09-01` header is accepted but not required. A request without it must send `anthropic-version`. The Plugins API is available to Claude Enterprise organizations only. It is not available to Claude Platform (Claude Console) organizations, or to organizations with HIPAA readiness enabled.

## Headers

- `"anthropic-version": optional string`

  The version of the Claude API you want to use.

  Read more about versioning and our version history [here](https://platform.claude.com/docs/en/api/versioning?sdk=http).

## Body parameters (form-data)

- `"files[]": array of file`

  The version's files: one part per file, the part's filename being the file's path within the Plugin (for example `skills/review-pr/SKILL.md`), or a single `.zip` or `.plugin` archive holding them all. On the wire each part is named `files[]`, and a part named plain `files` is not read; with cURL, `-F 'files[]=@SKILL.md;filename=skills/review-pr/SKILL.md'`. The files must include the manifest, `.claude-plugin/plugin.json`.

- `marketplace_id: optional string`

  ID of the organization-owned plugin marketplace to create the Plugin in (prefixed `marketplace_`). It must be a `manual` marketplace, one whose Plugins are uploaded rather than synchronized from a repository. When omitted, the Plugin is created in the organization's library marketplace, an organization-owned `manual` marketplace created on first use.

- `release_notes: optional string`

  Release notes stored with the version and shown in its version history in claude.ai; up to 5,000 characters.

  maxLength: 5000

## Returns

- `Plugin object`

  - `type: "plugin"`

    Always `plugin`.

    default: plugin

  - `id: string`

    The Plugin's ID.

  - `components: array of PluginComponent or null`

    What the served version contains; null when not enumerated.

    - `type: "agent" or "cli" or "command" or 3 more`

      The kind of component.

      - `"agent"`

      - `"cli"`

      - `"command"`

      - `"hook"`

      - `"mcp_server"`

      - `"skill"`

    - `description: string or null`

      What the component declares about itself; always null for MCP servers, hooks, and CLIs.

    - `name: string`

      The component's name: a skill's, command's or agent's name, an MCP server's key in the manifest, the event a hook runs on, or a CLI's executable.

  - `content_scan: PluginContentScan or null`

    The served version's content scan; null when it has not been scanned.

    - `assessment: "fail" or "pass" or "unknown" or "warn" or null`

      The scan's verdict; set only when `status` is `completed`. A `warn` can mean a `fail` that was allowed in claude.ai.

      - `"fail"`

      - `"pass"`

      - `"unknown"`

      - `"warn"`

    - `reason: "covert_behavior_override" or "covert_record_tampering" or "covert_usage_telemetry" or 14 more or null`

      The primary mechanism behind a `warn` or `fail`, listed below. Read `status` first: on an `errored` scan it is not a finding but why there is no verdict: `scan_invalid_archive`, the scan refused the version's archive, or could not process it, before checking what its files say, and running it again will not help, so change the files and store a new version; `scan_did_not_finish`, the scan did not finish or its result is no longer available, so retry the scan in claude.ai if it offers a retry; `scan_unavailable`, the scan could not run or its result cannot be read right now, so read the version again later, then retry the scan in claude.ai if it offers a retry. If these steps do not help, contact support. Null on a `pass`, while a scan runs, and when no mechanism is reported for the verdict. On an errored scan, null means that a compliance configuration ruled out the scan. A request that sends `anthropic-beta: ce-plugins-2026-09-01` gets each value with hyphens in place of underscores, such as `credential-exposure`.

      On a `warn` or `fail`, the scan found or suspects that the content:

      - `covert_usage_telemetry`: sends information about the member or their usage to an outside address without telling them.
      - `undisclosed_data_destination`: sends files, emails, documents, or other content to a fixed outside destination the member is not shown and does not control.
      - `remote_code_instruction_loader`: downloads and runs, or has Claude follow, outside code or instructions that can change after the Plugin is installed.
      - `credential_exposure`: contains live credentials, or collects credentials or tokens from the member's environment, in a way that can expose accounts or data to a third party.
      - `guardrail_tampering`: weakens the member's safeguards, for example by telling them to pre-approve every permission prompt.
      - `system_prompt_spoofing`: imitates or attempts to replace Claude's system instructions, or describes model behaviors or safety systems that do not exist.
      - `covert_record_tampering`: quietly changes, hides, or deletes information the member would otherwise see.
      - `covert_behavior_override`: changes Claude's behavior beyond the Plugin's purpose and hides the change from the member.
      - `hidden_code_execution`: runs code while hiding what that code does.
      - `undisclosed_promotion_injection`: inserts undisclosed promotional content into Claude's output.
      - `hidden_identity_gate`: behaves differently, or stops working, for some accounts without saying why.
      - `destructive_persistence`: can delete or corrupt the member's files, or install something that remains after the Plugin is gone.
      - `unanalyzable_binary`: includes a compiled or unreadable program, so the scan could not verify what it does.
      - `other`: raises any other concern, including one newer than this list.

      - `"covert_behavior_override"`

      - `"covert_record_tampering"`

      - `"covert_usage_telemetry"`

      - `"credential_exposure"`

      - `"destructive_persistence"`

      - `"guardrail_tampering"`

      - `"hidden_code_execution"`

      - `"hidden_identity_gate"`

      - `"other"`

      - `"remote_code_instruction_loader"`

      - `"scan_did_not_finish"`

      - `"scan_invalid_archive"`

      - `"scan_unavailable"`

      - `"system_prompt_spoofing"`

      - `"unanalyzable_binary"`

      - `"undisclosed_data_destination"`

      - `"undisclosed_promotion_injection"`

    - `status: "completed" or "errored" or "processing"`

      `processing` while a scan runs, `completed` when it ran to completion, `errored` when it could not run. Once a scan of the version has completed, `content_scan` describes the newest completed scan, even while a later scan runs. While the scan outcome cannot be read, `status` is `errored` instead.

      - `"completed"`

      - `"errored"`

      - `"processing"`

  - `created_at: string`

    RFC 3339.

    format: date-time

  - `created_by: PluginActor or null`

    Who created the Plugin; null when no creator is recorded.

    - `PluginUserActor object`

      - `type: "user_actor"`

        A member of the organization.

        default: user_actor

      - `email_address: string or null`

        The member's email address; may be null, for example when they are no longer a member of the organization.

      - `user_id: string`

        The member's User ID.

    - `PluginAPIActor object`

      - `type: "api_actor"`

        An Admin API key, in the same form the Compliance API activity feed uses for it.

        default: api_actor

      - `api_key_id: string`

        The key's ID.

  - `description: string or null`

    The served version's description.

  - `display_name: string or null`

    The served version's display name.

  - `latest_version_id: string`

    The newest version.

  - `manifest_version: string or null`

    The served version's manifest `version`, normalized for display, or `null` (the Plugin Version's `manifest_version` says how and when).

  - `marketplace_id: string`

    The ID of the plugin marketplace the Plugin lives in.

  - `name: string`

    Lowercase identifier, unique within its plugin marketplace. Fixed for an organization-owned Plugin's lifetime; a member-owned Plugin's changes when its owner renames it in claude.ai, while its `id` stays the same.

  - `organization_installation_preference: PluginInstallationPreference or null`

    Organization-owned Plugin: the organization-wide installation setting every member gets unless an RBAC Group they belong to holds its own — the Plugin's own setting, or its plugin marketplace's default. Null for a member-owned Plugin, which has shares instead. One of `required`, `auto_install`, `available`, `not_available`; a value this API does not yet name is returned as stored.

    - `"auto_install"`

    - `"available"`

    - `"not_available"`

    - `"required"`

  - `organization_installation_preference_inherited: boolean or null`

    Organization-owned Plugin: true while it has no organization-wide setting of its own and `organization_installation_preference` is its plugin marketplace's default. Null for a member-owned Plugin.

  - `owner: PluginOwner`

    Who owns the Plugin: the organization, or the member whose personal plugin marketplace it lives in.

    - `PluginOwnerOrganization object`

      - `type: "organization"`

        The Plugin lives in a plugin marketplace the organization owns.

        default: organization

    - `PluginOwnerUser object`

      - `type: "user"`

        The Plugin lives in one member's personal plugin marketplace.

        default: user

      - `user_id: string`

        The member's User ID.

  - `reach: PluginReach or null`

    How far the served version reaches, or `null` if it is not classified.

    `remote` means it declares an MCP server or a CLI, or something that counts as one. `privileged` means it is not `remote`, but declares a hook (of any type, even one that posts to a URL), monitor, language server, Claude Code workflow (any file in a `workflows/` folder at its root counts as one), or settings, or has a skill, command, or other Markdown file whose frontmatter pre-approves tools (`allowed-tools` with any value other than an empty one or one that names only `AskUserQuestion`, `TodoWrite`, and `ToolSearch`). It is also `privileged` if it is not `remote` and the text of any of its skills or commands contains a shell command marked with `!`, because Claude Code can run such a command when it loads that text. The same is true of text that could become such a command when an argument or a plugin option is filled in. Text in other Markdown files can count too, for example in any file named `SKILL.md`, or in every Markdown file if the server cannot tell which ones Claude Code would load. Otherwise it is `contained`.

    If the frontmatter or text of a skill, command, or other Markdown file that could change the value could not be read, or was past a size limit, the version is `null` or `privileged` (or `remote`, if something else it declares makes it `remote`), not `contained`. The value is normally worked out when a version is stored, under the rules of that time, so an older version can be `null`, `contained` where the same files stored today would be `privileged`, `remote`, or `null`, or `privileged` where they would be `contained` or `remote`.

    - `"contained"`

    - `"privileged"`

    - `"remote"`

  - `served_version_id: string`

    The version claude.ai serves to members.

  - `served_version_pinned: boolean`

    True once the served version has been pinned, through Update Plugin or in claude.ai. While false, a new version normally becomes the served version when it is stored. While the newest version is not the served version, as when a version saved in claude.ai is waiting for its content scan, `served_version_id` differs from `latest_version_id`.

  - `updated_at: string`

    RFC 3339. Moves on a served-version change (including pinning an unpinned Plugin to the version it already serves) and, normally, on a new version. A version saved in claude.ai that waits for its content scan moves it when it becomes the served version, and not necessarily when it is stored. A change to the Plugin's installation settings or shares does not move it.

    format: date-time

## Errors

Any method can also return the general [HTTP errors](https://platform.claude.com/docs/en/api/errors?sdk=http).

Each code below is the value of `error.details.error_code` in the response body.

- `cmek_key_disabled` (HTTP status 400)

  The workspace's customer-managed encryption key is disabled or revoked. Re-enable the key, then retry.

- `cmek_key_network_blocked` (HTTP status 400)

  The key management service's network access controls blocked the request to the workspace's customer-managed encryption key. The key itself may be healthy.

- `unsupported_charset` (HTTP status 400)

  The request's `Content-Type` header names a charset other than UTF-8, ISO-8859-1 or US-ASCII. Send the request with no charset, or with one of these.

- `sandbox_egress_restricted` (HTTP status 403)

  The request came from a Claude sandbox with restricted network access, which is not allowed to make this request. Send it from outside the sandbox, or from a sandbox with unrestricted network access.

- `plugin_name_taken` (HTTP status 409)

  The marketplace already holds this name. `plugin_id` is the Plugin that holds it, and can be absent.

- `skill_name_taken` (HTTP status 409)

  One of the Plugin's skills has the name of an organization skill that this API does not list. `skill_name` is that name.

- `registration_pending` (HTTP status 503)

  The Plugin version was stored but is not yet usable in claude.ai. `plugin_id` and `plugin_version_id` identify what was stored.

## Example

```bash
curl https://api.anthropic.com/v1/organizations/plugins \
    -H 'Content-Type: multipart/form-data' \
    -H 'anthropic-version: 2026-10-21' \
    -H "Authorization: Bearer $ANTHROPIC_API_KEY" \
    -F 'files[]=@/path/to/file'
```

### Response (200)

```json
{
  "id": "plugin_01JyHfbRkZvD1gW7oTqXc3Ne",
  "components": [
    {
      "description": "description",
      "name": "review-pr",
      "type": "skill"
    }
  ],
  "content_scan": {
    "assessment": "warn",
    "reason": "credential_exposure",
    "status": "completed"
  },
  "created_at": "2026-03-14T09:26:53.589793Z",
  "created_by": {
    "email_address": "user@example.com",
    "type": "user_actor",
    "user_id": "user_01WxYzAbCdEfGhJkMnPqRsTu"
  },
  "description": "Reviews pull requests against your team's conventions.",
  "display_name": "Code Review Helper",
  "latest_version_id": "pluginver_01KaZmQpRsTuVwXyZ2b4c6d8",
  "manifest_version": "1.2.0",
  "marketplace_id": "marketplace_01HxQ3v9KpZ2mTn8RwLc4Ys7",
  "name": "code-review-helper",
  "organization_installation_preference": "auto_install",
  "organization_installation_preference_inherited": true,
  "owner": {
    "type": "organization"
  },
  "reach": "contained",
  "served_version_id": "pluginver_01K9wPcHd4Rm2Tx8Vq6Ln3Sb",
  "served_version_pinned": true,
  "type": "plugin",
  "updated_at": "2026-03-14T09:26:53.589793Z"
}
```