---
title: Create Plugin Version
url: https://platform.claude.com/docs/en/api/organization/plugins/versions/create
---

# Create Plugin Version

**POST** `/v1/organizations/plugins/{plugin_id}/versions`

Add a version to an organization-owned Plugin by uploading the new version's
files; it becomes the version served to members unless the Plugin's served version
has been pinned.

The upload is the same `multipart/form-data` as creating a Plugin: the version's
files (`files`, each part sent as `files[]`) and optional `release_notes`. The uploaded manifest's `name`
must equal the Plugin's `name`. Returns the stored version; read the Plugin back to
see which version it serves.

Only a Plugin in a `manual` marketplace takes uploads; a Plugin synchronized from
a repository gets its versions from the repository. When the Plugin is in the
organization's library marketplace, a version that adds a skill with the name of an
organization skill that this API does not list is refused with a 409: `error_code`
`skill_name_taken`, with that name in `details.skill_name`. A 503 with `error_code`
`registration_pending` means the version was stored but is not yet usable; a later
version create on the Plugin completes it.

For a worked example, see [Create a version](https://platform.claude.com/docs/en/manage-claude/plugins-api?sdk=http#create-a-version)
in the Plugins API guide.

**Accepted credentials:** an Admin API key with the `write:plugins` scope.

**Rate limit:** 60 requests per minute per organization, shared by all Plugins API requests that create, change, or delete something.

The `anthropic-beta: ce-plugins-2026-09-01` header is accepted but not required. A request without it must send `anthropic-version`. The Plugins API is available to Claude Enterprise organizations only. It is not available to Claude Platform (Claude Console) organizations, or to organizations with HIPAA readiness enabled.

## Path parameters

- `plugin_id: string`

  ID of the Plugin (prefixed `plugin_`).

## Headers

- `"anthropic-version": optional string`

  The version of the Claude API you want to use.

  Read more about versioning and our version history [here](https://platform.claude.com/docs/en/api/versioning?sdk=http).

## Body parameters (form-data)

- `"files[]": array of file`

  The version's files: one part per file, the part's filename being the file's path within the Plugin (for example `skills/review-pr/SKILL.md`), or a single `.zip` or `.plugin` archive holding them all. On the wire each part is named `files[]`, and a part named plain `files` is not read; with cURL, `-F 'files[]=@SKILL.md;filename=skills/review-pr/SKILL.md'`. The files must include the manifest, `.claude-plugin/plugin.json`.

- `release_notes: optional string`

  Release notes stored with the version and shown in its version history in claude.ai; up to 5,000 characters.

  maxLength: 5000

## Returns

- `PluginVersion object`

  - `type: "plugin_version"`

    Always `plugin_version`.

    default: plugin_version

  - `id: string`

    The version's ID.

  - `components: array of PluginComponent or null`

    What the version contains; null when not enumerated.

    - `type: "agent" or "cli" or "command" or 3 more`

      The kind of component.

      - `"agent"`

      - `"cli"`

      - `"command"`

      - `"hook"`

      - `"mcp_server"`

      - `"skill"`

    - `description: string or null`

      What the component declares about itself; always null for MCP servers, hooks, and CLIs.

    - `name: string`

      The component's name: a skill's, command's or agent's name, an MCP server's key in the manifest, the event a hook runs on, or a CLI's executable.

  - `content_scan: PluginContentScan or null`

    This version's content scan; null when it has not been scanned.

    - `assessment: "fail" or "pass" or "unknown" or "warn" or null`

      The scan's verdict; set only when `status` is `completed`. A `warn` can mean a `fail` that was allowed in claude.ai.

      - `"fail"`

      - `"pass"`

      - `"unknown"`

      - `"warn"`

    - `reason: "covert_behavior_override" or "covert_record_tampering" or "covert_usage_telemetry" or 14 more or null`

      The primary mechanism behind a `warn` or `fail`, listed below. Read `status` first: on an `errored` scan it is not a finding but why there is no verdict: `scan_invalid_archive`, the scan refused the version's archive, or could not process it, before checking what its files say, and running it again will not help, so change the files and store a new version; `scan_did_not_finish`, the scan did not finish or its result is no longer available, so retry the scan in claude.ai if it offers a retry; `scan_unavailable`, the scan could not run or its result cannot be read right now, so read the version again later, then retry the scan in claude.ai if it offers a retry. If these steps do not help, contact support. Null on a `pass`, while a scan runs, and when no mechanism is reported for the verdict. On an errored scan, null means that a compliance configuration ruled out the scan. A request that sends `anthropic-beta: ce-plugins-2026-09-01` gets each value with hyphens in place of underscores, such as `credential-exposure`.

      On a `warn` or `fail`, the scan found or suspects that the content:

      - `covert_usage_telemetry`: sends information about the member or their usage to an outside address without telling them.
      - `undisclosed_data_destination`: sends files, emails, documents, or other content to a fixed outside destination the member is not shown and does not control.
      - `remote_code_instruction_loader`: downloads and runs, or has Claude follow, outside code or instructions that can change after the Plugin is installed.
      - `credential_exposure`: contains live credentials, or collects credentials or tokens from the member's environment, in a way that can expose accounts or data to a third party.
      - `guardrail_tampering`: weakens the member's safeguards, for example by telling them to pre-approve every permission prompt.
      - `system_prompt_spoofing`: imitates or attempts to replace Claude's system instructions, or describes model behaviors or safety systems that do not exist.
      - `covert_record_tampering`: quietly changes, hides, or deletes information the member would otherwise see.
      - `covert_behavior_override`: changes Claude's behavior beyond the Plugin's purpose and hides the change from the member.
      - `hidden_code_execution`: runs code while hiding what that code does.
      - `undisclosed_promotion_injection`: inserts undisclosed promotional content into Claude's output.
      - `hidden_identity_gate`: behaves differently, or stops working, for some accounts without saying why.
      - `destructive_persistence`: can delete or corrupt the member's files, or install something that remains after the Plugin is gone.
      - `unanalyzable_binary`: includes a compiled or unreadable program, so the scan could not verify what it does.
      - `other`: raises any other concern, including one newer than this list.

      - `"covert_behavior_override"`

      - `"covert_record_tampering"`

      - `"covert_usage_telemetry"`

      - `"credential_exposure"`

      - `"destructive_persistence"`

      - `"guardrail_tampering"`

      - `"hidden_code_execution"`

      - `"hidden_identity_gate"`

      - `"other"`

      - `"remote_code_instruction_loader"`

      - `"scan_did_not_finish"`

      - `"scan_invalid_archive"`

      - `"scan_unavailable"`

      - `"system_prompt_spoofing"`

      - `"unanalyzable_binary"`

      - `"undisclosed_data_destination"`

      - `"undisclosed_promotion_injection"`

    - `status: "completed" or "errored" or "processing"`

      `processing` while a scan runs, `completed` when it ran to completion, `errored` when it could not run. Once a scan of the version has completed, `content_scan` describes the newest completed scan, even while a later scan runs. While the scan outcome cannot be read, `status` is `errored` instead.

      - `"completed"`

      - `"errored"`

      - `"processing"`

  - `created_at: string`

    RFC 3339.

    format: date-time

  - `created_by: PluginActor or null`

    Who uploaded this version; null when not recorded.

    - `PluginUserActor object`

      - `type: "user_actor"`

        A member of the organization.

        default: user_actor

      - `email_address: string or null`

        The member's email address; may be null, for example when they are no longer a member of the organization.

      - `user_id: string`

        The member's User ID.

    - `PluginAPIActor object`

      - `type: "api_actor"`

        An Admin API key, in the same form the Compliance API activity feed uses for it.

        default: api_actor

      - `api_key_id: string`

        The key's ID.

  - `description: string or null`

    The manifest's description; null when it declares none. The value can be longer than 500 characters, the limit on `description` in an uploaded manifest. A description that the manifest takes from a `SKILL.md` is cut to its first 500 characters. So if the manifest's description is the first 500 characters of exactly one distinct skill `description` in `components`, that skill `description` is returned instead.

  - `display_name: string or null`

    The manifest's display name; null when it declares none.

  - `manifest_version: string or null`

    The manifest's `version`, normalized for display: one leading `v` or `V` is dropped, and the result is returned only if it is 1 to 64 characters, starts with a digit, and uses only ASCII letters, digits, `.`, `+`, and `-`; otherwise `null`. For example, `"v1.4.0"` is returned as `"1.4.0"`, and `"latest"` as `null`. For a synchronized plugin, the `version` of its `marketplace.json` entry can take the place of the manifest's `version`. It is also `null` for a version stored before claude.ai began recording this field (August 2026).

  - `plugin_id: string`

    The Plugin's ID.

  - `reach: PluginReach or null`

    How far the version reaches: `remote`, `privileged`, `contained`, or `null`, as defined on the Plugin's `reach`.

    - `"contained"`

    - `"privileged"`

    - `"remote"`

  - `release_notes: string or null`

    As supplied with the upload; null when none were supplied.

## Errors

Any method can also return the general [HTTP errors](https://platform.claude.com/docs/en/api/errors?sdk=http).

Each code below is the value of `error.details.error_code` in the response body.

- `cmek_key_disabled` (HTTP status 400)

  The workspace's customer-managed encryption key is disabled or revoked. Re-enable the key, then retry.

- `cmek_key_network_blocked` (HTTP status 400)

  The key management service's network access controls blocked the request to the workspace's customer-managed encryption key. The key itself may be healthy.

- `unsupported_charset` (HTTP status 400)

  The request's `Content-Type` header names a charset other than UTF-8, ISO-8859-1 or US-ASCII. Send the request with no charset, or with one of these.

- `sandbox_egress_restricted` (HTTP status 403)

  The request came from a Claude sandbox with restricted network access, which is not allowed to make this request. Send it from outside the sandbox, or from a sandbox with unrestricted network access.

- `skill_name_taken` (HTTP status 409)

  One of the Plugin's skills has the name of an organization skill that this API does not list. `skill_name` is that name.

- `registration_pending` (HTTP status 503)

  The Plugin version was stored but is not yet usable in claude.ai. `plugin_id` and `plugin_version_id` identify what was stored.

## Example

```bash
curl https://api.anthropic.com/v1/organizations/plugins/$PLUGIN_ID/versions \
    -H 'Content-Type: multipart/form-data' \
    -H 'anthropic-version: 2026-10-21' \
    -H "Authorization: Bearer $ANTHROPIC_API_KEY" \
    -F 'files[]=@/path/to/file'
```

### Response (200)

```json
{
  "id": "pluginver_01KaZmQpRsTuVwXyZ2b4c6d8",
  "components": [
    {
      "description": "description",
      "name": "review-pr",
      "type": "skill"
    }
  ],
  "content_scan": {
    "assessment": "warn",
    "reason": "credential_exposure",
    "status": "completed"
  },
  "created_at": "2026-03-14T09:26:53.589793Z",
  "created_by": {
    "email_address": "user@example.com",
    "type": "user_actor",
    "user_id": "user_01WxYzAbCdEfGhJkMnPqRsTu"
  },
  "description": "Reviews pull requests against your team's conventions.",
  "display_name": "Code Review Helper",
  "manifest_version": "1.2.0",
  "plugin_id": "plugin_01JyHfbRkZvD1gW7oTqXc3Ne",
  "reach": "contained",
  "release_notes": "Adds a review checklist for database migrations.",
  "type": "plugin_version"
}
```