---
title: Create RBAC Group
url: https://platform.claude.com/docs/en/api/organization/rbac_groups/create
---

# Create RBAC Group

**POST** `/v1/organizations/rbac_groups`

Create an RBAC Group in the Claude Enterprise tenant. Groups created via the API have source type `"direct"`.

The RBAC Groups API is available to Claude Enterprise organizations only.

## Headers

- `"anthropic-version": optional string`

  The version of the Claude API you want to use.

  Read more about versioning and our version history [here](https://platform.claude.com/docs/en/api/versioning?sdk=http).

## Body parameters

- `name: string`

  Name of the RBAC Group. Not uniqueness-enforced.

  minLength: 1, maxLength: 255

## Returns

- `RBACGroup object`

  - `type: "rbac_group"`

    Object type.

    For RBAC Groups, this is always `"rbac_group"`.

    default: rbac_group

  - `id: string`

    ID of the RBAC Group.

  - `created_at: string`

    RFC 3339 timestamp of when the RBAC Group was created.

    format: date-time

  - `name: string`

    Name of the RBAC Group. Not uniqueness-enforced.

  - `role_ids: array of string or null`

    RBAC Role IDs attached to this RBAC Group. Role attachment is managed in the admin settings and is read-only on this API. `null` means role data was temporarily unavailable — retry to distinguish from an empty list.

  - `source_type: "direct" or "scim"`

    How the RBAC Group was created: `"direct"` for groups created directly (for example, in the organization's admin settings), `"scim"` for groups provisioned by the identity provider.

    - `"direct"`

    - `"scim"`

  - `updated_at: string`

    RFC 3339 timestamp of when the RBAC Group was last updated.

    format: date-time

## Errors

Any method can also return the general [HTTP errors](https://platform.claude.com/docs/en/api/errors?sdk=http).

Each code below is the value of `error.details.error_code` in the response body.

- `sandbox_egress_restricted` (HTTP status 403)

  The request came from a Claude sandbox with restricted network access, which is not allowed to make this request. Send it from outside the sandbox, or from a sandbox with unrestricted network access.

## Example

```bash
curl https://api.anthropic.com/v1/organizations/rbac_groups \
    -H 'Content-Type: application/json' \
    -H 'anthropic-version: 2026-10-21' \
    -H "Authorization: Bearer $ANTHROPIC_API_KEY" \
    -d '{
          "name": "Engineering"
        }'
```

### Response (200)

```json
{
  "id": "rbac_group_012rppKaSVsmTo6NqRDXQXNF",
  "created_at": "2024-10-30T23:58:27.427722Z",
  "name": "Engineering",
  "role_ids": [
    "rbac_role_016J8xVtKpDq3Wy9ZmN2hR4s"
  ],
  "source_type": "direct",
  "type": "rbac_group",
  "updated_at": "2024-10-30T23:58:27.427722Z"
}
```