---
title: Create Service Account
url: https://platform.claude.com/docs/en/api/organization/service_accounts/create
---

# Create Service Account

**POST** `/v1/organizations/service_accounts`

**Requires an OAuth access token with the `org:admin` scope**, from `ant auth login --scope org:admin` or a workload identity federation rule; Admin API keys are not accepted. See [Manage WIF with the Admin API](https://platform.claude.com/docs/en/manage-claude/wif-admin-api?sdk=http).

Create a service account.

A service account is a named workload identity that federation rules
target. `organization_role` is `developer` (default) or `admin`. A token
with `org:admin` scope can do only what the service account's roles allow.
To create an `admin`-role service account, you may need an interactive
credential (a user OAuth token or a Console session). See [Permissions and
constraints](https://platform.claude.com/docs/en/manage-claude/wif-admin-api?sdk=http#permissions-and-constraints).

## Headers

- `"anthropic-version": optional string`

  The version of the Claude API you want to use.

  Read more about versioning and our version history [here](https://platform.claude.com/docs/en/api/versioning?sdk=http).

## Body parameters

- `name: string`

  Slug identifier (lowercase, digits, hyphens). Unique within the organization; a duplicate name returns 409.

  minLength: 1, maxLength: 255

- `description: optional string or null`

  Optional free-text description.

  maxLength: 2000

- `organization_role: optional "admin" or "developer"`

  Org-level role. Defaults to `developer`.

  - `"admin"`

  - `"developer"`

## Returns

- `ServiceAccount object`

  Named non-human identity within the caller's organization.

  A service account is a pure identity: name + org. Authorization lives on
  whatever references it (federation rules).

  - `type: "service_account"`

    default: service_account

  - `id: string`

    Tagged ID of the service account.

  - `archived_at: string or null`

    If set, this service account is archived.

    format: date-time

  - `archived_by_actor_id: string or null`

    Tagged ID (`user_`/`svac_`) of the actor that archived this service account.

  - `created_at: string`

    When this service account was created.

    format: date-time

  - `created_by_actor_id: string or null`

    Tagged ID (`user_`/`svac_`) of the actor that created this service account.

  - `description: string or null`

    Optional free-text description.

  - `name: string`

    Admin-chosen slug identifier.

  - `organization_role: "admin" or "developer"`

    Org-level role. A token with `org:admin` scope can do only what the service account's roles allow. Rules granting `org:admin` are managed in the Console.

    - `"admin"`

    - `"developer"`

  - `updated_at: string`

    When this service account was last updated.

    format: date-time

  - `updated_by_actor_id: string or null`

    Tagged ID (`user_`/`svac_`) of the actor that last updated this service account.

## Errors

Any method can also return the general [HTTP errors](https://platform.claude.com/docs/en/api/errors?sdk=http).

Each code below is the value of `error.details.error_code` in the response body.

- `sandbox_egress_restricted` (HTTP status 403)

  The request came from a Claude sandbox with restricted network access, which is not allowed to make this request. Send it from outside the sandbox, or from a sandbox with unrestricted network access.

## Example

```bash
curl https://api.anthropic.com/v1/organizations/service_accounts \
    -H 'Content-Type: application/json' \
    -H 'anthropic-version: 2026-10-21' \
    -H "Authorization: Bearer $ANTHROPIC_API_KEY" \
    -d '{
          "name": "ci-deploy-bot"
        }'
```

### Response (200)

```json
{
  "id": "svac_01SDCCSbTxrXDpWc1phhtcfK",
  "archived_at": "2019-12-27T18:11:19.117Z",
  "archived_by_actor_id": "archived_by_actor_id",
  "created_at": "2024-10-30T23:58:27.427722Z",
  "created_by_actor_id": "created_by_actor_id",
  "description": "description",
  "name": "ci-deploy-bot",
  "organization_role": "admin",
  "type": "service_account",
  "updated_at": "2024-10-30T23:58:27.427722Z",
  "updated_by_actor_id": "updated_by_actor_id"
}
```