---
title: Create Service Account Workspace Member
url: https://platform.claude.com/docs/en/api/organization/workspaces/service_accounts/add
---

# Create Service Account Workspace Member

**POST** `/v1/organizations/workspaces/{workspace_id}/service_accounts`

**Requires an OAuth access token with the `org:admin` scope**, from `ant auth login --scope org:admin` or a workload identity federation rule; Admin API keys are not accepted. See [Manage WIF with the Admin API](https://platform.claude.com/docs/en/manage-claude/wif-admin-api?sdk=http).

Add a service account to a workspace with the given `workspace_role`.

The role determines what the service account can do in the workspace and
which workspace-scoped permissions it can be granted when authenticating
through federation. Every service account is already an implicit
`workspace_user` member of the default workspace; adding it explicitly
assigns a chosen role. If the service account is already an explicit
member of the workspace, its `workspace_role` is replaced with the
value supplied here. Archived workspaces return 400. Archived service
accounts cannot be added and are rejected.

## Path parameters

- `workspace_id: string`

  ID of the workspace.

## Headers

- `"anthropic-version": optional string`

  The version of the Claude API you want to use.

  Read more about versioning and our version history [here](https://platform.claude.com/docs/en/api/versioning?sdk=http).

## Body parameters

- `service_account_id: string`

  Tagged service account ID to add.

- `workspace_role: NoBillingWorkspaceRole`

  Role to assign to the service account in this workspace.

  - `"workspace_admin"`

  - `"workspace_developer"`

  - `"workspace_restricted_developer"`

  - `"workspace_user"`

## Returns

- `ServiceAccountWorkspaceMember object`

  - `type: "service_account_workspace_member"`

    default: service_account_workspace_member

  - `created_by_actor_id: string or null`

    Tagged ID (`user_...`/`svac_...`) of the actor who created this membership.

  - `implicit: boolean or null`

    True when this is the implicit default-workspace membership every service account has when no explicit membership exists. Implicit memberships have role `workspace_user` and cannot be removed.

  - `service_account_id: string`

    Tagged service account ID (`svac_...`).

  - `workspace_id: string`

    Tagged workspace ID (`wrkspc_...`).

  - `workspace_role: WorkspaceRole`

    Role of the service account in this workspace. Service accounts cannot hold the `workspace_billing` role.

    - `"workspace_admin"`

    - `"workspace_billing"`

    - `"workspace_developer"`

    - `"workspace_restricted_developer"`

    - `"workspace_user"`

## Errors

Any method can also return the general [HTTP errors](https://platform.claude.com/docs/en/api/errors?sdk=http).

Each code below is the value of `error.details.error_code` in the response body.

- `sandbox_egress_restricted` (HTTP status 403)

  The request came from a Claude sandbox with restricted network access, which is not allowed to make this request. Send it from outside the sandbox, or from a sandbox with unrestricted network access.

## Example

```bash
curl https://api.anthropic.com/v1/organizations/workspaces/$WORKSPACE_ID/service_accounts \
    -H 'Content-Type: application/json' \
    -H 'anthropic-version: 2026-10-21' \
    -H "Authorization: Bearer $ANTHROPIC_API_KEY" \
    -d '{
          "service_account_id": "svac_01SDCCSbTxrXDpWc1phhtcfK",
          "workspace_role": "workspace_admin"
        }'
```

### Response (200)

```json
{
  "created_by_actor_id": "created_by_actor_id",
  "implicit": true,
  "service_account_id": "service_account_id",
  "type": "service_account_workspace_member",
  "workspace_id": "workspace_id",
  "workspace_role": "workspace_admin"
}
```