---
title: Create Workspace
url: https://platform.claude.com/docs/en/api/organization/workspaces/create
---

# Create Workspace

**POST** `/v1/organizations/workspaces`

Create Workspace

## Headers

- `"anthropic-version": optional string`

  The version of the Claude API you want to use.

  Read more about versioning and our version history [here](https://platform.claude.com/docs/en/api/versioning?sdk=http).

## Body parameters

- `name: string`

  Name of the Workspace.

  minLength: 1, maxLength: 255

- `data_residency: optional DataResidencyCreateConfig or null`

  Data residency configuration for the workspace. If omitted, defaults to `workspace_geo: "us"`, `allowed_inference_geos: "unrestricted"`, and `default_inference_geo: "global"`.

  - `allowed_inference_geos: optional array of AllowedInferenceGeo or "unrestricted" or null`

    Permitted inference geo values. Defaults to 'unrestricted' if omitted, which allows all geos. Use the string 'unrestricted' to allow all geos, or a list of specific geos.

    - `Geos = array of AllowedInferenceGeo`

      - `"global"`

      - `"us"`

    - `"unrestricted"`

  - `default_inference_geo: optional "global" or "us" or null`

    Default inference geo applied when requests omit the parameter. Defaults to 'global' if omitted. Must be a member of `allowed_inference_geos` unless `allowed_inference_geos` is `"unrestricted"`.

    - `"global"`

    - `"us"`

  - `workspace_geo: optional "us" or null`

    Geographic region for workspace data storage. Immutable after creation. Defaults to 'us' if omitted.

- `display_color: optional string or null`

  Hex color code representing the Workspace in the Anthropic Console.

  maxLength: 7, pattern: ^#[0-9A-Fa-f]{6}$

- `external_key_id: optional string or null`

  ID of the customer-managed encryption key (CMEK) configuration to use for this
  Workspace. Setting this field requires CMEK to be enabled for your
  organization. When set, data stored for this Workspace is encrypted with the
  referenced key. Create key configurations with the External Keys API. On
  Claude Platform on AWS the value for an AWS KMS key is the key's ARN, and your
  organization's own key must be a single-Region key in the same Region as the
  Workspace. If that key is outside the Workspace's AWS account, it can be attached
  only by updating an active Workspace. On that platform the key is validated
  against this Workspace when it is attached, so a key-policy problem is reported
  as an error on this request. This field is write-once: once a key is attached to
  a Workspace it cannot be detached or replaced. To rotate key material, rotate
  the underlying key on your cloud KMS; the `external_key_id` stays the same.

- `tags: optional map[string] or null`

  User-defined tags as string key-value pairs. Keys may not begin with `anthropic`.

- `user_profile_id: optional string or null`

  ID of a user profile to attach to the Workspace. Every inference request through the Workspace must then name this user profile; the API rejects a request that names none or a different one. The user profile can't be replaced or removed later, and it can't be deleted until every Workspace that has it is archived.

## Returns

- `Workspace object`

  - `type: "workspace"`

    Object type.

    For Workspaces, this is always `"workspace"`.

    default: workspace

  - `id: string`

    ID of the Workspace.

  - `archived_at: string or null`

    RFC 3339 datetime string indicating when the Workspace was archived, or `null` if the Workspace is not archived.

    format: date-time

  - `compartment_id: string`

    Identifier for this Workspace's encryption compartment. When you configure an
    AWS KMS customer-managed encryption key (CMEK) that isn't bound to a user
    profile, reference this value in your KMS key-policy condition so the key is
    scoped to this compartment. On GCP and Azure, Anthropic enforces the compartment
    binding automatically; you do not need to reference this value in your key
    configuration. See the CMEK integration guide for the required key
    configuration; unless your organization is on Claude Platform on AWS, it
    includes a separate value used during key validation. On Claude Platform on AWS
    there is no separate validation value: your organization's own key is validated
    against this Workspace's own value when it is attached, so if its key policy
    uses the compartment condition, add this value to it before attaching the key.

  - `created_at: string`

    RFC 3339 datetime string indicating when the Workspace was created.

    format: date-time

  - `data_residency: DataResidency`

    Data residency configuration.

    - `allowed_inference_geos: array of AllowedInferenceGeo or "unrestricted"`

      Permitted inference geo values. 'unrestricted' means all geos are allowed.

      - `Geos = array of AllowedInferenceGeo`

        - `"global"`

        - `"us"`

      - `"unrestricted"`

    - `default_inference_geo: "global" or "us"`

      Default inference geo applied when requests omit the parameter.

      - `"global"`

      - `"us"`

    - `workspace_geo: "us"`

      Geographic region for workspace data storage. Immutable after creation.

  - `display_color: string`

    Hex color code representing the Workspace in the Anthropic Console.

  - `external_key_id: string or null`

    ID of the customer-managed encryption key (CMEK) configuration to use for this
    Workspace. Setting this field requires CMEK to be enabled for your
    organization. When set, data stored for this Workspace is encrypted with the
    referenced key. Create key configurations with the External Keys API. On
    Claude Platform on AWS the value for an AWS KMS key is the key's ARN, and your
    organization's own key must be a single-Region key in the same Region as the
    Workspace. If that key is outside the Workspace's AWS account, it can be attached
    only by updating an active Workspace. On that platform the key is validated
    against this Workspace when it is attached, so a key-policy problem is reported
    as an error on this request. This field is write-once: once a key is attached to
    a Workspace it cannot be detached or replaced. To rotate key material, rotate
    the underlying key on your cloud KMS; the `external_key_id` stays the same.

  - `name: string`

    Name of the Workspace.

  - `tags: map[string]`

    User-defined tags as string key-value pairs. Keys may not begin with `anthropic`.

  - `user_profile_id: string or null`

    ID of the user profile attached to the Workspace, or null if it has none. Every inference request through a Workspace that has a user profile must name that profile.

## Errors

Any method can also return the general [HTTP errors](https://platform.claude.com/docs/en/api/errors?sdk=http).

Each code below is the value of `error.details.error_code` in the response body.

- `access_transparency_required` (HTTP status 400)

  The request needs Access Transparency, which is off, and can't turn it on. The error's `message` says what to do next.

- `external_key_validation_failed` (HTTP status 400)

  The External Key failed Anthropic's validation, so the request was refused. The message gives the reason, if there is one.

- `external_key_validation_timed_out` (HTTP status 400)

  Anthropic's validation of the External Key did not finish in time, so the request was refused. Wait a moment, then send the request again.

- `key_profile_mismatch` (HTTP status 400)

  After this request, the External Key and the Workspace would not have the same user profile. A key and its Workspace must have the same user profile, or both have none.

- `user_profile_not_found` (HTTP status 400)

  The request depends on a user profile that does not exist in the organization or is no longer active. The request either names this user profile by ID, or names a resource, such as an External Key, that is bound to it.

- `workspace_policy_violation` (HTTP status 400)

  The request breaks the organization's Workspace Policy. The message says which rule it broke; an organization admin can see and change the policy in the Console.

- `sandbox_egress_restricted` (HTTP status 403)

  The request came from a Claude sandbox with restricted network access, which is not allowed to make this request. Send it from outside the sandbox, or from a sandbox with unrestricted network access.

- `external_key_changed` (HTTP status 409)

  The external key changed while the request was validating it. Send the request again.

- `workspace_created_incomplete` (HTTP status 503)

  The Workspace was created, but some of what the request asked for did not take effect, or may not have. Don't send the create again. The error's `message` says what to do with the Workspace at `workspace_id`.

## Example

```bash
curl https://api.anthropic.com/v1/organizations/workspaces \
    -H 'Content-Type: application/json' \
    -H 'anthropic-version: 2026-10-21' \
    -H "Authorization: Bearer $ANTHROPIC_API_KEY" \
    -d '{
          "name": "Workspace Name",
          "display_color": "#6C5BB9",
          "external_key_id": "ekey_01SDCCSbTxrXDpWc1phhtcfK",
          "tags": {
            "env": "prod",
            "team": "platform"
          },
          "user_profile_id": "uprof_01SDCCSbTxrXDpWc1phhtcfK"
        }'
```

### Response (200)

```json
{
  "id": "wrkspc_01AbCdEfGhJkLmNpQrStUvWx",
  "archived_at": "2024-11-01T23:59:27.427722Z",
  "compartment_id": "f8a7b6c5-4d3e-4f1a-8b9c-0d1e2f3a4b5c",
  "created_at": "2024-10-30T23:58:27.427722Z",
  "data_residency": {
    "allowed_inference_geos": "unrestricted",
    "default_inference_geo": "global",
    "workspace_geo": "us"
  },
  "display_color": "#6C5BB9",
  "external_key_id": "ekey_01SDCCSbTxrXDpWc1phhtcfK",
  "name": "Workspace Name",
  "tags": {
    "env": "prod",
    "team": "platform"
  },
  "type": "workspace",
  "user_profile_id": "uprof_01SDCCSbTxrXDpWc1phhtcfK"
}
```

## Example (Claude Platform on AWS)

```bash
curl https://aws-external-anthropic.$AWS_REGION.api.aws/v1/organizations/workspaces \
    -H 'Content-Type: application/json' \
    -H 'anthropic-version: 2026-10-21' \
    --aws-sigv4 "aws:amz:$AWS_REGION:aws-external-anthropic" \
    --user "$AWS_ACCESS_KEY_ID:$AWS_SECRET_ACCESS_KEY" \
    -H "x-amz-security-token: $AWS_SESSION_TOKEN" \
    -H "anthropic-workspace-id: $ANTHROPIC_AWS_WORKSPACE_ID" \
    -d '{
          "name": "Workspace Name",
          "display_color": "#6C5BB9",
          "external_key_id": "ekey_01SDCCSbTxrXDpWc1phhtcfK",
          "tags": {
            "env": "prod",
            "team": "platform"
          },
          "user_profile_id": "uprof_01SDCCSbTxrXDpWc1phhtcfK"
        }'
```

## Example (Google Cloud, Anthropic managed)

```bash
curl https://claude.googleapis.com/v1/projects/$ANTHROPIC_GOOGLE_CLOUD_PROJECT/locations/global/claudeOrganization/invoke/v1/organizations/workspaces \
    -H 'Content-Type: application/json' \
    -H 'anthropic-version: 2026-10-21' \
    -H "Authorization: Bearer $(gcloud auth application-default print-access-token)" \
    -d '{
          "name": "Workspace Name",
          "display_color": "#6C5BB9",
          "external_key_id": "ekey_01SDCCSbTxrXDpWc1phhtcfK",
          "tags": {
            "env": "prod",
            "team": "platform"
          },
          "user_profile_id": "uprof_01SDCCSbTxrXDpWc1phhtcfK"
        }'
```