---
title: Create Workspace Member
url: https://platform.claude.com/docs/en/api/organization/workspaces/members/add
---

# Create Workspace Member

**POST** `/v1/organizations/workspaces/{workspace_id}/members`

Create Workspace Member

## Path parameters

- `workspace_id: string`

  ID of the Workspace.

## Headers

- `"anthropic-version": optional string`

  The version of the Claude API you want to use.

  Read more about versioning and our version history [here](https://platform.claude.com/docs/en/api/versioning?sdk=http).

## Body parameters

- `user_id: string`

  ID of the User.

- `workspace_role: NoBillingWorkspaceRole`

  Role of the new Workspace Member. Cannot be `workspace_billing`.

  - `"workspace_admin"`

  - `"workspace_developer"`

  - `"workspace_restricted_developer"`

  - `"workspace_user"`

## Returns

- `WorkspaceMember object`

  - `type: "workspace_member"`

    Object type.

    For Workspace Members, this is always `"workspace_member"`.

    default: workspace_member

  - `user_id: string`

    ID of the User.

  - `workspace_id: string`

    ID of the Workspace.

  - `workspace_role: WorkspaceRole`

    Role of the Workspace Member.

    - `"workspace_admin"`

    - `"workspace_billing"`

    - `"workspace_developer"`

    - `"workspace_restricted_developer"`

    - `"workspace_user"`

## Errors

Any method can also return the general [HTTP errors](https://platform.claude.com/docs/en/api/errors?sdk=http).

Each code below is the value of `error.details.error_code` in the response body.

- `workspace_member_limit_exceeded` (HTTP status 400)

  The workspace has reached the member limit that Anthropic set for it.

- `sandbox_egress_restricted` (HTTP status 403)

  The request came from a Claude sandbox with restricted network access, which is not allowed to make this request. Send it from outside the sandbox, or from a sandbox with unrestricted network access.

## Example

```bash
curl https://api.anthropic.com/v1/organizations/workspaces/$WORKSPACE_ID/members \
    -H 'Content-Type: application/json' \
    -H 'anthropic-version: 2026-10-21' \
    -H "Authorization: Bearer $ANTHROPIC_API_KEY" \
    -d '{
          "user_id": "user_01WxYzAbCdEfGhJkMnPqRsTu",
          "workspace_role": "workspace_admin"
        }'
```

### Response (200)

```json
{
  "type": "workspace_member",
  "user_id": "user_01WxYzAbCdEfGhJkMnPqRsTu",
  "workspace_id": "wrkspc_01AbCdEfGhJkLmNpQrStUvWx",
  "workspace_role": "workspace_admin"
}
```