---
title: Delete a Telemetry Destination
url: https://platform.claude.com/docs/en/api/organization/telemetry_destinations/delete
---

# Delete a Telemetry Destination

**DELETE** `/v1/organizations/telemetry_destinations/{destination_id}`

Delete a destination and its workspace list.

The API stops sending spans to the destination. The spans of the workspaces it covered still go to the other destinations that cover them. A deleted destination can't be read, listed, or restored.

See the [OpenTelemetry export guide](https://platform.claude.com/docs/en/manage-claude/opentelemetry/api?sdk=http#delivery-and-health) to learn more about managing a destination.

## Path parameters

- `destination_id: string`

  ID of the destination (`tdst_...`).

## Headers

- `"anthropic-version": optional string`

  The version of the Claude API you want to use.

  Read more about versioning and our version history [here](https://platform.claude.com/docs/en/api/versioning?sdk=http).

## Returns

- `DeletedTelemetryDestination object`

  Confirmation that a destination was deleted.

  - `type: "telemetry_destination_deleted"`

  - `telemetry_destination_id: string`

    ID of the deleted destination (`tdst_...`).

## Example

```bash
curl https://api.anthropic.com/v1/organizations/telemetry_destinations/$DESTINATION_ID \
    -X DELETE \
    -H 'anthropic-version: 2026-10-21' \
    -H "Authorization: Bearer $ANTHROPIC_API_KEY"
```

### Response (200)

```json
{
  "telemetry_destination_id": "telemetry_destination_id",
  "type": "telemetry_destination_deleted"
}
```

## Example (Claude Platform on AWS)

```bash
curl https://aws-external-anthropic.$AWS_REGION.api.aws/v1/organizations/telemetry_destinations/$DESTINATION_ID \
    -X DELETE \
    -H 'anthropic-version: 2026-10-21' \
    --aws-sigv4 "aws:amz:$AWS_REGION:aws-external-anthropic" \
    --user "$AWS_ACCESS_KEY_ID:$AWS_SECRET_ACCESS_KEY" \
    -H "x-amz-security-token: $AWS_SESSION_TOKEN" \
    -H "anthropic-workspace-id: $ANTHROPIC_AWS_WORKSPACE_ID"
```

## Example (Google Cloud, Anthropic managed)

```bash
curl https://claude.googleapis.com/v1/projects/$ANTHROPIC_GOOGLE_CLOUD_PROJECT/locations/global/claudeOrganization/invoke/v1/organizations/telemetry_destinations/$DESTINATION_ID \
    -X DELETE \
    -H 'anthropic-version: 2026-10-21' \
    -H "Authorization: Bearer $(gcloud auth application-default print-access-token)"
```