---
title: Delete External Key
url: https://platform.claude.com/docs/en/api/organization/external_keys/delete
---

# Delete External Key

**DELETE** `/v1/organizations/external_keys/{external_key_id}`

Delete an external key config.

The request is rejected if any workspace still references this config.

## Path parameters

- `external_key_id: string`

  ID of the External Key.

  maxLength: 2048

## Headers

- `"anthropic-version": optional string`

  The version of the Claude API you want to use.

  Read more about versioning and our version history [here](https://platform.claude.com/docs/en/api/versioning?sdk=http).

## Returns

- `type: "external_key_deleted"`

  default: external_key_deleted

- `external_key_id: string`

  ID of the deleted External Key.

- `id: string`

  **Deprecated**: Use `external_key_id` instead; `id` always has the same value.

  ID of the deleted External Key.

## Errors

Any method can also return the general [HTTP errors](https://platform.claude.com/docs/en/api/errors?sdk=http).

Each code below is the value of `error.details.error_code` in the response body.

- `external_key_in_workspace_policy` (HTTP status 400)

  The External Key can't be deleted or reconfigured while the organization's Workspace Policy lists it as an allowed key.

- `sandbox_egress_restricted` (HTTP status 403)

  The request came from a Claude sandbox with restricted network access, which is not allowed to make this request. Send it from outside the sandbox, or from a sandbox with unrestricted network access.

## Example

```bash
curl https://api.anthropic.com/v1/organizations/external_keys/$EXTERNAL_KEY_ID \
    -X DELETE \
    -H 'anthropic-version: 2026-10-21' \
    -H "Authorization: Bearer $ANTHROPIC_API_KEY"
```

### Response (200)

```json
{
  "id": "ekey_01AbCdEfGhIjKlMnOpQrStUv",
  "external_key_id": "ekey_01AbCdEfGhIjKlMnOpQrStUv",
  "type": "external_key_deleted"
}
```

## Example (Claude Platform on AWS)

```bash
curl https://aws-external-anthropic.$AWS_REGION.api.aws/v1/organizations/external_keys/$EXTERNAL_KEY_ID \
    -X DELETE \
    -H 'anthropic-version: 2026-10-21' \
    --aws-sigv4 "aws:amz:$AWS_REGION:aws-external-anthropic" \
    --user "$AWS_ACCESS_KEY_ID:$AWS_SECRET_ACCESS_KEY" \
    -H "x-amz-security-token: $AWS_SESSION_TOKEN" \
    -H "anthropic-workspace-id: $ANTHROPIC_AWS_WORKSPACE_ID"
```

## Example (Google Cloud, Anthropic managed)

```bash
curl https://claude.googleapis.com/v1/projects/$ANTHROPIC_GOOGLE_CLOUD_PROJECT/locations/global/claudeOrganization/invoke/v1/organizations/external_keys/$EXTERNAL_KEY_ID \
    -X DELETE \
    -H 'anthropic-version: 2026-10-21' \
    -H "Authorization: Bearer $(gcloud auth application-default print-access-token)"
```