---
title: Delete Invite
url: https://platform.claude.com/docs/en/api/organization/invites/delete
---

# Delete Invite

**DELETE** `/v1/organizations/invites/{invite_id}`

Delete a pending invite.

## Path parameters

- `invite_id: string`

  ID of the Invite.

## Headers

- `"anthropic-version": optional string`

  The version of the Claude API you want to use.

  Read more about versioning and our version history [here](https://platform.claude.com/docs/en/api/versioning?sdk=http).

## Returns

- `type: "invite_deleted"`

  Deleted object type.

  For Invites, this is always `"invite_deleted"`.

  default: invite_deleted

- `invite_id: string`

  ID of the Invite.

- `id: string`

  **Deprecated**: Use `invite_id` instead; `id` always has the same value.

  ID of the Invite.

## Errors

Any method can also return the general [HTTP errors](https://platform.claude.com/docs/en/api/errors?sdk=http).

Each code below is the value of `error.details.error_code` in the response body.

- `sandbox_egress_restricted` (HTTP status 403)

  The request came from a Claude sandbox with restricted network access, which is not allowed to make this request. Send it from outside the sandbox, or from a sandbox with unrestricted network access.

## Example

```bash
curl https://api.anthropic.com/v1/organizations/invites/$INVITE_ID \
    -X DELETE \
    -H 'anthropic-version: 2026-10-21' \
    -H "Authorization: Bearer $ANTHROPIC_API_KEY"
```

### Response (200)

```json
{
  "id": "invite_015gWxCN9Hfg2QhZwTK7Mdeu",
  "invite_id": "invite_015gWxCN9Hfg2QhZwTK7Mdeu",
  "type": "invite_deleted"
}
```