---
title: Delete Plugin
url: https://platform.claude.com/docs/en/api/organization/plugins/delete
---

# Delete Plugin

**DELETE** `/v1/organizations/plugins/{plugin_id}`

Permanently delete a Plugin and every version it holds, exactly as when an
administrator deletes it in claude.ai. The Plugin may belong to the organization or
to a member, including a member who has since left the organization. Do not delete a
Plugin only because your pipeline did not create it: a member or an administrator
might have added it in claude.ai.

An organization-owned Plugin's installation settings go with it; a member-owned
Plugin's shares are withdrawn and its owner no longer has it.

To take an organization-owned Plugin out of use reversibly, set its
organization-wide installation setting to `not_available` instead (and
remove or change any group settings, which override it for their members). Only a
Plugin in a `manual` marketplace can be deleted here; one synchronized from a
repository is removed by removing it from the repository (400).

**Accepted credentials:** an Admin API key with the `write:plugins` scope.

**Rate limit:** 60 requests per minute per organization, shared by all Plugins API requests that create, change, or delete something.

The `anthropic-beta: ce-plugins-2026-09-01` header is accepted but not required. A request without it must send `anthropic-version`. The Plugins API is available to Claude Enterprise organizations only. It is not available to Claude Platform (Claude Console) organizations, or to organizations with HIPAA readiness enabled.

## Path parameters

- `plugin_id: string`

  ID of the Plugin (prefixed `plugin_`).

## Headers

- `"anthropic-version": optional string`

  The version of the Claude API you want to use.

  Read more about versioning and our version history [here](https://platform.claude.com/docs/en/api/versioning?sdk=http).

## Returns

- `DeletedPlugin object`

  - `type: "plugin_deleted"`

    Always `plugin_deleted`.

    default: plugin_deleted

  - `plugin_id: string`

    The deleted Plugin's ID.

  - `id: string`

    **Deprecated**: Use `plugin_id` instead; `id` always has the same value.

    The deleted Plugin's ID.

## Errors

Any method can also return the general [HTTP errors](https://platform.claude.com/docs/en/api/errors?sdk=http).

Each code below is the value of `error.details.error_code` in the response body.

- `cmek_key_disabled` (HTTP status 400)

  The workspace's customer-managed encryption key is disabled or revoked. Re-enable the key, then retry.

- `sandbox_egress_restricted` (HTTP status 403)

  The request came from a Claude sandbox with restricted network access, which is not allowed to make this request. Send it from outside the sandbox, or from a sandbox with unrestricted network access.

## Example

```bash
curl https://api.anthropic.com/v1/organizations/plugins/$PLUGIN_ID \
    -X DELETE \
    -H 'anthropic-version: 2026-10-21' \
    -H "Authorization: Bearer $ANTHROPIC_API_KEY"
```

### Response (200)

```json
{
  "id": "plugin_01JyHfbRkZvD1gW7oTqXc3Ne",
  "plugin_id": "plugin_01JyHfbRkZvD1gW7oTqXc3Ne",
  "type": "plugin_deleted"
}
```