---
title: Delete RBAC Group
url: https://platform.claude.com/docs/en/api/organization/rbac_groups/delete
---

# Delete RBAC Group

**DELETE** `/v1/organizations/rbac_groups/{rbac_group_id}`

Delete an RBAC Group. Groups provisioned by an identity provider (source type `"scim"`) cannot be deleted via the API while a directory is connected.

The RBAC Groups API is available to Claude Enterprise organizations only.

## Path parameters

- `rbac_group_id: string`

  ID of the RBAC Group.

## Headers

- `"anthropic-version": optional string`

  The version of the Claude API you want to use.

  Read more about versioning and our version history [here](https://platform.claude.com/docs/en/api/versioning?sdk=http).

## Returns

- `DeletedRBACGroup object`

  - `type: "rbac_group_deleted"`

    Deleted object type.

    For RBAC Groups, this is always `"rbac_group_deleted"`.

    default: rbac_group_deleted

  - `rbac_group_id: string`

    ID of the RBAC Group.

  - `id: string`

    **Deprecated**: Use `rbac_group_id` instead; `id` always has the same value.

    ID of the RBAC Group.

## Errors

Any method can also return the general [HTTP errors](https://platform.claude.com/docs/en/api/errors?sdk=http).

Each code below is the value of `error.details.error_code` in the response body.

- `rbac_group_grants_owner_access` (HTTP status 400)

  A role attached to an RBAC Group in the request grants owner access, so this API does not add members to that group (directly or through an invite), remove its members, or delete it. Make the change in the organization's admin settings in Claude.

- `rbac_group_owner_access_unconfirmed` (HTTP status 400)

  The API could not finish checking whether an RBAC Group in the request grants owner access, so it made no change. Retrying the same request will not help. Make the change in the organization's admin settings in Claude.

- `sandbox_egress_restricted` (HTTP status 403)

  The request came from a Claude sandbox with restricted network access, which is not allowed to make this request. Send it from outside the sandbox, or from a sandbox with unrestricted network access.

## Example

```bash
curl https://api.anthropic.com/v1/organizations/rbac_groups/$RBAC_GROUP_ID \
    -X DELETE \
    -H 'anthropic-version: 2026-10-21' \
    -H "Authorization: Bearer $ANTHROPIC_API_KEY"
```

### Response (200)

```json
{
  "id": "rbac_group_012rppKaSVsmTo6NqRDXQXNF",
  "rbac_group_id": "rbac_group_012rppKaSVsmTo6NqRDXQXNF",
  "type": "rbac_group_deleted"
}
```