---
title: Delete Service Account Workspace Member
url: https://platform.claude.com/docs/en/api/organization/workspaces/service_accounts/remove
---

# Delete Service Account Workspace Member

**DELETE** `/v1/organizations/workspaces/{workspace_id}/service_accounts/{service_account_id}`

**Requires an OAuth access token with the `org:admin` scope**, from `ant auth login --scope org:admin` or a workload identity federation rule; Admin API keys are not accepted. See [Manage WIF with the Admin API](https://platform.claude.com/docs/en/manage-claude/wif-admin-api?sdk=http).

Remove a service account from a workspace.

Removal is idempotent (returns 200 even if the membership was already
removed). A DELETE against the implicit default-workspace membership
returns 200 but is a no-op and the membership persists; deleting an
explicit default-workspace row reverts to the implicit `workspace_user`
membership. Archived workspaces return 400.

## Path parameters

- `workspace_id: string`

  ID of the workspace.

- `service_account_id: string`

  ID of the service account.

## Headers

- `"anthropic-version": optional string`

  The version of the Claude API you want to use.

  Read more about versioning and our version history [here](https://platform.claude.com/docs/en/api/versioning?sdk=http).

## Returns

- `type: "service_account_workspace_member_deleted"`

  default: service_account_workspace_member_deleted

- `service_account_id: string`

  Tagged service account ID (`svac_...`) named in the delete request. Removal is idempotent; see the endpoint description for the implicit-membership no-op.

- `workspace_id: string`

  Tagged workspace ID (`wrkspc_...`) named in the delete request.

## Errors

Any method can also return the general [HTTP errors](https://platform.claude.com/docs/en/api/errors?sdk=http).

Each code below is the value of `error.details.error_code` in the response body.

- `sandbox_egress_restricted` (HTTP status 403)

  The request came from a Claude sandbox with restricted network access, which is not allowed to make this request. Send it from outside the sandbox, or from a sandbox with unrestricted network access.

## Example

```bash
curl https://api.anthropic.com/v1/organizations/workspaces/$WORKSPACE_ID/service_accounts/$SERVICE_ACCOUNT_ID \
    -X DELETE \
    -H 'anthropic-version: 2026-10-21' \
    -H "Authorization: Bearer $ANTHROPIC_API_KEY"
```

### Response (200)

```json
{
  "service_account_id": "service_account_id",
  "type": "service_account_workspace_member_deleted",
  "workspace_id": "workspace_id"
}
```