---
title: Delete Workspace Member
url: https://platform.claude.com/docs/en/api/organization/workspaces/members/remove
---

# Delete Workspace Member

**DELETE** `/v1/organizations/workspaces/{workspace_id}/members/{user_id}`

Delete Workspace Member

## Path parameters

- `workspace_id: string`

  ID of the Workspace.

- `user_id: string`

  ID of the User.

## Headers

- `"anthropic-version": optional string`

  The version of the Claude API you want to use.

  Read more about versioning and our version history [here](https://platform.claude.com/docs/en/api/versioning?sdk=http).

## Returns

- `type: "workspace_member_deleted"`

  Deleted object type.

  For Workspace Members, this is always `"workspace_member_deleted"`.

  default: workspace_member_deleted

- `user_id: string`

  ID of the User.

- `workspace_id: string`

  ID of the Workspace.

## Errors

Any method can also return the general [HTTP errors](https://platform.claude.com/docs/en/api/errors?sdk=http).

Each code below is the value of `error.details.error_code` in the response body.

- `sandbox_egress_restricted` (HTTP status 403)

  The request came from a Claude sandbox with restricted network access, which is not allowed to make this request. Send it from outside the sandbox, or from a sandbox with unrestricted network access.

## Example

```bash
curl https://api.anthropic.com/v1/organizations/workspaces/$WORKSPACE_ID/members/$USER_ID \
    -X DELETE \
    -H 'anthropic-version: 2026-10-21' \
    -H "Authorization: Bearer $ANTHROPIC_API_KEY"
```

### Response (200)

```json
{
  "type": "workspace_member_deleted",
  "user_id": "user_01WxYzAbCdEfGhJkMnPqRsTu",
  "workspace_id": "wrkspc_01AbCdEfGhJkLmNpQrStUvWx"
}
```