---
title: Deny Spend Limit Increase Request
url: https://platform.claude.com/docs/en/api/organization/spend_limits/increase_requests/deny
---

# Deny Spend Limit Increase Request

**POST** `/v1/organizations/spend_limit_increase_requests/{spend_limit_increase_request_id}/deny`

Deny a pending spend limit increase request.

Idempotent on `denied`; denying an already-`approved` request returns
400. Anthropic emails the requester unless `suppress_notification` is set.

## Path parameters

- `spend_limit_increase_request_id: string`

  ID of the spend limit increase request.

## Headers

- `"anthropic-version": optional string`

  The version of the Claude API you want to use.

  Read more about versioning and our version history [here](https://platform.claude.com/docs/en/api/versioning?sdk=http).

## Body parameters

- `suppress_notification: optional boolean`

## Returns

- `SpendLimitIncreaseRequest object`

  - `type: "spend_limit_increase_request"`

    default: spend_limit_increase_request

  - `id: string`

  - `actor: SpendLimitIncreaseRequestActor`

    Who submitted the increase request.

    - `SpendLimitUserActor object`

      A user within the organization. `name` and `email_address` are
      null when the underlying account is unavailable or has been deleted;
      `deleted` is true only for deleted accounts.

      - `type: "user_actor"`

        Actor type. Always `user_actor`.

        default: user_actor

      - `deleted: boolean`

        True only when the underlying account has been deleted.

        default: false

      - `email_address: string or null`

        The user's email address. Null when the account is unavailable or has been deleted.

      - `name: string or null`

        The user's current display name. Null when the account is unavailable, has been deleted, or has no name set.

      - `user_id: string`

        Tagged ID of the user.

    - `SpendLimitScopedAPIKeyActor object`

      A scoped Admin API key acting on behalf of the organization.

      - `type: "scoped_api_key_actor"`

        default: scoped_api_key_actor

      - `scoped_api_key_id: string`

  - `created_at: string`

    format: date-time

  - `period: SpendLimitPeriod`

    - `"daily"`

    - `"monthly"`

    - `"weekly"`

  - `resolution: SpendLimitIncreaseRequestResolution or null`

    How the request was resolved, or `null` while it is pending.

    - `SpendLimitIncreaseRequestDecisionResolution object`

      The request was resolved in some way other than automatic approval: an
      approve or deny call to this API, an admin's action in claude.ai, or an
      action by Anthropic.

      - `type: "decision"`

        Always `decision` for this variant.

        default: decision

    - `SpendLimitIncreaseRequestAutoApprovalResolution object`

      The request was approved automatically under the organization's
      auto-approval setting. The member's per-user limit for the request's
      `period` was raised by a fixed amount for the rest of that period. While
      the raise is in place, that limit's `auto_raise` field says when it
      expires.

      - `type: "auto_approval"`

        Always `auto_approval` for this variant.

        default: auto_approval

      - `amount: string`

        The per-user limit the approval set, as a non-negative integer decimal string in the minor unit of `currency`.

      - `currency: string`

        ISO 4217 code of the currency of `amount` and `increase_amount`.

      - `increase_amount: string`

        What the approval added to the limit that stopped the member, as a non-negative integer decimal string in the minor unit of `currency`.

  - `resolved_at: string or null`

    format: date-time

  - `resolved_by: SpendLimitIncreaseRequestResolvedBy or null`

    Who approved or denied the increase request.

    - `SpendLimitUserActor object`

      A user within the organization. `name` and `email_address` are
      null when the underlying account is unavailable or has been deleted;
      `deleted` is true only for deleted accounts.

    - `SpendLimitScopedAPIKeyActor object`

      A scoped Admin API key acting on behalf of the organization.

  - `spend_summary: SpendSummary or null`

    Per-member effective-limit report row (`GET /spend_limits/effective`).

    - `actor: SpendLimitUserActor or SpendLimitScopedAPIKeyActor`

      - `SpendLimitUserActor object`

        A user within the organization. `name` and `email_address` are
        null when the underlying account is unavailable or has been deleted;
        `deleted` is true only for deleted accounts.

      - `SpendLimitScopedAPIKeyActor object`

        A scoped Admin API key acting on behalf of the organization.

    - `amount: string or null`

      Effective limit amount as a non-negative integer decimal string in the minor unit of `currency` (cents for USD). `null` means no limit applies for this row's `period` — each period resolves independently, so another period may still cap this member.

    - `auto_raise: SpendLimitAutoRaise or null`

      The `auto_raise` of the limit that `spend_limit_id` identifies: `null` unless `source` is the member's own per-user limit (type `user`) and that limit has an automatic raise.

      - `expires_at: string`

        RFC 3339 datetime at which the raise expires: the start of the limit's next period. The limit keeps the raised amount until Anthropic reverts it some time later, so this can be in the past.

        format: date-time

      - `reverts_to: SpendLimitAutoRaiseRevertsTo`

        What the revert does: restore the member's earlier per-user amount, or remove this limit so an inherited one applies again.

        - `SpendLimitAutoRaiseRevertsToAmount object`

          The member had a per-user limit before the raise. The revert restores
          this amount.

          - `type: "amount"`

            Always `amount` for this variant.

            default: amount

          - `amount: string`

            The per-user limit the member had before the raise, as a non-negative integer decimal string in the minor unit of the limit's `currency`.

        - `SpendLimitAutoRaiseRevertsToInherited object`

          The member had no per-user limit for this period before the raise. The
          revert removes this limit, and any inherited limit applies again.

          - `type: "inherited"`

            Always `inherited` for this variant.

            default: inherited

      - `spend_limit_increase_request_id: string`

        Tagged ID (`slir_...`) of the spend-limit increase request whose automatic approval set this limit.

    - `currency: string`

      ISO 4217 code of the organization's billing currency; the unit for `amount` and `period_to_date_spend`.

    - `period: SpendLimitPeriod`

      Period this row's effective limit and spend are reported for.

    - `period_to_date_spend: string`

      The member's spend so far in the current period, as a non-negative decimal string in the minor unit of `currency` (cents for USD). May carry fractional minor units up to three decimal places (e.g. `"12050.5"`) — metered usage is not rounded to whole cents. Reads as `"0"` when the spend reading is temporarily unavailable.

    - `scope: SpendLimitUserScope or SpendLimitSeatTierScope or SpendLimitRBACGroupScope or 4 more`

      - `SpendLimitUserScope object`

        Scope selecting a single member of the organization.

        - `type: "user"`

          Scope type. Always `user` for this scope.

          default: user

        - `user_id: string`

          Tagged ID of the member the spend limit applies to.

      - `SpendLimitSeatTierScope object`

        - `type: "seat_tier"`

          default: seat_tier

        - `seat_tier: string`

      - `SpendLimitRBACGroupScope object`

        - `type: "rbac_group"`

          default: rbac_group

        - `rbac_group_id: string`

      - `SpendLimitOrganizationServiceScope object`

        - `type: "organization_service"`

          default: organization_service

        - `service: string`

      - `SpendLimitOrganizationScope object`

        - `type: "organization"`

          default: organization

      - `SpendLimitWorkspaceScope object`

        Scope selecting one workspace of a Claude Console organization.

        - `type: "workspace"`

          Scope type. Always `workspace` for this scope.

          default: workspace

        - `workspace_id: string`

          Tagged ID of the workspace the spend limit applies to.

      - `SpendLimitUsageTierScope object`

        Scope of the monthly spend cap Anthropic sets for a Claude Console
        organization from its usage tier, or a higher cap Anthropic granted the
        organization. Read-only; its `created_at` and `updated_at` are the
        organization's creation time, so `amount` can change while `updated_at` stays
        the same.

        - `type: "usage_tier"`

          Scope type. Always `usage_tier` for this scope.

          default: usage_tier

    - `source: SpendLimitUserScope or SpendLimitSeatTierScope or SpendLimitRBACGroupScope or 4 more`

      - `SpendLimitUserScope object`

        Scope selecting a single member of the organization.

      - `SpendLimitSeatTierScope object`

      - `SpendLimitRBACGroupScope object`

      - `SpendLimitOrganizationServiceScope object`

      - `SpendLimitOrganizationScope object`

      - `SpendLimitWorkspaceScope object`

        Scope selecting one workspace of a Claude Console organization.

      - `SpendLimitUsageTierScope object`

        Scope of the monthly spend cap Anthropic sets for a Claude Console
        organization from its usage tier, or a higher cap Anthropic granted the
        organization. Read-only; its `created_at` and `updated_at` are the
        organization's creation time, so `amount` can change while `updated_at` stays
        the same.

    - `spend_limit_id: string`

  - `status: SpendLimitIncreaseRequestStatus`

    - `"approved"`

    - `"denied"`

    - `"pending"`

## Errors

Any method can also return the general [HTTP errors](https://platform.claude.com/docs/en/api/errors?sdk=http).

Each code below is the value of `error.details.error_code` in the response body.

- `sandbox_egress_restricted` (HTTP status 403)

  The request came from a Claude sandbox with restricted network access, which is not allowed to make this request. Send it from outside the sandbox, or from a sandbox with unrestricted network access.

## Example

```bash
curl https://api.anthropic.com/v1/organizations/spend_limit_increase_requests/$SPEND_LIMIT_INCREASE_REQUEST_ID/deny \
    -H 'Content-Type: application/json' \
    -H 'anthropic-version: 2026-10-21' \
    -H "Authorization: Bearer $ANTHROPIC_API_KEY" \
    -d '{}'
```

### Response (200)

```json
{
  "id": "id",
  "actor": {
    "deleted": true,
    "email_address": "email_address",
    "name": "name",
    "type": "user_actor",
    "user_id": "user_01WxYzAbCdEfGhJkMnPqRsTu"
  },
  "created_at": "2019-12-27T18:11:19.117Z",
  "period": "daily",
  "resolution": {
    "type": "decision"
  },
  "resolved_at": "2019-12-27T18:11:19.117Z",
  "resolved_by": {
    "deleted": true,
    "email_address": "email_address",
    "name": "name",
    "type": "user_actor",
    "user_id": "user_01WxYzAbCdEfGhJkMnPqRsTu"
  },
  "spend_summary": {
    "actor": {
      "deleted": true,
      "email_address": "email_address",
      "name": "name",
      "type": "user_actor",
      "user_id": "user_01WxYzAbCdEfGhJkMnPqRsTu"
    },
    "amount": "50000",
    "auto_raise": {
      "expires_at": "2019-12-27T18:11:19.117Z",
      "reverts_to": {
        "amount": "50000",
        "type": "amount"
      },
      "spend_limit_increase_request_id": "spend_limit_increase_request_id"
    },
    "currency": "USD",
    "period": "daily",
    "period_to_date_spend": "12050.5",
    "scope": {
      "type": "user",
      "user_id": "user_01WxYzAbCdEfGhJkMnPqRsTu"
    },
    "source": {
      "type": "user",
      "user_id": "user_01WxYzAbCdEfGhJkMnPqRsTu"
    },
    "spend_limit_id": "spend_limit_id"
  },
  "status": "approved",
  "type": "spend_limit_increase_request"
}
```