---
title: Disable API Key
url: https://platform.claude.com/docs/en/api/organization/api_keys/disable
---

# Disable API Key

**POST** `/v1/organizations/api_keys/{api_key_id}/disable`

Turn an API key off until it's enabled again.

Its `status` becomes `inactive`, and requests that use it are refused.

## Path parameters

- `api_key_id: string`

  ID of the API key.

## Headers

- `"anthropic-version": optional string`

  The version of the Claude API you want to use.

  Read more about versioning and our version history [here](https://platform.claude.com/docs/en/api/versioning?sdk=http).

## Returns

- `APIKey object`

  - `type: "api_key"`

    Object type.

    For API Keys, this is always `"api_key"`.

    default: api_key

  - `id: string`

    ID of the API key.

  - `created_at: string`

    RFC 3339 datetime string indicating when the API Key was created.

    format: date-time

  - `created_by: APIKeyCreatedBy or null`

    The ID and type of the actor that created the API key, or `null` when the
    creator is not recorded (legacy, workload-identity-federated, or
    system-created keys).

    - `type: "service_account" or "user"`

      Type of the actor that created the object.

      - `"service_account"`

      - `"user"`

    - `id: string`

      ID of the actor that created the object.

  - `expires_at: string or null`

    RFC 3339 datetime string indicating when the API Key expires, or `null` if it never expires.

    format: date-time

  - `key_type: APIKeyType`

    Type of the API key.

    - `"user"` or `"service_account"`: acts as the user or service account in `principal`.
    - `"legacy_workspace"`: has a Workspace and no `principal`.
    - `"legacy_admin"`: an Admin API key, which has no Workspace and no `principal`.

    No type will ever need more data, because `principal` and `scope` hold it.

    - `"legacy_admin"`

    - `"legacy_workspace"`

    - `"service_account"`

    - `"user"`

  - `name: string`

    Name of the API key.

  - `partial_key_hint: string or null`

    Partially redacted hint for the API key.

  - `principal: APIKeyUserActor or APIKeyServiceAccountActor or null`

    The principal the API key acts as (a User or a Service Account), or `null` if the API key is not bound to a principal.

    - `APIKeyUserActor object`

      - `type: "user_actor"`

        Principal type. Always `"user_actor"` for a User.

        default: user_actor

      - `user_id: string`

        ID of the User the API key acts as.

    - `APIKeyServiceAccountActor object`

      - `type: "service_account_actor"`

        Principal type. Always `"service_account_actor"` for a Service Account.

        default: service_account_actor

      - `service_account_id: string`

        ID of the Service Account the API key acts as.

  - `scope: APIKeyOrganizationScope or APIKeyWorkspaceScope`

    Where the API key belongs: its Workspace (`{"type": "workspace", "workspace_id": "wrkspc_..."}`, with the Workspace's real ID even when it is the organization's default Workspace), or the organization (`{"type": "organization"}`) for an Admin API key or a principal-bound API key that has no Workspace.

    - `APIKeyOrganizationScope object`

      - `type: "organization"`

        Scope type. Always `"organization"`: the API key has no Workspace. Only a principal-bound API key or an Admin API key can have this scope.

        default: organization

    - `APIKeyWorkspaceScope object`

      - `type: "workspace"`

        Scope type. Always `"workspace"`: the API key belongs to one Workspace.

        default: workspace

      - `workspace_id: string`

        ID of the Workspace the API key belongs to, including when it is the organization's default Workspace.

  - `status: "active" or "archived" or "expired" or "inactive"`

    Status of the API key.

    - `"active"`

    - `"archived"`

    - `"expired"`

    - `"inactive"`

## Errors

Any method can also return the general [HTTP errors](https://platform.claude.com/docs/en/api/errors?sdk=http).

Each code below is the value of `error.details.error_code` in the response body.

- `api_key_requester_unconfirmed` (HTTP status 403)

  The API could not confirm that this request came from your organization, so it refused a change to an API key. If you were updating an API key, the key did not change. If you were archiving a service account, it is archived, but some of its API keys are not. If you were removing a user, they are still a member, but they may be signed out and some of their API keys may be turned off. It is safe to send the same request again. If the error continues, contact Anthropic support and give them the `request_id` from this response.

- `sandbox_egress_restricted` (HTTP status 403)

  The request came from a Claude sandbox with restricted network access, which is not allowed to make this request. Send it from outside the sandbox, or from a sandbox with unrestricted network access.

## Example

```bash
curl https://api.anthropic.com/v1/organizations/api_keys/$API_KEY_ID/disable \
    -X POST \
    -H 'Content-Length: 0' \
    -H 'anthropic-version: 2026-10-21' \
    -H "Authorization: Bearer $ANTHROPIC_API_KEY"
```

### Response (200)

```json
{
  "id": "apikey_01BcDeFgHjKmNpQrStUvWxYz",
  "created_at": "2024-10-30T23:58:27.427722Z",
  "created_by": {
    "id": "user_01WxYzAbCdEfGhJkMnPqRsTu",
    "type": "user"
  },
  "expires_at": "2024-10-30T23:58:27.427722Z",
  "key_type": "user",
  "name": "Developer Key",
  "partial_key_hint": "sk-ant-api03-R2D...igAA",
  "principal": {
    "type": "user_actor",
    "user_id": "user_01WxYzAbCdEfGhJkMnPqRsTu"
  },
  "scope": {
    "type": "workspace",
    "workspace_id": "wrkspc_01AbCdEfGhJkLmNpQrStUvWx"
  },
  "status": "active",
  "type": "api_key"
}
```