---
title: Download Plugin Version Archive
url: https://platform.claude.com/docs/en/api/organization/plugins/versions/download
---

# Download Plugin Version Archive

**GET** `/v1/organizations/plugins/{plugin_id}/versions/{version}/content`

Download one version's `.zip` archive, exactly as stored. Downloads of Plugins from
members' personal plugin marketplaces can be recorded on the Compliance API activity
feed.

The response body is the archive (`Content-Type: application/zip`), sent as an
attachment whose filename is derived from the Plugin's name; name saved files from
the IDs in the request path, since that filename is not unique.

**Accepted credentials:** an Admin API key with the `read:plugins` or `read:org_audit` scope, or a Compliance Access Key with the `read:compliance_org_data` scope. That scope is accepted only while the Compliance API is enabled.

Every read scope above (`read:plugins`, `read:org_audit`, and
`read:compliance_org_data`) can download the files of plugins in members' personal
marketplaces, including files that claude.ai's admin settings do not show, and a
`read:org_audit` or `read:compliance_org_data` key created for all of your parent
organization's linked organizations can do this in any organization under it that has
access to this API, by passing `organization_id`. The Compliance API activity feed can
record such a download as a `claude_plugin_archive_accessed` event, which identifies
the key, the plugin, the version, and the member. It does so only while activity
events are captured for the plugin's organization, and a record is not guaranteed even
then. The files are served whether or not the download is recorded. Downloads of
organization-owned plugins are not recorded.

**Rate limit:** 300 requests per minute for the organization the key was created in (the parent organization, if the key has no organization of its own), shared by all Plugins API `GET` and validation requests.

The `anthropic-beta: ce-plugins-2026-09-01` header is accepted but not required. A request without it must send `anthropic-version`. The Plugins API is available to Claude Enterprise organizations only. It is not available to Claude Platform (Claude Console) organizations, or to organizations with HIPAA readiness enabled.

## Path parameters

- `plugin_id: string`

  ID of the Plugin (prefixed `plugin_`).

- `version: string`

  ID of the Plugin Version (prefixed `pluginver_`). `latest` is not accepted here.

## Query parameters

- `organization_id: optional string`

  For a `read:org_audit` or `read:compliance_org_data` key created for all of a parent organization's linked organizations: a child organization of that parent to read instead of the organization the key was created in, given as the organization's UUID or its `org_`-prefixed ID. A value that is neither returns a 400; an organization that is not a child of the key's parent, or where the Plugins API is not available, returns a 404. Any other key may pass only its own organization's ID here; another organization returns a 404. A key with no organization of its own must always pass `organization_id`.

## Headers

- `"anthropic-version": optional string`

  The version of the Claude API you want to use.

  Read more about versioning and our version history [here](https://platform.claude.com/docs/en/api/versioning?sdk=http).

## Errors

Any method can also return the general [HTTP errors](https://platform.claude.com/docs/en/api/errors?sdk=http).

Each code below is the value of `error.details.error_code` in the response body.

- `cmek_key_disabled` (HTTP status 400)

  The workspace's customer-managed encryption key is disabled or revoked. Re-enable the key, then retry.

- `cmek_key_network_blocked` (HTTP status 400)

  The key management service's network access controls blocked the request to the workspace's customer-managed encryption key. The key itself may be healthy.

- `sandbox_egress_restricted` (HTTP status 403)

  The request came from a Claude sandbox with restricted network access, which is not allowed to make this request. Send it from outside the sandbox, or from a sandbox with unrestricted network access.

## Example

```bash
curl https://api.anthropic.com/v1/organizations/plugins/$PLUGIN_ID/versions/$VERSION/content \
    -H 'anthropic-version: 2026-10-21' \
    -H "Authorization: Bearer $ANTHROPIC_API_KEY"
```