---
title: Effective
url: https://platform.claude.com/docs/en/api/organization/spend_limits/effective
---

# Effective

## List Effective Spend Limits

**GET** `/v1/organizations/spend_limits/effective`

List each member's effective spend limit and period-to-date spend.

Returns one row per (member, period) the member resolves a spend limit
for, with the `source` scope the spend limit was inherited from.
Paginates by member, so a member's periods never split across pages.
Supported for Claude Enterprise organizations only, not for Claude Console
organizations.

### Query parameters

- `limit: optional number`

  Maximum number of members per page. A member's period rows never split across pages, so a page may carry more rows than this. Defaults to `20`.

  default: 20, minimum: 1, maximum: 1000

- `page: optional string`

  Opaque cursor from a previous response's `next_page` field.

- `"period[]": optional array of SpendLimitPeriod`

  Restrict the report to these limit periods. Omit to return one row per period each member resolves a spend limit for.

  maxItems: 3

  - `"daily"`

  - `"monthly"`

  - `"weekly"`

- `"user_ids[]": optional array of string`

  Restrict the report to these members, by tagged user ID (`user_...`). At most 100 entries.

  maxItems: 100

### Headers

- `"anthropic-version": optional string`

  The version of the Claude API you want to use.

  Read more about versioning and our version history [here](https://platform.claude.com/docs/en/api/versioning?sdk=http).

### Returns

- `data: array of SpendSummary`

  - `actor: SpendLimitUserActor or SpendLimitScopedAPIKeyActor`

    - `SpendLimitUserActor object`

      A user within the organization. `name` and `email_address` are
      null when the underlying account is unavailable or has been deleted;
      `deleted` is true only for deleted accounts.

      - `type: "user_actor"`

        Actor type. Always `user_actor`.

        default: user_actor

      - `deleted: boolean`

        True only when the underlying account has been deleted.

        default: false

      - `email_address: string or null`

        The user's email address. Null when the account is unavailable or has been deleted.

      - `name: string or null`

        The user's current display name. Null when the account is unavailable, has been deleted, or has no name set.

      - `user_id: string`

        Tagged ID of the user.

    - `SpendLimitScopedAPIKeyActor object`

      A scoped Admin API key acting on behalf of the organization.

      - `type: "scoped_api_key_actor"`

        default: scoped_api_key_actor

      - `scoped_api_key_id: string`

  - `amount: string or null`

    Effective limit amount as a non-negative integer decimal string in the minor unit of `currency` (cents for USD). `null` means no limit applies for this row's `period` — each period resolves independently, so another period may still cap this member.

  - `auto_raise: SpendLimitAutoRaise or null`

    The `auto_raise` of the limit that `spend_limit_id` identifies: `null` unless `source` is the member's own per-user limit (type `user`) and that limit has an automatic raise.

    - `expires_at: string`

      RFC 3339 datetime at which the raise expires: the start of the limit's next period. The limit keeps the raised amount until Anthropic reverts it some time later, so this can be in the past.

      format: date-time

    - `reverts_to: SpendLimitAutoRaiseRevertsTo`

      What the revert does: restore the member's earlier per-user amount, or remove this limit so an inherited one applies again.

      - `SpendLimitAutoRaiseRevertsToAmount object`

        The member had a per-user limit before the raise. The revert restores
        this amount.

        - `type: "amount"`

          Always `amount` for this variant.

          default: amount

        - `amount: string`

          The per-user limit the member had before the raise, as a non-negative integer decimal string in the minor unit of the limit's `currency`.

      - `SpendLimitAutoRaiseRevertsToInherited object`

        The member had no per-user limit for this period before the raise. The
        revert removes this limit, and any inherited limit applies again.

        - `type: "inherited"`

          Always `inherited` for this variant.

          default: inherited

    - `spend_limit_increase_request_id: string`

      Tagged ID (`slir_...`) of the spend-limit increase request whose automatic approval set this limit.

  - `currency: string`

    ISO 4217 code of the organization's billing currency; the unit for `amount` and `period_to_date_spend`.

  - `period: SpendLimitPeriod`

    Period this row's effective limit and spend are reported for.

    - `"daily"`

    - `"monthly"`

    - `"weekly"`

  - `period_to_date_spend: string`

    The member's spend so far in the current period, as a non-negative decimal string in the minor unit of `currency` (cents for USD). May carry fractional minor units up to three decimal places (e.g. `"12050.5"`) — metered usage is not rounded to whole cents. Reads as `"0"` when the spend reading is temporarily unavailable.

  - `scope: SpendLimitUserScope or SpendLimitSeatTierScope or SpendLimitRBACGroupScope or 4 more`

    - `SpendLimitUserScope object`

      Scope selecting a single member of the organization.

      - `type: "user"`

        Scope type. Always `user` for this scope.

        default: user

      - `user_id: string`

        Tagged ID of the member the spend limit applies to.

    - `SpendLimitSeatTierScope object`

      - `type: "seat_tier"`

        default: seat_tier

      - `seat_tier: string`

    - `SpendLimitRBACGroupScope object`

      - `type: "rbac_group"`

        default: rbac_group

      - `rbac_group_id: string`

    - `SpendLimitOrganizationServiceScope object`

      - `type: "organization_service"`

        default: organization_service

      - `service: string`

    - `SpendLimitOrganizationScope object`

      - `type: "organization"`

        default: organization

    - `SpendLimitWorkspaceScope object`

      Scope selecting one workspace of a Claude Console organization.

      - `type: "workspace"`

        Scope type. Always `workspace` for this scope.

        default: workspace

      - `workspace_id: string`

        Tagged ID of the workspace the spend limit applies to.

    - `SpendLimitUsageTierScope object`

      Scope of the monthly spend cap Anthropic sets for a Claude Console
      organization from its usage tier, or a higher cap Anthropic granted the
      organization. Read-only; its `created_at` and `updated_at` are the
      organization's creation time, so `amount` can change while `updated_at` stays
      the same.

      - `type: "usage_tier"`

        Scope type. Always `usage_tier` for this scope.

        default: usage_tier

  - `source: SpendLimitUserScope or SpendLimitSeatTierScope or SpendLimitRBACGroupScope or 4 more`

    - `SpendLimitUserScope object`

      Scope selecting a single member of the organization.

    - `SpendLimitSeatTierScope object`

    - `SpendLimitRBACGroupScope object`

    - `SpendLimitOrganizationServiceScope object`

    - `SpendLimitOrganizationScope object`

    - `SpendLimitWorkspaceScope object`

      Scope selecting one workspace of a Claude Console organization.

    - `SpendLimitUsageTierScope object`

      Scope of the monthly spend cap Anthropic sets for a Claude Console
      organization from its usage tier, or a higher cap Anthropic granted the
      organization. Read-only; its `created_at` and `updated_at` are the
      organization's creation time, so `amount` can change while `updated_at` stays
      the same.

  - `spend_limit_id: string`

- `next_page: string or null`

### Errors

Any method can also return the general [HTTP errors](https://platform.claude.com/docs/en/api/errors?sdk=http).

Each code below is the value of `error.details.error_code` in the response body.

- `organization_type_not_supported` (HTTP status 400)

  The endpoint does not support the organization's type. Each endpoint's description says which organization types it supports.

### Example

```bash
curl https://api.anthropic.com/v1/organizations/spend_limits/effective \
    -H 'anthropic-version: 2026-10-21' \
    -H "Authorization: Bearer $ANTHROPIC_API_KEY"
```

#### Response (200)

```json
{
  "data": [
    {
      "actor": {
        "deleted": true,
        "email_address": "email_address",
        "name": "name",
        "type": "user_actor",
        "user_id": "user_01WxYzAbCdEfGhJkMnPqRsTu"
      },
      "amount": "50000",
      "auto_raise": {
        "expires_at": "2019-12-27T18:11:19.117Z",
        "reverts_to": {
          "amount": "50000",
          "type": "amount"
        },
        "spend_limit_increase_request_id": "spend_limit_increase_request_id"
      },
      "currency": "USD",
      "period": "daily",
      "period_to_date_spend": "12050.5",
      "scope": {
        "type": "user",
        "user_id": "user_01WxYzAbCdEfGhJkMnPqRsTu"
      },
      "source": {
        "type": "user",
        "user_id": "user_01WxYzAbCdEfGhJkMnPqRsTu"
      },
      "spend_limit_id": "spend_limit_id"
    }
  ],
  "next_page": "next_page"
}
```