---
title: Enable API Key
url: https://platform.claude.com/docs/en/api/organization/api_keys/enable
---

# Enable API Key

**POST** `/v1/organizations/api_keys/{api_key_id}/enable`

Turn a disabled API key back on.

Its `status` becomes `active`. An archived or expired API key can't be turned back
on, and a disabled Admin API key can be turned back on only in the Console.

## Path parameters

- `api_key_id: string`

  ID of the API key.

## Headers

- `"anthropic-version": optional string`

  The version of the Claude API you want to use.

  Read more about versioning and our version history [here](https://platform.claude.com/docs/en/api/versioning?sdk=http).

## Returns

- `APIKey object`

  - `type: "api_key"`

    Object type.

    For API Keys, this is always `"api_key"`.

    default: api_key

  - `id: string`

    ID of the API key.

  - `created_at: string`

    RFC 3339 datetime string indicating when the API Key was created.

    format: date-time

  - `created_by: APIKeyCreatedBy or null`

    The ID and type of the actor that created the API key, or `null` when the
    creator is not recorded (legacy, workload-identity-federated, or
    system-created keys).

    - `type: "service_account" or "user"`

      Type of the actor that created the object.

      - `"service_account"`

      - `"user"`

    - `id: string`

      ID of the actor that created the object.

  - `expires_at: string or null`

    RFC 3339 datetime string indicating when the API Key expires, or `null` if it never expires.

    format: date-time

  - `key_type: APIKeyType`

    Type of the API key.

    - `"user"` or `"service_account"`: acts as the user or service account in `principal`.
    - `"legacy_workspace"`: has a Workspace and no `principal`.
    - `"legacy_admin"`: an Admin API key, which has no Workspace and no `principal`.

    No type will ever need more data, because `principal` and `scope` hold it.

    - `"legacy_admin"`

    - `"legacy_workspace"`

    - `"service_account"`

    - `"user"`

  - `name: string`

    Name of the API key.

  - `partial_key_hint: string or null`

    Partially redacted hint for the API key.

  - `principal: APIKeyUserActor or APIKeyServiceAccountActor or null`

    The principal the API key acts as (a User or a Service Account), or `null` if the API key is not bound to a principal.

    - `APIKeyUserActor object`

      - `type: "user_actor"`

        Principal type. Always `"user_actor"` for a User.

        default: user_actor

      - `user_id: string`

        ID of the User the API key acts as.

    - `APIKeyServiceAccountActor object`

      - `type: "service_account_actor"`

        Principal type. Always `"service_account_actor"` for a Service Account.

        default: service_account_actor

      - `service_account_id: string`

        ID of the Service Account the API key acts as.

  - `scope: APIKeyOrganizationScope or APIKeyWorkspaceScope`

    Where the API key belongs: its Workspace (`{"type": "workspace", "workspace_id": "wrkspc_..."}`, with the Workspace's real ID even when it is the organization's default Workspace), or the organization (`{"type": "organization"}`) for an Admin API key or a principal-bound API key that has no Workspace.

    - `APIKeyOrganizationScope object`

      - `type: "organization"`

        Scope type. Always `"organization"`: the API key has no Workspace. Only a principal-bound API key or an Admin API key can have this scope.

        default: organization

    - `APIKeyWorkspaceScope object`

      - `type: "workspace"`

        Scope type. Always `"workspace"`: the API key belongs to one Workspace.

        default: workspace

      - `workspace_id: string`

        ID of the Workspace the API key belongs to, including when it is the organization's default Workspace.

  - `status: "active" or "archived" or "expired" or "inactive"`

    Status of the API key.

    - `"active"`

    - `"archived"`

    - `"expired"`

    - `"inactive"`

## Errors

Any method can also return the general [HTTP errors](https://platform.claude.com/docs/en/api/errors?sdk=http).

Each code below is the value of `error.details.error_code` in the response body.

- `org_api_key_limit_exceeded` (HTTP status 400)

  The organization has reached its limit of active API keys.

- `workspace_api_key_limit_exceeded` (HTTP status 400)

  The workspace has reached its limit of active API keys.

- `api_key_requester_unconfirmed` (HTTP status 403)

  The API could not confirm that this request came from your organization, so it refused a change to an API key. If you were updating an API key, the key did not change. If you were archiving a service account, it is archived, but some of its API keys are not. If you were removing a user, they are still a member, but they may be signed out and some of their API keys may be turned off. It is safe to send the same request again. If the error continues, contact Anthropic support and give them the `request_id` from this response.

- `sandbox_egress_restricted` (HTTP status 403)

  The request came from a Claude sandbox with restricted network access, which is not allowed to make this request. Send it from outside the sandbox, or from a sandbox with unrestricted network access.

## Example

```bash
curl https://api.anthropic.com/v1/organizations/api_keys/$API_KEY_ID/enable \
    -X POST \
    -H 'Content-Length: 0' \
    -H 'anthropic-version: 2026-10-21' \
    -H "Authorization: Bearer $ANTHROPIC_API_KEY"
```

### Response (200)

```json
{
  "id": "apikey_01BcDeFgHjKmNpQrStUvWxYz",
  "created_at": "2024-10-30T23:58:27.427722Z",
  "created_by": {
    "id": "user_01WxYzAbCdEfGhJkMnPqRsTu",
    "type": "user"
  },
  "expires_at": "2024-10-30T23:58:27.427722Z",
  "key_type": "user",
  "name": "Developer Key",
  "partial_key_hint": "sk-ant-api03-R2D...igAA",
  "principal": {
    "type": "user_actor",
    "user_id": "user_01WxYzAbCdEfGhJkMnPqRsTu"
  },
  "scope": {
    "type": "workspace",
    "workspace_id": "wrkspc_01AbCdEfGhJkLmNpQrStUvWx"
  },
  "status": "active",
  "type": "api_key"
}
```