---
title: Enrollments
url: https://platform.claude.com/docs/en/api/organization/academy/enrollments
---

# Enrollments

## List Academy Enrollments

**GET** `/v1/organizations/academy/enrollments`

List the Academy Enrollments of the organization's members. Each one shows a member's progress in one Claude Academy course.

The list includes only current members' enrollments that count toward the organization. An enrollment usually counts toward the organization that the member was signed in to when they enrolled. An enrollment can leave the list without notice, such as when a member leaves the organization or deletes their Claude Academy data.

**Accepted credentials:** an Admin API key with the `read:academy` scope.

This endpoint is available to Claude Enterprise organizations only. It is not available to Claude Platform (Claude Console) organizations, or to organizations with HIPAA readiness enabled.

### Query parameters

- `limit: optional number`

  Number of items to return per page.

  Defaults to `20`. Ranges from `1` to `1000`.

  default: 20, minimum: 1, maximum: 1000

- `order: optional "asc" or "desc"`

  Sort direction. Defaults to `desc`, newest first.

  default: desc

  - `"asc"`

  - `"desc"`

- `order_by: optional "created_at" or "updated_at"`

  Timestamp field to sort by. Defaults to `created_at`. Enrollments with the same timestamp are sorted by `id`.

  default: created_at

  - `"created_at"`

  - `"updated_at"`

- `page: optional string`

  Optionally set to the `next_page` token from the previous response.

  minLength: 1, maxLength: 1024

- `"updated_at[gt]": optional string`

  Filter by `updated_at`, as an RFC 3339 timestamp. Set `order_by=updated_at` too. You can combine [gte], [gt], [lte] and [lt]. [gte] and [gt] also return enrollments updated slightly before the timestamp.

  format: date-time

- `"updated_at[gte]": optional string`

  Filter by `updated_at`, as an RFC 3339 timestamp. Set `order_by=updated_at` too. You can combine [gte], [gt], [lte] and [lt]. [gte] and [gt] also return enrollments updated slightly before the timestamp.

  format: date-time

- `"updated_at[lt]": optional string`

  Filter by `updated_at`, as an RFC 3339 timestamp. Set `order_by=updated_at` too. You can combine [gte], [gt], [lte] and [lt]. [gte] and [gt] also return enrollments updated slightly before the timestamp.

  format: date-time

- `"updated_at[lte]": optional string`

  Filter by `updated_at`, as an RFC 3339 timestamp. Set `order_by=updated_at` too. You can combine [gte], [gt], [lte] and [lt]. [gte] and [gt] also return enrollments updated slightly before the timestamp.

  format: date-time

### Headers

- `"anthropic-version": optional string`

  The version of the Claude API you want to use.

  Read more about versioning and our version history [here](https://platform.claude.com/docs/en/api/versioning?sdk=http).

### Returns

- `data: array of AcademyEnrollment`

  - `type: "academy_enrollment"`

    default: academy_enrollment

  - `id: string`

    Tagged ID of the enrollment (`acen_` prefix).

  - `actor: AcademyEnrollmentActor`

    The member whose enrollment this is. Check `type` before reading the other fields, because other types can be added.

    - `AcademyEnrollmentUserActor object`

      The member whose enrollment this is.

      - `type: "user_actor"`

        default: user_actor

      - `email_address: string or null`

        The member's email address; null if they have no verified one.

      - `user_id: string`

        Tagged ID of the user (`user_` prefix).

  - `badge_issued_at: string or null`

    RFC 3339 timestamp of when the member's badge for the course was issued; null while the member has no badge.

    format: date-time

  - `course_id: string`

    ID of the course (`acco_` prefix).

  - `course_title: string or null`

    The course's current title, in English; null when the course is no longer offered to the organization.

  - `created_at: string`

    RFC 3339 timestamp of when the member first enrolled.

    format: date-time

  - `status: AcademyEnrollmentStatus`

    How far the member got. Treat a `type` that you do not recognize as not completed.

    - `AcademyEnrollmentEnrolledStatus object`

      The member has enrolled.

      - `type: "enrolled"`

        default: enrolled

    - `AcademyEnrollmentInProgressStatus object`

      The member has started a lesson.

      - `type: "in_progress"`

        default: in_progress

    - `AcademyEnrollmentCompletedStatus object`

      The member has completed the course.

      - `type: "completed"`

        default: completed

      - `completed_at: string or null`

        RFC 3339 timestamp of when the member completed the course; null when the date is not known.

        format: date-time

    - `AcademyEnrollmentWithdrawnStatus object`

      The member has withdrawn from the course.

      - `type: "withdrawn"`

        default: withdrawn

  - `updated_at: string`

    RFC 3339 timestamp of the latest of: when Claude Academy recorded the enrollment, the last change to `status` or `badge_issued_at`, and when the member moved the enrollment to this organization.

    format: date-time

- `next_page: string or null`

  Token to provide in as `page` in the subsequent request to retrieve the next page of data.

### Example

```bash
curl https://api.anthropic.com/v1/organizations/academy/enrollments \
    -H 'anthropic-version: 2026-10-21' \
    -H "Authorization: Bearer $ANTHROPIC_API_KEY"
```

#### Response (200)

```json
{
  "data": [
    {
      "id": "acen_01HXYZABCDEFGH",
      "actor": {
        "email_address": "user@example.com",
        "type": "user_actor",
        "user_id": "user_01WxYzAbCdEfGhJkMnPqRsTu"
      },
      "badge_issued_at": "2026-12-08T18:04:10Z",
      "course_id": "acco_tk9do23ky8ac",
      "course_title": "Claude Code 101",
      "created_at": "2026-12-03T16:20:00Z",
      "status": {
        "type": "enrolled"
      },
      "type": "academy_enrollment",
      "updated_at": "2026-12-08T18:04:10Z"
    }
  ],
  "next_page": "next_page"
}
```

## Domain types

### Academy Enrollment

- `AcademyEnrollment object`

  One member's record in one Claude Academy course.

  - `type: "academy_enrollment"`

    default: academy_enrollment

  - `id: string`

    Tagged ID of the enrollment (`acen_` prefix).

  - `actor: AcademyEnrollmentActor`

    The member whose enrollment this is. Check `type` before reading the other fields, because other types can be added.

    - `AcademyEnrollmentUserActor object`

      The member whose enrollment this is.

      - `type: "user_actor"`

        default: user_actor

      - `email_address: string or null`

        The member's email address; null if they have no verified one.

      - `user_id: string`

        Tagged ID of the user (`user_` prefix).

  - `badge_issued_at: string or null`

    RFC 3339 timestamp of when the member's badge for the course was issued; null while the member has no badge.

    format: date-time

  - `course_id: string`

    ID of the course (`acco_` prefix).

  - `course_title: string or null`

    The course's current title, in English; null when the course is no longer offered to the organization.

  - `created_at: string`

    RFC 3339 timestamp of when the member first enrolled.

    format: date-time

  - `status: AcademyEnrollmentStatus`

    How far the member got. Treat a `type` that you do not recognize as not completed.

    - `AcademyEnrollmentEnrolledStatus object`

      The member has enrolled.

      - `type: "enrolled"`

        default: enrolled

    - `AcademyEnrollmentInProgressStatus object`

      The member has started a lesson.

      - `type: "in_progress"`

        default: in_progress

    - `AcademyEnrollmentCompletedStatus object`

      The member has completed the course.

      - `type: "completed"`

        default: completed

      - `completed_at: string or null`

        RFC 3339 timestamp of when the member completed the course; null when the date is not known.

        format: date-time

    - `AcademyEnrollmentWithdrawnStatus object`

      The member has withdrawn from the course.

      - `type: "withdrawn"`

        default: withdrawn

  - `updated_at: string`

    RFC 3339 timestamp of the latest of: when Claude Academy recorded the enrollment, the last change to `status` or `badge_issued_at`, and when the member moved the enrollment to this organization.

    format: date-time

### Academy Enrollment Actor

- `AcademyEnrollmentActor = AcademyEnrollmentUserActor`

  - `AcademyEnrollmentUserActor object`

    The member whose enrollment this is.

    - `type: "user_actor"`

      default: user_actor

    - `email_address: string or null`

      The member's email address; null if they have no verified one.

    - `user_id: string`

      Tagged ID of the user (`user_` prefix).

### Academy Enrollment Completed Status

- `AcademyEnrollmentCompletedStatus object`

  The member has completed the course.

  - `type: "completed"`

    default: completed

  - `completed_at: string or null`

    RFC 3339 timestamp of when the member completed the course; null when the date is not known.

    format: date-time

### Academy Enrollment Enrolled Status

- `AcademyEnrollmentEnrolledStatus object`

  The member has enrolled.

  - `type: "enrolled"`

    default: enrolled

### Academy Enrollment In Progress Status

- `AcademyEnrollmentInProgressStatus object`

  The member has started a lesson.

  - `type: "in_progress"`

    default: in_progress

### Academy Enrollment Status

- `AcademyEnrollmentStatus = AcademyEnrollmentEnrolledStatus or AcademyEnrollmentInProgressStatus or AcademyEnrollmentCompletedStatus or AcademyEnrollmentWithdrawnStatus`

  - `AcademyEnrollmentEnrolledStatus object`

    The member has enrolled.

    - `type: "enrolled"`

      default: enrolled

  - `AcademyEnrollmentInProgressStatus object`

    The member has started a lesson.

    - `type: "in_progress"`

      default: in_progress

  - `AcademyEnrollmentCompletedStatus object`

    The member has completed the course.

    - `type: "completed"`

      default: completed

    - `completed_at: string or null`

      RFC 3339 timestamp of when the member completed the course; null when the date is not known.

      format: date-time

  - `AcademyEnrollmentWithdrawnStatus object`

    The member has withdrawn from the course.

    - `type: "withdrawn"`

      default: withdrawn

### Academy Enrollment User Actor

- `AcademyEnrollmentUserActor object`

  The member whose enrollment this is.

  - `type: "user_actor"`

    default: user_actor

  - `email_address: string or null`

    The member's email address; null if they have no verified one.

  - `user_id: string`

    Tagged ID of the user (`user_` prefix).

### Academy Enrollment Withdrawn Status

- `AcademyEnrollmentWithdrawnStatus object`

  The member has withdrawn from the course.

  - `type: "withdrawn"`

    default: withdrawn