---
title: External Keys
url: https://platform.claude.com/docs/en/api/organization/external_keys
---

# External Keys

## Create External Key

**POST** `/v1/organizations/external_keys`

Create an external key config owned by the caller's organization.

### Headers

- `"anthropic-version": optional string`

  The version of the Claude API you want to use.

  Read more about versioning and our version history [here](https://platform.claude.com/docs/en/api/versioning?sdk=http).

### Body parameters

- `provider_config: AWSExternalKeyConfig or GCPExternalKeyConfig or AzureExternalKeyConfigParam`

  KMS provider identity and auth coordinates.

  - `AWSExternalKeyConfig object`

    - `type: "aws"`

    - `kms_arn: string`

      Full ARN of the AWS KMS key. On Claude Platform on AWS, alias ARNs are rejected, and your organization's own key must be a single-Region key.

      maxLength: 2048

    - `region: optional string or null`

      AWS region. Derived from `kms_arn` if omitted.

    - `role_arn: optional string or null`

      **Deprecated**: Leave this field out.

      IAM role ARN. This field is ignored.

  - `GCPExternalKeyConfig object`

    - `type: "gcp"`

    - `key_name: string`

      Full resource name of the Cloud KMS key.

  - `AzureExternalKeyConfigParam object`

    Azure Key Vault provider configuration.

    - `type: "azure"`

    - `key_name: string`

      Name of the key within the vault.

    - `tenant_id: string`

      Azure AD tenant ID.

    - `vault_uri: string`

      Key Vault data-plane URI — `https://{vault-name}.vault.azure.net` or `https://{hsm-name}.managedhsm.azure.net`.

    - `client_id: optional string or null`

      Azure AD application (client) ID. Omit to use Anthropic's multitenant app. Provide only if using a single-tenant app registration in the customer's directory.

- `display_name: optional string or null`

  Human-friendly display name.

  minLength: 1, maxLength: 255

- `geo: optional "us"`

  Data residency geo. Only `us` is supported.

- `user_profile_id: optional string or null`

  ID of a user profile to bind the key to. A user profile represents one of your customers: bind a customer's key to that customer's user profile. A key bound to a user profile can only be attached to a Workspace that has the same user profile, and the binding cannot be changed later. Omit this field only for your organization's own key, never a customer's. A key created without a user profile ID can't be attached to a Workspace that has a user profile, and you can't add one to the key later.

### Returns

- `ExternalKey object`

  CMEK external key config belonging to the caller's organization.

  Configs are organization-scoped. Workspaces attach to a config; once any
  workspace references it, the provider fields become effectively immutable
  (existing encrypted data needs the config for decrypt).

  - `type: "external_key"`

    default: external_key

  - `id: string`

    Identifier of the external key config: a tagged ID prefixed `ekey_`, or, on Claude Platform on AWS, an AWS KMS key's ARN.

  - `attachment: ExternalKeyAttachedAttachment or ExternalKeyUnattachedAttachment`

    Whether any workspace uses this config to encrypt its data — counting live and archived workspaces (an archived workspace's data remains encrypted under the config), excluding deleted ones. Only an attached config is used by the encryption path; an `unattached` config is inert and can be deleted.

    - `ExternalKeyAttachedAttachment object`

      - `type: "attached"`

        default: attached

    - `ExternalKeyUnattachedAttachment object`

      - `type: "unattached"`

        default: unattached

  - `created_at: string`

    format: date-time

  - `display_name: string or null`

    Human-friendly display name. Null if none was set.

  - `geo: string`

    Data residency geo. Selects the region this key is used in.

  - `provider_config: AWSExternalKeyConfig or GCPExternalKeyConfig or AzureExternalKeyConfig`

    KMS provider identity and auth coordinates.

    - `AWSExternalKeyConfig object`

      - `type: "aws"`

      - `kms_arn: string`

        Full ARN of the AWS KMS key. On Claude Platform on AWS, alias ARNs are rejected, and your organization's own key must be a single-Region key.

        maxLength: 2048

      - `region: optional string or null`

        AWS region. Derived from `kms_arn` if omitted.

      - `role_arn: optional string or null`

        **Deprecated**: Leave this field out.

        IAM role ARN. This field is ignored.

    - `GCPExternalKeyConfig object`

      - `type: "gcp"`

      - `key_name: string`

        Full resource name of the Cloud KMS key.

    - `AzureExternalKeyConfig object`

      - `type: "azure"`

      - `key_name: string`

        Name of the key within the vault.

      - `tenant_id: string`

        Azure AD tenant ID.

      - `vault_uri: string`

        Key Vault data-plane URI — `https://{vault-name}.vault.azure.net` or `https://{hsm-name}.managedhsm.azure.net`.

      - `client_id: optional string or null`

        Azure AD application (client) ID. Omit to use Anthropic's multitenant app. Provide only if using a single-tenant app registration in the customer's directory.

  - `updated_at: string`

    format: date-time

  - `user_profile_id: string or null`

    ID of the user profile the key is bound to, or null if the key is not bound to one. A key bound to a user profile can only be attached to a Workspace that has the same user profile. A key that isn't bound can only be attached to a Workspace that has no user profile.

### Errors

Any method can also return the general [HTTP errors](https://platform.claude.com/docs/en/api/errors?sdk=http).

Each code below is the value of `error.details.error_code` in the response body.

- `user_profile_not_found` (HTTP status 400)

  The request depends on a user profile that does not exist in the organization or is no longer active. The request either names this user profile by ID, or names a resource, such as an External Key, that is bound to it.

- `sandbox_egress_restricted` (HTTP status 403)

  The request came from a Claude sandbox with restricted network access, which is not allowed to make this request. Send it from outside the sandbox, or from a sandbox with unrestricted network access.

### Example

```bash
curl https://api.anthropic.com/v1/organizations/external_keys \
    -H 'Content-Type: application/json' \
    -H 'anthropic-version: 2026-10-21' \
    -H "Authorization: Bearer $ANTHROPIC_API_KEY" \
    -d '{
          "provider_config": {
            "kms_arn": "arn:aws:kms:us-east-1:111122223333:key/abcd1234-5678-90ab-cdef-000011112222",
            "type": "aws"
          },
          "user_profile_id": "uprof_01SDCCSbTxrXDpWc1phhtcfK"
        }'
```

#### Response (200)

```json
{
  "id": "ekey_01SDCCSbTxrXDpWc1phhtcfK",
  "attachment": {
    "type": "attached"
  },
  "created_at": "2024-10-30T23:58:27.427722Z",
  "display_name": "prod-us-key",
  "geo": "us",
  "provider_config": {
    "kms_arn": "arn:aws:kms:us-east-1:111122223333:key/abcd1234-5678-90ab-cdef-000011112222",
    "type": "aws",
    "region": "us-east-1",
    "role_arn": "arn:aws:iam::111122223333:role/anthropic-cmek"
  },
  "type": "external_key",
  "updated_at": "2024-10-30T23:58:27.427722Z",
  "user_profile_id": "uprof_01SDCCSbTxrXDpWc1phhtcfK"
}
```

### Example (Claude Platform on AWS)

```bash
curl https://aws-external-anthropic.$AWS_REGION.api.aws/v1/organizations/external_keys \
    -H 'Content-Type: application/json' \
    -H 'anthropic-version: 2026-10-21' \
    --aws-sigv4 "aws:amz:$AWS_REGION:aws-external-anthropic" \
    --user "$AWS_ACCESS_KEY_ID:$AWS_SECRET_ACCESS_KEY" \
    -H "x-amz-security-token: $AWS_SESSION_TOKEN" \
    -H "anthropic-workspace-id: $ANTHROPIC_AWS_WORKSPACE_ID" \
    -d '{
          "provider_config": {
            "kms_arn": "arn:aws:kms:us-east-1:111122223333:key/abcd1234-5678-90ab-cdef-000011112222",
            "type": "aws"
          },
          "user_profile_id": "uprof_01SDCCSbTxrXDpWc1phhtcfK"
        }'
```

### Example (Google Cloud, Anthropic managed)

```bash
curl https://claude.googleapis.com/v1/projects/$ANTHROPIC_GOOGLE_CLOUD_PROJECT/locations/global/claudeOrganization/invoke/v1/organizations/external_keys \
    -H 'Content-Type: application/json' \
    -H 'anthropic-version: 2026-10-21' \
    -H "Authorization: Bearer $(gcloud auth application-default print-access-token)" \
    -d '{
          "provider_config": {
            "kms_arn": "arn:aws:kms:us-east-1:111122223333:key/abcd1234-5678-90ab-cdef-000011112222",
            "type": "aws"
          },
          "user_profile_id": "uprof_01SDCCSbTxrXDpWc1phhtcfK"
        }'
```

## List External Keys

**GET** `/v1/organizations/external_keys`

List external key configs in the caller's organization.

Results are ordered by creation time (newest first). Use the
`next_page` cursor from the response to fetch subsequent pages.

### Query parameters

- `limit: optional number`

  Number of results per page.

  default: 20, minimum: 1, maximum: 100

- `page: optional string`

  Opaque cursor from a previous response's `next_page`.

### Headers

- `"anthropic-version": optional string`

  The version of the Claude API you want to use.

  Read more about versioning and our version history [here](https://platform.claude.com/docs/en/api/versioning?sdk=http).

### Returns

- `data: array of ExternalKey`

  - `type: "external_key"`

    default: external_key

  - `id: string`

    Identifier of the external key config: a tagged ID prefixed `ekey_`, or, on Claude Platform on AWS, an AWS KMS key's ARN.

  - `attachment: ExternalKeyAttachedAttachment or ExternalKeyUnattachedAttachment`

    Whether any workspace uses this config to encrypt its data — counting live and archived workspaces (an archived workspace's data remains encrypted under the config), excluding deleted ones. Only an attached config is used by the encryption path; an `unattached` config is inert and can be deleted.

    - `ExternalKeyAttachedAttachment object`

      - `type: "attached"`

        default: attached

    - `ExternalKeyUnattachedAttachment object`

      - `type: "unattached"`

        default: unattached

  - `created_at: string`

    format: date-time

  - `display_name: string or null`

    Human-friendly display name. Null if none was set.

  - `geo: string`

    Data residency geo. Selects the region this key is used in.

  - `provider_config: AWSExternalKeyConfig or GCPExternalKeyConfig or AzureExternalKeyConfig`

    KMS provider identity and auth coordinates.

    - `AWSExternalKeyConfig object`

      - `type: "aws"`

      - `kms_arn: string`

        Full ARN of the AWS KMS key. On Claude Platform on AWS, alias ARNs are rejected, and your organization's own key must be a single-Region key.

        maxLength: 2048

      - `region: optional string or null`

        AWS region. Derived from `kms_arn` if omitted.

      - `role_arn: optional string or null`

        **Deprecated**: Leave this field out.

        IAM role ARN. This field is ignored.

    - `GCPExternalKeyConfig object`

      - `type: "gcp"`

      - `key_name: string`

        Full resource name of the Cloud KMS key.

    - `AzureExternalKeyConfig object`

      - `type: "azure"`

      - `key_name: string`

        Name of the key within the vault.

      - `tenant_id: string`

        Azure AD tenant ID.

      - `vault_uri: string`

        Key Vault data-plane URI — `https://{vault-name}.vault.azure.net` or `https://{hsm-name}.managedhsm.azure.net`.

      - `client_id: optional string or null`

        Azure AD application (client) ID. Omit to use Anthropic's multitenant app. Provide only if using a single-tenant app registration in the customer's directory.

  - `updated_at: string`

    format: date-time

  - `user_profile_id: string or null`

    ID of the user profile the key is bound to, or null if the key is not bound to one. A key bound to a user profile can only be attached to a Workspace that has the same user profile. A key that isn't bound can only be attached to a Workspace that has no user profile.

- `next_page: string or null`

  Opaque cursor for the next page, or null if no more results. Pass as `?page=` to fetch the next page.

### Example

```bash
curl https://api.anthropic.com/v1/organizations/external_keys \
    -H 'anthropic-version: 2026-10-21' \
    -H "Authorization: Bearer $ANTHROPIC_API_KEY"
```

#### Response (200)

```json
{
  "data": [
    {
      "id": "ekey_01SDCCSbTxrXDpWc1phhtcfK",
      "attachment": {
        "type": "attached"
      },
      "created_at": "2024-10-30T23:58:27.427722Z",
      "display_name": "prod-us-key",
      "geo": "us",
      "provider_config": {
        "kms_arn": "arn:aws:kms:us-east-1:111122223333:key/abcd1234-5678-90ab-cdef-000011112222",
        "type": "aws",
        "region": "us-east-1",
        "role_arn": "arn:aws:iam::111122223333:role/anthropic-cmek"
      },
      "type": "external_key",
      "updated_at": "2024-10-30T23:58:27.427722Z",
      "user_profile_id": "uprof_01SDCCSbTxrXDpWc1phhtcfK"
    }
  ],
  "next_page": "next_page"
}
```

### Example (Claude Platform on AWS)

```bash
curl https://aws-external-anthropic.$AWS_REGION.api.aws/v1/organizations/external_keys \
    -H 'anthropic-version: 2026-10-21' \
    --aws-sigv4 "aws:amz:$AWS_REGION:aws-external-anthropic" \
    --user "$AWS_ACCESS_KEY_ID:$AWS_SECRET_ACCESS_KEY" \
    -H "x-amz-security-token: $AWS_SESSION_TOKEN" \
    -H "anthropic-workspace-id: $ANTHROPIC_AWS_WORKSPACE_ID"
```

### Example (Google Cloud, Anthropic managed)

```bash
curl https://claude.googleapis.com/v1/projects/$ANTHROPIC_GOOGLE_CLOUD_PROJECT/locations/global/claudeOrganization/invoke/v1/organizations/external_keys \
    -H 'anthropic-version: 2026-10-21' \
    -H "Authorization: Bearer $(gcloud auth application-default print-access-token)"
```

## Get External Key

**GET** `/v1/organizations/external_keys/{external_key_id}`

Retrieve a single external key config in the caller's organization by ID.

### Path parameters

- `external_key_id: string`

  ID of the External Key.

  maxLength: 2048

### Headers

- `"anthropic-version": optional string`

  The version of the Claude API you want to use.

  Read more about versioning and our version history [here](https://platform.claude.com/docs/en/api/versioning?sdk=http).

### Returns

- `ExternalKey object`

  CMEK external key config belonging to the caller's organization.

  Configs are organization-scoped. Workspaces attach to a config; once any
  workspace references it, the provider fields become effectively immutable
  (existing encrypted data needs the config for decrypt).

  - `type: "external_key"`

    default: external_key

  - `id: string`

    Identifier of the external key config: a tagged ID prefixed `ekey_`, or, on Claude Platform on AWS, an AWS KMS key's ARN.

  - `attachment: ExternalKeyAttachedAttachment or ExternalKeyUnattachedAttachment`

    Whether any workspace uses this config to encrypt its data — counting live and archived workspaces (an archived workspace's data remains encrypted under the config), excluding deleted ones. Only an attached config is used by the encryption path; an `unattached` config is inert and can be deleted.

    - `ExternalKeyAttachedAttachment object`

      - `type: "attached"`

        default: attached

    - `ExternalKeyUnattachedAttachment object`

      - `type: "unattached"`

        default: unattached

  - `created_at: string`

    format: date-time

  - `display_name: string or null`

    Human-friendly display name. Null if none was set.

  - `geo: string`

    Data residency geo. Selects the region this key is used in.

  - `provider_config: AWSExternalKeyConfig or GCPExternalKeyConfig or AzureExternalKeyConfig`

    KMS provider identity and auth coordinates.

    - `AWSExternalKeyConfig object`

      - `type: "aws"`

      - `kms_arn: string`

        Full ARN of the AWS KMS key. On Claude Platform on AWS, alias ARNs are rejected, and your organization's own key must be a single-Region key.

        maxLength: 2048

      - `region: optional string or null`

        AWS region. Derived from `kms_arn` if omitted.

      - `role_arn: optional string or null`

        **Deprecated**: Leave this field out.

        IAM role ARN. This field is ignored.

    - `GCPExternalKeyConfig object`

      - `type: "gcp"`

      - `key_name: string`

        Full resource name of the Cloud KMS key.

    - `AzureExternalKeyConfig object`

      - `type: "azure"`

      - `key_name: string`

        Name of the key within the vault.

      - `tenant_id: string`

        Azure AD tenant ID.

      - `vault_uri: string`

        Key Vault data-plane URI — `https://{vault-name}.vault.azure.net` or `https://{hsm-name}.managedhsm.azure.net`.

      - `client_id: optional string or null`

        Azure AD application (client) ID. Omit to use Anthropic's multitenant app. Provide only if using a single-tenant app registration in the customer's directory.

  - `updated_at: string`

    format: date-time

  - `user_profile_id: string or null`

    ID of the user profile the key is bound to, or null if the key is not bound to one. A key bound to a user profile can only be attached to a Workspace that has the same user profile. A key that isn't bound can only be attached to a Workspace that has no user profile.

### Example

```bash
curl https://api.anthropic.com/v1/organizations/external_keys/$EXTERNAL_KEY_ID \
    -H 'anthropic-version: 2026-10-21' \
    -H "Authorization: Bearer $ANTHROPIC_API_KEY"
```

#### Response (200)

```json
{
  "id": "ekey_01SDCCSbTxrXDpWc1phhtcfK",
  "attachment": {
    "type": "attached"
  },
  "created_at": "2024-10-30T23:58:27.427722Z",
  "display_name": "prod-us-key",
  "geo": "us",
  "provider_config": {
    "kms_arn": "arn:aws:kms:us-east-1:111122223333:key/abcd1234-5678-90ab-cdef-000011112222",
    "type": "aws",
    "region": "us-east-1",
    "role_arn": "arn:aws:iam::111122223333:role/anthropic-cmek"
  },
  "type": "external_key",
  "updated_at": "2024-10-30T23:58:27.427722Z",
  "user_profile_id": "uprof_01SDCCSbTxrXDpWc1phhtcfK"
}
```

### Example (Claude Platform on AWS)

```bash
curl https://aws-external-anthropic.$AWS_REGION.api.aws/v1/organizations/external_keys/$EXTERNAL_KEY_ID \
    -H 'anthropic-version: 2026-10-21' \
    --aws-sigv4 "aws:amz:$AWS_REGION:aws-external-anthropic" \
    --user "$AWS_ACCESS_KEY_ID:$AWS_SECRET_ACCESS_KEY" \
    -H "x-amz-security-token: $AWS_SESSION_TOKEN" \
    -H "anthropic-workspace-id: $ANTHROPIC_AWS_WORKSPACE_ID"
```

### Example (Google Cloud, Anthropic managed)

```bash
curl https://claude.googleapis.com/v1/projects/$ANTHROPIC_GOOGLE_CLOUD_PROJECT/locations/global/claudeOrganization/invoke/v1/organizations/external_keys/$EXTERNAL_KEY_ID \
    -H 'anthropic-version: 2026-10-21' \
    -H "Authorization: Bearer $(gcloud auth application-default print-access-token)"
```

## Update External Key

**POST** `/v1/organizations/external_keys/{external_key_id}`

Partially update an external key config. Omitted fields are left unchanged.

`display_name` is always editable. `geo` and `provider_config` cannot
be changed once any workspace references this config, and a Google Cloud
key's provider and `key_name` cannot be changed at all.

### Path parameters

- `external_key_id: string`

  ID of the External Key.

  maxLength: 2048

### Headers

- `"anthropic-version": optional string`

  The version of the Claude API you want to use.

  Read more about versioning and our version history [here](https://platform.claude.com/docs/en/api/versioning?sdk=http).

### Body parameters

- `display_name: optional string or null`

  Human-friendly display name.

  minLength: 1, maxLength: 255

- `geo: optional "us" or null`

  Data residency geo. Only `us` is supported.

- `provider_config: optional AWSExternalKeyConfig or GCPExternalKeyConfig or AzureExternalKeyConfigParam or null`

  KMS provider identity and auth coordinates.

  - `AWSExternalKeyConfig object`

    - `type: "aws"`

    - `kms_arn: string`

      Full ARN of the AWS KMS key. On Claude Platform on AWS, alias ARNs are rejected, and your organization's own key must be a single-Region key.

      maxLength: 2048

    - `region: optional string or null`

      AWS region. Derived from `kms_arn` if omitted.

    - `role_arn: optional string or null`

      **Deprecated**: Leave this field out.

      IAM role ARN. This field is ignored.

  - `GCPExternalKeyConfig object`

    - `type: "gcp"`

    - `key_name: string`

      Full resource name of the Cloud KMS key.

  - `AzureExternalKeyConfigParam object`

    Azure Key Vault provider configuration.

    - `type: "azure"`

    - `key_name: string`

      Name of the key within the vault.

    - `tenant_id: string`

      Azure AD tenant ID.

    - `vault_uri: string`

      Key Vault data-plane URI — `https://{vault-name}.vault.azure.net` or `https://{hsm-name}.managedhsm.azure.net`.

    - `client_id: optional string or null`

      Azure AD application (client) ID. Omit to use Anthropic's multitenant app. Provide only if using a single-tenant app registration in the customer's directory.

### Returns

- `ExternalKey object`

  CMEK external key config belonging to the caller's organization.

  Configs are organization-scoped. Workspaces attach to a config; once any
  workspace references it, the provider fields become effectively immutable
  (existing encrypted data needs the config for decrypt).

  - `type: "external_key"`

    default: external_key

  - `id: string`

    Identifier of the external key config: a tagged ID prefixed `ekey_`, or, on Claude Platform on AWS, an AWS KMS key's ARN.

  - `attachment: ExternalKeyAttachedAttachment or ExternalKeyUnattachedAttachment`

    Whether any workspace uses this config to encrypt its data — counting live and archived workspaces (an archived workspace's data remains encrypted under the config), excluding deleted ones. Only an attached config is used by the encryption path; an `unattached` config is inert and can be deleted.

    - `ExternalKeyAttachedAttachment object`

      - `type: "attached"`

        default: attached

    - `ExternalKeyUnattachedAttachment object`

      - `type: "unattached"`

        default: unattached

  - `created_at: string`

    format: date-time

  - `display_name: string or null`

    Human-friendly display name. Null if none was set.

  - `geo: string`

    Data residency geo. Selects the region this key is used in.

  - `provider_config: AWSExternalKeyConfig or GCPExternalKeyConfig or AzureExternalKeyConfig`

    KMS provider identity and auth coordinates.

    - `AWSExternalKeyConfig object`

      - `type: "aws"`

      - `kms_arn: string`

        Full ARN of the AWS KMS key. On Claude Platform on AWS, alias ARNs are rejected, and your organization's own key must be a single-Region key.

        maxLength: 2048

      - `region: optional string or null`

        AWS region. Derived from `kms_arn` if omitted.

      - `role_arn: optional string or null`

        **Deprecated**: Leave this field out.

        IAM role ARN. This field is ignored.

    - `GCPExternalKeyConfig object`

      - `type: "gcp"`

      - `key_name: string`

        Full resource name of the Cloud KMS key.

    - `AzureExternalKeyConfig object`

      - `type: "azure"`

      - `key_name: string`

        Name of the key within the vault.

      - `tenant_id: string`

        Azure AD tenant ID.

      - `vault_uri: string`

        Key Vault data-plane URI — `https://{vault-name}.vault.azure.net` or `https://{hsm-name}.managedhsm.azure.net`.

      - `client_id: optional string or null`

        Azure AD application (client) ID. Omit to use Anthropic's multitenant app. Provide only if using a single-tenant app registration in the customer's directory.

  - `updated_at: string`

    format: date-time

  - `user_profile_id: string or null`

    ID of the user profile the key is bound to, or null if the key is not bound to one. A key bound to a user profile can only be attached to a Workspace that has the same user profile. A key that isn't bound can only be attached to a Workspace that has no user profile.

### Errors

Any method can also return the general [HTTP errors](https://platform.claude.com/docs/en/api/errors?sdk=http).

Each code below is the value of `error.details.error_code` in the response body.

- `external_key_in_workspace_policy` (HTTP status 400)

  The External Key can't be deleted or reconfigured while the organization's Workspace Policy lists it as an allowed key.

- `sandbox_egress_restricted` (HTTP status 403)

  The request came from a Claude sandbox with restricted network access, which is not allowed to make this request. Send it from outside the sandbox, or from a sandbox with unrestricted network access.

### Example

```bash
curl https://api.anthropic.com/v1/organizations/external_keys/$EXTERNAL_KEY_ID \
    -H 'Content-Type: application/json' \
    -H 'anthropic-version: 2026-10-21' \
    -H "Authorization: Bearer $ANTHROPIC_API_KEY" \
    -d '{}'
```

#### Response (200)

```json
{
  "id": "ekey_01SDCCSbTxrXDpWc1phhtcfK",
  "attachment": {
    "type": "attached"
  },
  "created_at": "2024-10-30T23:58:27.427722Z",
  "display_name": "prod-us-key",
  "geo": "us",
  "provider_config": {
    "kms_arn": "arn:aws:kms:us-east-1:111122223333:key/abcd1234-5678-90ab-cdef-000011112222",
    "type": "aws",
    "region": "us-east-1",
    "role_arn": "arn:aws:iam::111122223333:role/anthropic-cmek"
  },
  "type": "external_key",
  "updated_at": "2024-10-30T23:58:27.427722Z",
  "user_profile_id": "uprof_01SDCCSbTxrXDpWc1phhtcfK"
}
```

### Example (Claude Platform on AWS)

```bash
curl https://aws-external-anthropic.$AWS_REGION.api.aws/v1/organizations/external_keys/$EXTERNAL_KEY_ID \
    -H 'Content-Type: application/json' \
    -H 'anthropic-version: 2026-10-21' \
    --aws-sigv4 "aws:amz:$AWS_REGION:aws-external-anthropic" \
    --user "$AWS_ACCESS_KEY_ID:$AWS_SECRET_ACCESS_KEY" \
    -H "x-amz-security-token: $AWS_SESSION_TOKEN" \
    -H "anthropic-workspace-id: $ANTHROPIC_AWS_WORKSPACE_ID" \
    -d '{}'
```

### Example (Google Cloud, Anthropic managed)

```bash
curl https://claude.googleapis.com/v1/projects/$ANTHROPIC_GOOGLE_CLOUD_PROJECT/locations/global/claudeOrganization/invoke/v1/organizations/external_keys/$EXTERNAL_KEY_ID \
    -H 'Content-Type: application/json' \
    -H 'anthropic-version: 2026-10-21' \
    -H "Authorization: Bearer $(gcloud auth application-default print-access-token)" \
    -d '{}'
```

## Delete External Key

**DELETE** `/v1/organizations/external_keys/{external_key_id}`

Delete an external key config.

The request is rejected if any workspace still references this config.

### Path parameters

- `external_key_id: string`

  ID of the External Key.

  maxLength: 2048

### Headers

- `"anthropic-version": optional string`

  The version of the Claude API you want to use.

  Read more about versioning and our version history [here](https://platform.claude.com/docs/en/api/versioning?sdk=http).

### Returns

- `type: "external_key_deleted"`

  default: external_key_deleted

- `external_key_id: string`

  ID of the deleted External Key.

- `id: string`

  **Deprecated**: Use `external_key_id` instead; `id` always has the same value.

  ID of the deleted External Key.

### Errors

Any method can also return the general [HTTP errors](https://platform.claude.com/docs/en/api/errors?sdk=http).

Each code below is the value of `error.details.error_code` in the response body.

- `external_key_in_workspace_policy` (HTTP status 400)

  The External Key can't be deleted or reconfigured while the organization's Workspace Policy lists it as an allowed key.

- `sandbox_egress_restricted` (HTTP status 403)

  The request came from a Claude sandbox with restricted network access, which is not allowed to make this request. Send it from outside the sandbox, or from a sandbox with unrestricted network access.

### Example

```bash
curl https://api.anthropic.com/v1/organizations/external_keys/$EXTERNAL_KEY_ID \
    -X DELETE \
    -H 'anthropic-version: 2026-10-21' \
    -H "Authorization: Bearer $ANTHROPIC_API_KEY"
```

#### Response (200)

```json
{
  "id": "ekey_01AbCdEfGhIjKlMnOpQrStUv",
  "external_key_id": "ekey_01AbCdEfGhIjKlMnOpQrStUv",
  "type": "external_key_deleted"
}
```

### Example (Claude Platform on AWS)

```bash
curl https://aws-external-anthropic.$AWS_REGION.api.aws/v1/organizations/external_keys/$EXTERNAL_KEY_ID \
    -X DELETE \
    -H 'anthropic-version: 2026-10-21' \
    --aws-sigv4 "aws:amz:$AWS_REGION:aws-external-anthropic" \
    --user "$AWS_ACCESS_KEY_ID:$AWS_SECRET_ACCESS_KEY" \
    -H "x-amz-security-token: $AWS_SESSION_TOKEN" \
    -H "anthropic-workspace-id: $ANTHROPIC_AWS_WORKSPACE_ID"
```

### Example (Google Cloud, Anthropic managed)

```bash
curl https://claude.googleapis.com/v1/projects/$ANTHROPIC_GOOGLE_CLOUD_PROJECT/locations/global/claudeOrganization/invoke/v1/organizations/external_keys/$EXTERNAL_KEY_ID \
    -X DELETE \
    -H 'anthropic-version: 2026-10-21' \
    -H "Authorization: Bearer $(gcloud auth application-default print-access-token)"
```

## Validate External Key

**POST** `/v1/organizations/external_keys/{external_key_id}/validate`

Validate an external key config against the customer's KMS.

Anthropic performs an encrypt/decrypt roundtrip against the configured
KMS key and waits up to 30 seconds for the result. The response status is
`success` if the roundtrip succeeded, or `failure` with an error
message if it failed or timed out.

### Path parameters

- `external_key_id: string`

  ID of the External Key.

  maxLength: 2048

### Headers

- `"anthropic-version": optional string`

  The version of the Claude API you want to use.

  Read more about versioning and our version history [here](https://platform.claude.com/docs/en/api/versioning?sdk=http).

### Returns

- `type: "external_key_validation"`

  default: external_key_validation

- `error: string or null`

  Error message when status is `failure`. Null otherwise.

- `status: "failure" or "success"`

  `success` — encrypt/decrypt roundtrip succeeded. `failure` — the roundtrip failed or timed out; see `error`.

  - `"failure"`

  - `"success"`

### Errors

Any method can also return the general [HTTP errors](https://platform.claude.com/docs/en/api/errors?sdk=http).

Each code below is the value of `error.details.error_code` in the response body.

- `sandbox_egress_restricted` (HTTP status 403)

  The request came from a Claude sandbox with restricted network access, which is not allowed to make this request. Send it from outside the sandbox, or from a sandbox with unrestricted network access.

### Example

```bash
curl https://api.anthropic.com/v1/organizations/external_keys/$EXTERNAL_KEY_ID/validate \
    -X POST \
    -H 'Content-Length: 0' \
    -H 'anthropic-version: 2026-10-21' \
    -H "Authorization: Bearer $ANTHROPIC_API_KEY"
```

#### Response (200)

```json
{
  "error": "error",
  "status": "failure",
  "type": "external_key_validation"
}
```

### Example (Google Cloud, Anthropic managed)

```bash
curl https://claude.googleapis.com/v1/projects/$ANTHROPIC_GOOGLE_CLOUD_PROJECT/locations/global/claudeOrganization/invoke/v1/organizations/external_keys/$EXTERNAL_KEY_ID/validate \
    -X POST \
    -H 'Content-Length: 0' \
    -H 'anthropic-version: 2026-10-21' \
    -H "Authorization: Bearer $(gcloud auth application-default print-access-token)"
```

## Domain types

### AWS External Key Config

- `AWSExternalKeyConfig object`

  - `type: "aws"`

  - `kms_arn: string`

    Full ARN of the AWS KMS key. On Claude Platform on AWS, alias ARNs are rejected, and your organization's own key must be a single-Region key.

    maxLength: 2048

  - `region: optional string or null`

    AWS region. Derived from `kms_arn` if omitted.

  - `role_arn: optional string or null`

    **Deprecated**: Leave this field out.

    IAM role ARN. This field is ignored.

### Azure External Key Config

- `AzureExternalKeyConfig object`

  - `type: "azure"`

  - `key_name: string`

    Name of the key within the vault.

  - `tenant_id: string`

    Azure AD tenant ID.

  - `vault_uri: string`

    Key Vault data-plane URI — `https://{vault-name}.vault.azure.net` or `https://{hsm-name}.managedhsm.azure.net`.

  - `client_id: optional string or null`

    Azure AD application (client) ID. Omit to use Anthropic's multitenant app. Provide only if using a single-tenant app registration in the customer's directory.

### Azure External Key Config Param

- `AzureExternalKeyConfigParam object`

  Azure Key Vault provider configuration.

  - `type: "azure"`

  - `key_name: string`

    Name of the key within the vault.

  - `tenant_id: string`

    Azure AD tenant ID.

  - `vault_uri: string`

    Key Vault data-plane URI — `https://{vault-name}.vault.azure.net` or `https://{hsm-name}.managedhsm.azure.net`.

  - `client_id: optional string or null`

    Azure AD application (client) ID. Omit to use Anthropic's multitenant app. Provide only if using a single-tenant app registration in the customer's directory.

### External Key

- `ExternalKey object`

  CMEK external key config belonging to the caller's organization.

  Configs are organization-scoped. Workspaces attach to a config; once any
  workspace references it, the provider fields become effectively immutable
  (existing encrypted data needs the config for decrypt).

  - `type: "external_key"`

    default: external_key

  - `id: string`

    Identifier of the external key config: a tagged ID prefixed `ekey_`, or, on Claude Platform on AWS, an AWS KMS key's ARN.

  - `attachment: ExternalKeyAttachedAttachment or ExternalKeyUnattachedAttachment`

    Whether any workspace uses this config to encrypt its data — counting live and archived workspaces (an archived workspace's data remains encrypted under the config), excluding deleted ones. Only an attached config is used by the encryption path; an `unattached` config is inert and can be deleted.

    - `ExternalKeyAttachedAttachment object`

      - `type: "attached"`

        default: attached

    - `ExternalKeyUnattachedAttachment object`

      - `type: "unattached"`

        default: unattached

  - `created_at: string`

    format: date-time

  - `display_name: string or null`

    Human-friendly display name. Null if none was set.

  - `geo: string`

    Data residency geo. Selects the region this key is used in.

  - `provider_config: AWSExternalKeyConfig or GCPExternalKeyConfig or AzureExternalKeyConfig`

    KMS provider identity and auth coordinates.

    - `AWSExternalKeyConfig object`

      - `type: "aws"`

      - `kms_arn: string`

        Full ARN of the AWS KMS key. On Claude Platform on AWS, alias ARNs are rejected, and your organization's own key must be a single-Region key.

        maxLength: 2048

      - `region: optional string or null`

        AWS region. Derived from `kms_arn` if omitted.

      - `role_arn: optional string or null`

        **Deprecated**: Leave this field out.

        IAM role ARN. This field is ignored.

    - `GCPExternalKeyConfig object`

      - `type: "gcp"`

      - `key_name: string`

        Full resource name of the Cloud KMS key.

    - `AzureExternalKeyConfig object`

      - `type: "azure"`

      - `key_name: string`

        Name of the key within the vault.

      - `tenant_id: string`

        Azure AD tenant ID.

      - `vault_uri: string`

        Key Vault data-plane URI — `https://{vault-name}.vault.azure.net` or `https://{hsm-name}.managedhsm.azure.net`.

      - `client_id: optional string or null`

        Azure AD application (client) ID. Omit to use Anthropic's multitenant app. Provide only if using a single-tenant app registration in the customer's directory.

  - `updated_at: string`

    format: date-time

  - `user_profile_id: string or null`

    ID of the user profile the key is bound to, or null if the key is not bound to one. A key bound to a user profile can only be attached to a Workspace that has the same user profile. A key that isn't bound can only be attached to a Workspace that has no user profile.

### External Key Attached Attachment

- `ExternalKeyAttachedAttachment object`

  - `type: "attached"`

    default: attached

### External Key Changed Error Details

- `ExternalKeyChangedErrorDetails object`

  - `error_code: "external_key_changed"`

### External Key In Workspace Policy Error Details

- `ExternalKeyInWorkspacePolicyErrorDetails object`

  - `error_code: "external_key_in_workspace_policy"`

### External Key Unattached Attachment

- `ExternalKeyUnattachedAttachment object`

  - `type: "unattached"`

    default: unattached

### External Key Validation Failed Error Details

- `ExternalKeyValidationFailedErrorDetails object`

  - `error_code: "external_key_validation_failed"`

### External Key Validation Timed Out Error Details

- `ExternalKeyValidationTimedOutErrorDetails object`

  - `error_code: "external_key_validation_timed_out"`

### GCP External Key Config

- `GCPExternalKeyConfig object`

  - `type: "gcp"`

  - `key_name: string`

    Full resource name of the Cloud KMS key.

### External Key Delete Response

- `ExternalKeyDeleteResponse object`

  - `type: "external_key_deleted"`

    default: external_key_deleted

  - `external_key_id: string`

    ID of the deleted External Key.

  - `id: string`

    **Deprecated**: Use `external_key_id` instead; `id` always has the same value.

    ID of the deleted External Key.

### External Key Validate Response

- `ExternalKeyValidateResponse object`

  Result of a validation roundtrip against the customer's KMS.

  HTTP 200 for both outcomes — the operation completed; `status` says
  whether the key works.

  - `type: "external_key_validation"`

    default: external_key_validation

  - `error: string or null`

    Error message when status is `failure`. Null otherwise.

  - `status: "failure" or "success"`

    `success` — encrypt/decrypt roundtrip succeeded. `failure` — the roundtrip failed or timed out; see `error`.

    - `"failure"`

    - `"success"`

## Errors

### external_key_in_workspace_policy

HTTP status 400

- `error_code: "external_key_in_workspace_policy"`

  The External Key can't be deleted or reconfigured while the organization's Workspace Policy lists it as an allowed key.

  - `details: ExternalKeyInWorkspacePolicyErrorDetails`

    - `error_code: "external_key_in_workspace_policy"`

### external_key_validation_failed

HTTP status 400

- `error_code: "external_key_validation_failed"`

  The External Key failed Anthropic's validation, so the request was refused. The message gives the reason, if there is one.

  - `details: ExternalKeyValidationFailedErrorDetails`

    - `error_code: "external_key_validation_failed"`

### external_key_validation_timed_out

HTTP status 400

- `error_code: "external_key_validation_timed_out"`

  Anthropic's validation of the External Key did not finish in time, so the request was refused. Wait a moment, then send the request again.

  - `details: ExternalKeyValidationTimedOutErrorDetails`

    - `error_code: "external_key_validation_timed_out"`

### external_key_changed

HTTP status 409

- `error_code: "external_key_changed"`

  The external key changed while the request was validating it. Send the request again.

  - `details: ExternalKeyChangedErrorDetails`

    - `error_code: "external_key_changed"`