---
title: Federation
url: https://platform.claude.com/docs/en/api/organization/federation
---

# Federation

## Federation › Issuers

### Create Federation Issuer

**POST** `/v1/organizations/federation_issuers`

**Requires an OAuth access token with the `org:admin` scope**, from `ant auth login --scope org:admin` or a workload identity federation rule; Admin API keys are not accepted. See [Manage WIF with the Admin API](https://platform.claude.com/docs/en/manage-claude/wif-admin-api?sdk=http).

Register an OIDC issuer that Anthropic will trust for workload identity
federation in your organization.

The `jwks` field controls how the issuer's signing keys are obtained and
takes one of three shapes selected by `type`: `discovery` (resolve keys
through OIDC discovery), `explicit_url` (fetch keys from a fixed JWKS
URL), or `inline` (provide a static key set). When `jwks.type` is
`discovery` and no `discovery_base` is set, the issuer URL must be
publicly reachable over HTTPS so Anthropic can fetch the discovery
document; for `explicit_url` and `inline` modes the issuer URL is only
matched as the JWT's `iss` claim and is not fetched.

#### Headers

- `"anthropic-version": optional string`

  The version of the Claude API you want to use.

  Read more about versioning and our version history [here](https://platform.claude.com/docs/en/api/versioning?sdk=http).

#### Body parameters

- `issuer_url: string`

  The `iss` claim value to match against.

  minLength: 1

- `name: string`

  Slug identifier (lowercase, digits, hyphens). Unique within the organization; a duplicate name returns 409.

  minLength: 1, maxLength: 255

- `check_jti: optional boolean or null`

  Whether the jwt-bearer exchange enforces JTI single-use (replay protection) for tokens from this issuer. Defaults to true. Applies only to assertions carrying a `jti` claim; tokens without one are accepted without single-use enforcement.

- `jwks: optional JWKSDiscovery or JWKSExplicitURL or JWKSInline`

  How signing keys are obtained. Defaults to OIDC discovery.

  - `JWKSDiscovery object`

    JWKS via the issuer's OIDC discovery document.

    - `type: "discovery"`

    - `ca_cert_pem: optional string or null`

      Optional custom CA (PEM) for TLS verification of the JWKS fetch.

      maxLength: 8192

    - `discovery_base: optional string or null`

      Set when the discovery URL differs from `issuer_url`.

  - `JWKSExplicitURL object`

    JWKS fetched from a fixed endpoint.

    - `type: "explicit_url"`

    - `url: string`

      JWKS endpoint.

      minLength: 1

    - `ca_cert_pem: optional string or null`

      Optional custom CA (PEM) for TLS verification of the JWKS fetch.

      maxLength: 8192

  - `JWKSInline object`

    JWKS supplied directly; no network fetch.

    - `type: "inline"`

    - `keys: array of map[unknown]`

      Inline JWK objects.

      minItems: 1

- `max_jwt_lifetime_seconds: optional number or null`

  Maximum allowed iat→exp spread for assertions from this issuer (1-176400 seconds, i.e. up to 49h). Defaults to 3600 (1h). Assertions must carry both `iat` and `exp`; a missing `iat` is rejected.

  minimum: 1, maximum: 176400

#### Returns

- `FederationIssuer object`

  Registered external OIDC identity provider.

  Records an external IdP the organization trusts for the RFC 7523
  jwt-bearer grant. The `issuer_url` must match the JWT `iss` claim exactly.

  - `type: "federation_issuer"`

    default: federation_issuer

  - `id: string`

    Tagged ID of the federation issuer.

  - `archived_at: string or null`

    If set, all rules referencing this issuer reject token exchange.

    format: date-time

  - `archived_by_actor_id: string or null`

    Tagged ID (`user_`/`svac_`) of the actor that archived this issuer.

  - `check_jti: boolean`

    Whether the jwt-bearer exchange enforces JTI single-use (replay protection) for tokens from this issuer. Applies only to assertions carrying a `jti` claim; tokens without one are accepted without single-use enforcement.

  - `created_at: string`

    When this issuer was created.

    format: date-time

  - `created_by_actor_id: string or null`

    Tagged ID (`user_`/`svac_`) of the actor that created this issuer.

  - `issuer_url: string`

    The `iss` claim value. Incoming JWTs must match exactly.

  - `jwks: JWKSDiscovery or JWKSExplicitURL or JWKSInline`

    How signing keys are obtained for signature verification.

    - `JWKSDiscovery object`

      JWKS via the issuer's OIDC discovery document.

      - `type: "discovery"`

      - `ca_cert_pem: optional string or null`

        Optional custom CA (PEM) for TLS verification of the JWKS fetch.

        maxLength: 8192

      - `discovery_base: optional string or null`

        Set when the discovery URL differs from `issuer_url`.

    - `JWKSExplicitURL object`

      JWKS fetched from a fixed endpoint.

      - `type: "explicit_url"`

      - `url: string`

        JWKS endpoint.

        minLength: 1

      - `ca_cert_pem: optional string or null`

        Optional custom CA (PEM) for TLS verification of the JWKS fetch.

        maxLength: 8192

    - `JWKSInline object`

      JWKS supplied directly; no network fetch.

      - `type: "inline"`

      - `keys: array of map[unknown]`

        Inline JWK objects.

        minItems: 1

  - `jwks_polling_disabled_at: string or null`

    If set, Anthropic's JWKS poller has paused polling for this issuer after repeated fetch failures. Re-enable by sending `jwks_polling_disabled: false` via the issuer update endpoint (POST) once the upstream JWKS endpoint is fixed. You may need a Console session for this if the issuer backs a rule with any scope other than `workspace:developer` or `workspace:inference`. See [Permissions and constraints](https://platform.claude.com/docs/en/manage-claude/wif-admin-api?sdk=http#permissions-and-constraints).

    format: date-time

  - `max_jwt_lifetime_seconds: number`

    Maximum allowed iat→exp spread for assertions from this issuer (1-176400 seconds, i.e. up to 49h). Assertions must carry both `iat` and `exp`; a missing `iat` is rejected.

  - `name: string`

    Admin-chosen slug identifier.

  - `poll_status: FederationIssuerPollStatus or null`

    Live state of Anthropic's JWKS polling for this issuer. Populated on both single-issuer retrieval and list responses, including archived issuers. Typically null for inline-key issuers (no polling), or when poll status is temporarily unavailable or polling has not started yet.

    - `consecutive_failures: number`

      Consecutive fetch failures since the last success.

    - `last_fetched_at: string or null`

      When the last successful fetch completed.

      format: date-time

    - `next_poll_at: string or null`

      When the next fetch is scheduled. Null if paused.

      format: date-time

  - `updated_at: string`

    When this issuer was last updated.

    format: date-time

  - `updated_by_actor_id: string or null`

    Tagged ID (`user_`/`svac_`) of the actor that last updated this issuer.

#### Errors

Any method can also return the general [HTTP errors](https://platform.claude.com/docs/en/api/errors?sdk=http).

Each code below is the value of `error.details.error_code` in the response body.

- `sandbox_egress_restricted` (HTTP status 403)

  The request came from a Claude sandbox with restricted network access, which is not allowed to make this request. Send it from outside the sandbox, or from a sandbox with unrestricted network access.

#### Example

```bash
curl https://api.anthropic.com/v1/organizations/federation_issuers \
    -H 'Content-Type: application/json' \
    -H 'anthropic-version: 2026-10-21' \
    -H "Authorization: Bearer $ANTHROPIC_API_KEY" \
    -d '{
          "issuer_url": "https://token.actions.githubusercontent.com",
          "name": "github-actions"
        }'
```

##### Response (200)

```json
{
  "id": "fdis_01SDCCSbTxrXDpWc1phhtcfK",
  "archived_at": "2019-12-27T18:11:19.117Z",
  "archived_by_actor_id": "archived_by_actor_id",
  "check_jti": true,
  "created_at": "2024-10-30T23:58:27.427722Z",
  "created_by_actor_id": "created_by_actor_id",
  "issuer_url": "https://token.actions.githubusercontent.com",
  "jwks": {
    "type": "discovery",
    "ca_cert_pem": "ca_cert_pem",
    "discovery_base": "discovery_base"
  },
  "jwks_polling_disabled_at": "2019-12-27T18:11:19.117Z",
  "max_jwt_lifetime_seconds": 0,
  "name": "github-actions",
  "poll_status": {
    "consecutive_failures": 0,
    "last_fetched_at": "2019-12-27T18:11:19.117Z",
    "next_poll_at": "2019-12-27T18:11:19.117Z"
  },
  "type": "federation_issuer",
  "updated_at": "2024-10-30T23:58:27.427722Z",
  "updated_by_actor_id": "updated_by_actor_id"
}
```

### List Federation Issuers

**GET** `/v1/organizations/federation_issuers`

**Requires an OAuth access token with the `org:admin` scope**, from `ant auth login --scope org:admin` or a workload identity federation rule; Admin API keys are not accepted. See [Manage WIF with the Admin API](https://platform.claude.com/docs/en/manage-claude/wif-admin-api?sdk=http).

List federation issuers in your organization.

Archived issuers are excluded unless `include_archived=true`.

#### Query parameters

- `include_archived: optional boolean`

  Include archived resources. Defaults to false.

  default: false

- `limit: optional number`

  Number of results per page.

  default: 20, minimum: 1, maximum: 100

- `page: optional string`

  Opaque cursor from a previous response's `next_page`.

#### Headers

- `"anthropic-version": optional string`

  The version of the Claude API you want to use.

  Read more about versioning and our version history [here](https://platform.claude.com/docs/en/api/versioning?sdk=http).

#### Returns

- `data: array of FederationIssuer`

  - `type: "federation_issuer"`

    default: federation_issuer

  - `id: string`

    Tagged ID of the federation issuer.

  - `archived_at: string or null`

    If set, all rules referencing this issuer reject token exchange.

    format: date-time

  - `archived_by_actor_id: string or null`

    Tagged ID (`user_`/`svac_`) of the actor that archived this issuer.

  - `check_jti: boolean`

    Whether the jwt-bearer exchange enforces JTI single-use (replay protection) for tokens from this issuer. Applies only to assertions carrying a `jti` claim; tokens without one are accepted without single-use enforcement.

  - `created_at: string`

    When this issuer was created.

    format: date-time

  - `created_by_actor_id: string or null`

    Tagged ID (`user_`/`svac_`) of the actor that created this issuer.

  - `issuer_url: string`

    The `iss` claim value. Incoming JWTs must match exactly.

  - `jwks: JWKSDiscovery or JWKSExplicitURL or JWKSInline`

    How signing keys are obtained for signature verification.

    - `JWKSDiscovery object`

      JWKS via the issuer's OIDC discovery document.

      - `type: "discovery"`

      - `ca_cert_pem: optional string or null`

        Optional custom CA (PEM) for TLS verification of the JWKS fetch.

        maxLength: 8192

      - `discovery_base: optional string or null`

        Set when the discovery URL differs from `issuer_url`.

    - `JWKSExplicitURL object`

      JWKS fetched from a fixed endpoint.

      - `type: "explicit_url"`

      - `url: string`

        JWKS endpoint.

        minLength: 1

      - `ca_cert_pem: optional string or null`

        Optional custom CA (PEM) for TLS verification of the JWKS fetch.

        maxLength: 8192

    - `JWKSInline object`

      JWKS supplied directly; no network fetch.

      - `type: "inline"`

      - `keys: array of map[unknown]`

        Inline JWK objects.

        minItems: 1

  - `jwks_polling_disabled_at: string or null`

    If set, Anthropic's JWKS poller has paused polling for this issuer after repeated fetch failures. Re-enable by sending `jwks_polling_disabled: false` via the issuer update endpoint (POST) once the upstream JWKS endpoint is fixed. You may need a Console session for this if the issuer backs a rule with any scope other than `workspace:developer` or `workspace:inference`. See [Permissions and constraints](https://platform.claude.com/docs/en/manage-claude/wif-admin-api?sdk=http#permissions-and-constraints).

    format: date-time

  - `max_jwt_lifetime_seconds: number`

    Maximum allowed iat→exp spread for assertions from this issuer (1-176400 seconds, i.e. up to 49h). Assertions must carry both `iat` and `exp`; a missing `iat` is rejected.

  - `name: string`

    Admin-chosen slug identifier.

  - `poll_status: FederationIssuerPollStatus or null`

    Live state of Anthropic's JWKS polling for this issuer. Populated on both single-issuer retrieval and list responses, including archived issuers. Typically null for inline-key issuers (no polling), or when poll status is temporarily unavailable or polling has not started yet.

    - `consecutive_failures: number`

      Consecutive fetch failures since the last success.

    - `last_fetched_at: string or null`

      When the last successful fetch completed.

      format: date-time

    - `next_poll_at: string or null`

      When the next fetch is scheduled. Null if paused.

      format: date-time

  - `updated_at: string`

    When this issuer was last updated.

    format: date-time

  - `updated_by_actor_id: string or null`

    Tagged ID (`user_`/`svac_`) of the actor that last updated this issuer.

- `next_page: string or null`

  Opaque cursor for the next page, or null if no more results.

#### Example

```bash
curl https://api.anthropic.com/v1/organizations/federation_issuers \
    -H 'anthropic-version: 2026-10-21' \
    -H "Authorization: Bearer $ANTHROPIC_API_KEY"
```

##### Response (200)

```json
{
  "data": [
    {
      "id": "fdis_01SDCCSbTxrXDpWc1phhtcfK",
      "archived_at": "2019-12-27T18:11:19.117Z",
      "archived_by_actor_id": "archived_by_actor_id",
      "check_jti": true,
      "created_at": "2024-10-30T23:58:27.427722Z",
      "created_by_actor_id": "created_by_actor_id",
      "issuer_url": "https://token.actions.githubusercontent.com",
      "jwks": {
        "type": "discovery",
        "ca_cert_pem": "ca_cert_pem",
        "discovery_base": "discovery_base"
      },
      "jwks_polling_disabled_at": "2019-12-27T18:11:19.117Z",
      "max_jwt_lifetime_seconds": 0,
      "name": "github-actions",
      "poll_status": {
        "consecutive_failures": 0,
        "last_fetched_at": "2019-12-27T18:11:19.117Z",
        "next_poll_at": "2019-12-27T18:11:19.117Z"
      },
      "type": "federation_issuer",
      "updated_at": "2024-10-30T23:58:27.427722Z",
      "updated_by_actor_id": "updated_by_actor_id"
    }
  ],
  "next_page": "next_page"
}
```

### Get Federation Issuer

**GET** `/v1/organizations/federation_issuers/{federation_issuer_id}`

**Requires an OAuth access token with the `org:admin` scope**, from `ant auth login --scope org:admin` or a workload identity federation rule; Admin API keys are not accepted. See [Manage WIF with the Admin API](https://platform.claude.com/docs/en/manage-claude/wif-admin-api?sdk=http).

Retrieve a federation issuer by its ID (`fdis_...`).

#### Path parameters

- `federation_issuer_id: string`

  ID of the federation issuer.

#### Headers

- `"anthropic-version": optional string`

  The version of the Claude API you want to use.

  Read more about versioning and our version history [here](https://platform.claude.com/docs/en/api/versioning?sdk=http).

#### Returns

- `FederationIssuer object`

  Registered external OIDC identity provider.

  Records an external IdP the organization trusts for the RFC 7523
  jwt-bearer grant. The `issuer_url` must match the JWT `iss` claim exactly.

  - `type: "federation_issuer"`

    default: federation_issuer

  - `id: string`

    Tagged ID of the federation issuer.

  - `archived_at: string or null`

    If set, all rules referencing this issuer reject token exchange.

    format: date-time

  - `archived_by_actor_id: string or null`

    Tagged ID (`user_`/`svac_`) of the actor that archived this issuer.

  - `check_jti: boolean`

    Whether the jwt-bearer exchange enforces JTI single-use (replay protection) for tokens from this issuer. Applies only to assertions carrying a `jti` claim; tokens without one are accepted without single-use enforcement.

  - `created_at: string`

    When this issuer was created.

    format: date-time

  - `created_by_actor_id: string or null`

    Tagged ID (`user_`/`svac_`) of the actor that created this issuer.

  - `issuer_url: string`

    The `iss` claim value. Incoming JWTs must match exactly.

  - `jwks: JWKSDiscovery or JWKSExplicitURL or JWKSInline`

    How signing keys are obtained for signature verification.

    - `JWKSDiscovery object`

      JWKS via the issuer's OIDC discovery document.

      - `type: "discovery"`

      - `ca_cert_pem: optional string or null`

        Optional custom CA (PEM) for TLS verification of the JWKS fetch.

        maxLength: 8192

      - `discovery_base: optional string or null`

        Set when the discovery URL differs from `issuer_url`.

    - `JWKSExplicitURL object`

      JWKS fetched from a fixed endpoint.

      - `type: "explicit_url"`

      - `url: string`

        JWKS endpoint.

        minLength: 1

      - `ca_cert_pem: optional string or null`

        Optional custom CA (PEM) for TLS verification of the JWKS fetch.

        maxLength: 8192

    - `JWKSInline object`

      JWKS supplied directly; no network fetch.

      - `type: "inline"`

      - `keys: array of map[unknown]`

        Inline JWK objects.

        minItems: 1

  - `jwks_polling_disabled_at: string or null`

    If set, Anthropic's JWKS poller has paused polling for this issuer after repeated fetch failures. Re-enable by sending `jwks_polling_disabled: false` via the issuer update endpoint (POST) once the upstream JWKS endpoint is fixed. You may need a Console session for this if the issuer backs a rule with any scope other than `workspace:developer` or `workspace:inference`. See [Permissions and constraints](https://platform.claude.com/docs/en/manage-claude/wif-admin-api?sdk=http#permissions-and-constraints).

    format: date-time

  - `max_jwt_lifetime_seconds: number`

    Maximum allowed iat→exp spread for assertions from this issuer (1-176400 seconds, i.e. up to 49h). Assertions must carry both `iat` and `exp`; a missing `iat` is rejected.

  - `name: string`

    Admin-chosen slug identifier.

  - `poll_status: FederationIssuerPollStatus or null`

    Live state of Anthropic's JWKS polling for this issuer. Populated on both single-issuer retrieval and list responses, including archived issuers. Typically null for inline-key issuers (no polling), or when poll status is temporarily unavailable or polling has not started yet.

    - `consecutive_failures: number`

      Consecutive fetch failures since the last success.

    - `last_fetched_at: string or null`

      When the last successful fetch completed.

      format: date-time

    - `next_poll_at: string or null`

      When the next fetch is scheduled. Null if paused.

      format: date-time

  - `updated_at: string`

    When this issuer was last updated.

    format: date-time

  - `updated_by_actor_id: string or null`

    Tagged ID (`user_`/`svac_`) of the actor that last updated this issuer.

#### Example

```bash
curl https://api.anthropic.com/v1/organizations/federation_issuers/$FEDERATION_ISSUER_ID \
    -H 'anthropic-version: 2026-10-21' \
    -H "Authorization: Bearer $ANTHROPIC_API_KEY"
```

##### Response (200)

```json
{
  "id": "fdis_01SDCCSbTxrXDpWc1phhtcfK",
  "archived_at": "2019-12-27T18:11:19.117Z",
  "archived_by_actor_id": "archived_by_actor_id",
  "check_jti": true,
  "created_at": "2024-10-30T23:58:27.427722Z",
  "created_by_actor_id": "created_by_actor_id",
  "issuer_url": "https://token.actions.githubusercontent.com",
  "jwks": {
    "type": "discovery",
    "ca_cert_pem": "ca_cert_pem",
    "discovery_base": "discovery_base"
  },
  "jwks_polling_disabled_at": "2019-12-27T18:11:19.117Z",
  "max_jwt_lifetime_seconds": 0,
  "name": "github-actions",
  "poll_status": {
    "consecutive_failures": 0,
    "last_fetched_at": "2019-12-27T18:11:19.117Z",
    "next_poll_at": "2019-12-27T18:11:19.117Z"
  },
  "type": "federation_issuer",
  "updated_at": "2024-10-30T23:58:27.427722Z",
  "updated_by_actor_id": "updated_by_actor_id"
}
```

### Update Federation Issuer

**POST** `/v1/organizations/federation_issuers/{federation_issuer_id}`

**Requires an OAuth access token with the `org:admin` scope**, from `ant auth login --scope org:admin` or a workload identity federation rule; Admin API keys are not accepted. See [Manage WIF with the Admin API](https://platform.claude.com/docs/en/manage-claude/wif-admin-api?sdk=http).

Partially update a federation issuer.

Setting `jwks` replaces the full JWKS shape at once. Archived issuers
cannot be updated; this returns 400. Create a new issuer instead.

To update an issuer that backs a rule with a scope other than
`workspace:developer` or `workspace:inference`, you may need a Console
session. See [Permissions and
constraints](https://platform.claude.com/docs/en/manage-claude/wif-admin-api?sdk=http#permissions-and-constraints).

#### Path parameters

- `federation_issuer_id: string`

  ID of the federation issuer to update.

#### Headers

- `"anthropic-version": optional string`

  The version of the Claude API you want to use.

  Read more about versioning and our version history [here](https://platform.claude.com/docs/en/api/versioning?sdk=http).

#### Body parameters

- `check_jti: optional boolean or null`

  Whether the jwt-bearer exchange enforces JTI single-use (replay protection) for tokens from this issuer. Applies only to assertions carrying a `jti` claim; tokens without one are accepted without single-use enforcement.

- `issuer_url: optional string or null`

  Replaces the `iss` claim value to match against. For discovery-mode issuers without a `discovery_base`, this is also the URL Anthropic fetches the OIDC discovery document and signing keys from, so changing it repoints the JWKS source. Changing the issuer URL to a well-known shared platform is rejected while any live rule under this issuer would not constrain tenant identity.

  minLength: 1

- `jwks: optional JWKSDiscovery or JWKSExplicitURL or JWKSInline or null`

  Replaces the entire JWKS configuration.

  - `JWKSDiscovery object`

    JWKS via the issuer's OIDC discovery document.

    - `type: "discovery"`

    - `ca_cert_pem: optional string or null`

      Optional custom CA (PEM) for TLS verification of the JWKS fetch.

      maxLength: 8192

    - `discovery_base: optional string or null`

      Set when the discovery URL differs from `issuer_url`.

  - `JWKSExplicitURL object`

    JWKS fetched from a fixed endpoint.

    - `type: "explicit_url"`

    - `url: string`

      JWKS endpoint.

      minLength: 1

    - `ca_cert_pem: optional string or null`

      Optional custom CA (PEM) for TLS verification of the JWKS fetch.

      maxLength: 8192

  - `JWKSInline object`

    JWKS supplied directly; no network fetch.

    - `type: "inline"`

    - `keys: array of map[unknown]`

      Inline JWK objects.

      minItems: 1

- `jwks_polling_disabled: optional boolean or null`

  Only `false` is accepted, to re-enable polling after the system pauses it. Polling is paused automatically; sending `true` is rejected.

- `max_jwt_lifetime_seconds: optional number or null`

  Maximum allowed iat→exp spread for assertions from this issuer (1-176400 seconds, i.e. up to 49h). Assertions must carry both `iat` and `exp`; a missing `iat` is rejected.

  minimum: 1, maximum: 176400

- `name: optional string or null`

  Replaces the slug identifier (lowercase, digits, hyphens). Unique within the organization; a duplicate name returns 409.

  minLength: 1, maxLength: 255

#### Returns

- `FederationIssuer object`

  Registered external OIDC identity provider.

  Records an external IdP the organization trusts for the RFC 7523
  jwt-bearer grant. The `issuer_url` must match the JWT `iss` claim exactly.

  - `type: "federation_issuer"`

    default: federation_issuer

  - `id: string`

    Tagged ID of the federation issuer.

  - `archived_at: string or null`

    If set, all rules referencing this issuer reject token exchange.

    format: date-time

  - `archived_by_actor_id: string or null`

    Tagged ID (`user_`/`svac_`) of the actor that archived this issuer.

  - `check_jti: boolean`

    Whether the jwt-bearer exchange enforces JTI single-use (replay protection) for tokens from this issuer. Applies only to assertions carrying a `jti` claim; tokens without one are accepted without single-use enforcement.

  - `created_at: string`

    When this issuer was created.

    format: date-time

  - `created_by_actor_id: string or null`

    Tagged ID (`user_`/`svac_`) of the actor that created this issuer.

  - `issuer_url: string`

    The `iss` claim value. Incoming JWTs must match exactly.

  - `jwks: JWKSDiscovery or JWKSExplicitURL or JWKSInline`

    How signing keys are obtained for signature verification.

    - `JWKSDiscovery object`

      JWKS via the issuer's OIDC discovery document.

      - `type: "discovery"`

      - `ca_cert_pem: optional string or null`

        Optional custom CA (PEM) for TLS verification of the JWKS fetch.

        maxLength: 8192

      - `discovery_base: optional string or null`

        Set when the discovery URL differs from `issuer_url`.

    - `JWKSExplicitURL object`

      JWKS fetched from a fixed endpoint.

      - `type: "explicit_url"`

      - `url: string`

        JWKS endpoint.

        minLength: 1

      - `ca_cert_pem: optional string or null`

        Optional custom CA (PEM) for TLS verification of the JWKS fetch.

        maxLength: 8192

    - `JWKSInline object`

      JWKS supplied directly; no network fetch.

      - `type: "inline"`

      - `keys: array of map[unknown]`

        Inline JWK objects.

        minItems: 1

  - `jwks_polling_disabled_at: string or null`

    If set, Anthropic's JWKS poller has paused polling for this issuer after repeated fetch failures. Re-enable by sending `jwks_polling_disabled: false` via the issuer update endpoint (POST) once the upstream JWKS endpoint is fixed. You may need a Console session for this if the issuer backs a rule with any scope other than `workspace:developer` or `workspace:inference`. See [Permissions and constraints](https://platform.claude.com/docs/en/manage-claude/wif-admin-api?sdk=http#permissions-and-constraints).

    format: date-time

  - `max_jwt_lifetime_seconds: number`

    Maximum allowed iat→exp spread for assertions from this issuer (1-176400 seconds, i.e. up to 49h). Assertions must carry both `iat` and `exp`; a missing `iat` is rejected.

  - `name: string`

    Admin-chosen slug identifier.

  - `poll_status: FederationIssuerPollStatus or null`

    Live state of Anthropic's JWKS polling for this issuer. Populated on both single-issuer retrieval and list responses, including archived issuers. Typically null for inline-key issuers (no polling), or when poll status is temporarily unavailable or polling has not started yet.

    - `consecutive_failures: number`

      Consecutive fetch failures since the last success.

    - `last_fetched_at: string or null`

      When the last successful fetch completed.

      format: date-time

    - `next_poll_at: string or null`

      When the next fetch is scheduled. Null if paused.

      format: date-time

  - `updated_at: string`

    When this issuer was last updated.

    format: date-time

  - `updated_by_actor_id: string or null`

    Tagged ID (`user_`/`svac_`) of the actor that last updated this issuer.

#### Errors

Any method can also return the general [HTTP errors](https://platform.claude.com/docs/en/api/errors?sdk=http).

Each code below is the value of `error.details.error_code` in the response body.

- `sandbox_egress_restricted` (HTTP status 403)

  The request came from a Claude sandbox with restricted network access, which is not allowed to make this request. Send it from outside the sandbox, or from a sandbox with unrestricted network access.

#### Example

```bash
curl https://api.anthropic.com/v1/organizations/federation_issuers/$FEDERATION_ISSUER_ID \
    -H 'Content-Type: application/json' \
    -H 'anthropic-version: 2026-10-21' \
    -H "Authorization: Bearer $ANTHROPIC_API_KEY" \
    -d '{}'
```

##### Response (200)

```json
{
  "id": "fdis_01SDCCSbTxrXDpWc1phhtcfK",
  "archived_at": "2019-12-27T18:11:19.117Z",
  "archived_by_actor_id": "archived_by_actor_id",
  "check_jti": true,
  "created_at": "2024-10-30T23:58:27.427722Z",
  "created_by_actor_id": "created_by_actor_id",
  "issuer_url": "https://token.actions.githubusercontent.com",
  "jwks": {
    "type": "discovery",
    "ca_cert_pem": "ca_cert_pem",
    "discovery_base": "discovery_base"
  },
  "jwks_polling_disabled_at": "2019-12-27T18:11:19.117Z",
  "max_jwt_lifetime_seconds": 0,
  "name": "github-actions",
  "poll_status": {
    "consecutive_failures": 0,
    "last_fetched_at": "2019-12-27T18:11:19.117Z",
    "next_poll_at": "2019-12-27T18:11:19.117Z"
  },
  "type": "federation_issuer",
  "updated_at": "2024-10-30T23:58:27.427722Z",
  "updated_by_actor_id": "updated_by_actor_id"
}
```

### Archive Federation Issuer

**POST** `/v1/organizations/federation_issuers/{federation_issuer_id}/archive`

**Requires an OAuth access token with the `org:admin` scope**, from `ant auth login --scope org:admin` or a workload identity federation rule; Admin API keys are not accepted. See [Manage WIF with the Admin API](https://platform.claude.com/docs/en/manage-claude/wif-admin-api?sdk=http).

Archive a federation issuer.

Idempotent; re-archiving returns the issuer with its original
`archived_at`. Rejected with 400 if any live (non-archived) federation
rule still references the issuer; archive those rules first (a rule's
issuer cannot be changed), or recreate them against another issuer.

#### Path parameters

- `federation_issuer_id: string`

  ID of the federation issuer to archive.

#### Headers

- `"anthropic-version": optional string`

  The version of the Claude API you want to use.

  Read more about versioning and our version history [here](https://platform.claude.com/docs/en/api/versioning?sdk=http).

#### Returns

- `FederationIssuer object`

  Registered external OIDC identity provider.

  Records an external IdP the organization trusts for the RFC 7523
  jwt-bearer grant. The `issuer_url` must match the JWT `iss` claim exactly.

  - `type: "federation_issuer"`

    default: federation_issuer

  - `id: string`

    Tagged ID of the federation issuer.

  - `archived_at: string or null`

    If set, all rules referencing this issuer reject token exchange.

    format: date-time

  - `archived_by_actor_id: string or null`

    Tagged ID (`user_`/`svac_`) of the actor that archived this issuer.

  - `check_jti: boolean`

    Whether the jwt-bearer exchange enforces JTI single-use (replay protection) for tokens from this issuer. Applies only to assertions carrying a `jti` claim; tokens without one are accepted without single-use enforcement.

  - `created_at: string`

    When this issuer was created.

    format: date-time

  - `created_by_actor_id: string or null`

    Tagged ID (`user_`/`svac_`) of the actor that created this issuer.

  - `issuer_url: string`

    The `iss` claim value. Incoming JWTs must match exactly.

  - `jwks: JWKSDiscovery or JWKSExplicitURL or JWKSInline`

    How signing keys are obtained for signature verification.

    - `JWKSDiscovery object`

      JWKS via the issuer's OIDC discovery document.

      - `type: "discovery"`

      - `ca_cert_pem: optional string or null`

        Optional custom CA (PEM) for TLS verification of the JWKS fetch.

        maxLength: 8192

      - `discovery_base: optional string or null`

        Set when the discovery URL differs from `issuer_url`.

    - `JWKSExplicitURL object`

      JWKS fetched from a fixed endpoint.

      - `type: "explicit_url"`

      - `url: string`

        JWKS endpoint.

        minLength: 1

      - `ca_cert_pem: optional string or null`

        Optional custom CA (PEM) for TLS verification of the JWKS fetch.

        maxLength: 8192

    - `JWKSInline object`

      JWKS supplied directly; no network fetch.

      - `type: "inline"`

      - `keys: array of map[unknown]`

        Inline JWK objects.

        minItems: 1

  - `jwks_polling_disabled_at: string or null`

    If set, Anthropic's JWKS poller has paused polling for this issuer after repeated fetch failures. Re-enable by sending `jwks_polling_disabled: false` via the issuer update endpoint (POST) once the upstream JWKS endpoint is fixed. You may need a Console session for this if the issuer backs a rule with any scope other than `workspace:developer` or `workspace:inference`. See [Permissions and constraints](https://platform.claude.com/docs/en/manage-claude/wif-admin-api?sdk=http#permissions-and-constraints).

    format: date-time

  - `max_jwt_lifetime_seconds: number`

    Maximum allowed iat→exp spread for assertions from this issuer (1-176400 seconds, i.e. up to 49h). Assertions must carry both `iat` and `exp`; a missing `iat` is rejected.

  - `name: string`

    Admin-chosen slug identifier.

  - `poll_status: FederationIssuerPollStatus or null`

    Live state of Anthropic's JWKS polling for this issuer. Populated on both single-issuer retrieval and list responses, including archived issuers. Typically null for inline-key issuers (no polling), or when poll status is temporarily unavailable or polling has not started yet.

    - `consecutive_failures: number`

      Consecutive fetch failures since the last success.

    - `last_fetched_at: string or null`

      When the last successful fetch completed.

      format: date-time

    - `next_poll_at: string or null`

      When the next fetch is scheduled. Null if paused.

      format: date-time

  - `updated_at: string`

    When this issuer was last updated.

    format: date-time

  - `updated_by_actor_id: string or null`

    Tagged ID (`user_`/`svac_`) of the actor that last updated this issuer.

#### Errors

Any method can also return the general [HTTP errors](https://platform.claude.com/docs/en/api/errors?sdk=http).

Each code below is the value of `error.details.error_code` in the response body.

- `sandbox_egress_restricted` (HTTP status 403)

  The request came from a Claude sandbox with restricted network access, which is not allowed to make this request. Send it from outside the sandbox, or from a sandbox with unrestricted network access.

#### Example

```bash
curl https://api.anthropic.com/v1/organizations/federation_issuers/$FEDERATION_ISSUER_ID/archive \
    -X POST \
    -H 'Content-Length: 0' \
    -H 'anthropic-version: 2026-10-21' \
    -H "Authorization: Bearer $ANTHROPIC_API_KEY"
```

##### Response (200)

```json
{
  "id": "fdis_01SDCCSbTxrXDpWc1phhtcfK",
  "archived_at": "2019-12-27T18:11:19.117Z",
  "archived_by_actor_id": "archived_by_actor_id",
  "check_jti": true,
  "created_at": "2024-10-30T23:58:27.427722Z",
  "created_by_actor_id": "created_by_actor_id",
  "issuer_url": "https://token.actions.githubusercontent.com",
  "jwks": {
    "type": "discovery",
    "ca_cert_pem": "ca_cert_pem",
    "discovery_base": "discovery_base"
  },
  "jwks_polling_disabled_at": "2019-12-27T18:11:19.117Z",
  "max_jwt_lifetime_seconds": 0,
  "name": "github-actions",
  "poll_status": {
    "consecutive_failures": 0,
    "last_fetched_at": "2019-12-27T18:11:19.117Z",
    "next_poll_at": "2019-12-27T18:11:19.117Z"
  },
  "type": "federation_issuer",
  "updated_at": "2024-10-30T23:58:27.427722Z",
  "updated_by_actor_id": "updated_by_actor_id"
}
```

## Federation › Rules

### Create Federation Rule

**POST** `/v1/organizations/federation_rules`

**Requires an OAuth access token with the `org:admin` scope**, from `ant auth login --scope org:admin` or a workload identity federation rule; Admin API keys are not accepted. See [Manage WIF with the Admin API](https://platform.claude.com/docs/en/manage-claude/wif-admin-api?sdk=http).

Create a federation rule owned by your organization.

The referenced issuer and the target service account must already exist
in the same organization; invalid references are rejected with a 400
error. The workspace reference is validated. Membership is not checked
at rule creation: token exchange resolves a single enabled workspace per
call and is rejected unless the target service account is a member of
that workspace (it is implicitly a member of the default workspace).
Rules on well-known shared issuers (GitHub Actions, GitLab, Buildkite,
Terraform Cloud, Google) must constrain tenant identity via an
identity-bearing claim, a tenant-pinning subject prefix (such as
`repo:YOUR_ORG/...`), or a CEL condition referencing one of those
identity claims (e.g. `claims.repository_owner`). With an OAuth token, you can
manage rules whose `oauth_scope` is `workspace:developer` or
`workspace:inference`. For other scopes, you may need a Console session. See
[Permissions and
constraints](https://platform.claude.com/docs/en/manage-claude/wif-admin-api?sdk=http#permissions-and-constraints).

#### Headers

- `"anthropic-version": optional string`

  The version of the Claude API you want to use.

  Read more about versioning and our version history [here](https://platform.claude.com/docs/en/api/versioning?sdk=http).

#### Body parameters

- `issuer_id: string`

  Tagged ID of the federation issuer.

- `match: FederationRuleMatch`

  Conditions the verified JWT must satisfy for this rule to apply. At least one of `subject_prefix` (other than a wildcard-only value like `*`), `claims`, or `condition` is required; `audience` alone is not sufficient, and neither is an `iss` entry in `claims` that equals the issuer's own `issuer_url`.

  - `audience: optional string or null`

    Exact match against the `aud` claim (any element if array). When omitted, the JWT's `aud` must still equal Anthropic's expected audience for the issuer; setting this field overrides that default.

    maxLength: 1024

  - `claims: optional map[string] or null`

    Exact-match `{claim: value}` pairs against top-level claims. Only string-valued claims can be matched; use `condition` for non-string claims.

  - `condition: optional string or null`

    CEL expression over claims for logic the structural fields can't express. Must evaluate to a boolean and may reference only the `claims` variable; a constant-true expression (such as `true`) is rejected with 400.

    maxLength: 4096

  - `subject_prefix: optional string or null`

    Match the verified JWT `sub` claim. Exact match unless the value ends with `*`, in which case it is a prefix match. Example: `repo:my-org/my-repo:ref:refs/heads/main`.

    maxLength: 1024

- `name: string`

  Slug identifier (lowercase, digits, hyphens). Unique within the organization; a duplicate name returns 409.

  minLength: 1, maxLength: 255

- `oauth_scope: string`

  Space-separated OAuth scopes. With an OAuth token, you can set `workspace:developer` or `workspace:inference`. To set other scopes, such as `org:admin`, you may need a Console session. See [Permissions and constraints](https://platform.claude.com/docs/en/manage-claude/wif-admin-api?sdk=http#permissions-and-constraints).

  minLength: 1

- `target: ServiceAccountTarget`

  Identity that tokens minted via this rule act as. Currently always a `service_account` target.

  - `type: "service_account"`

  - `service_account_id: string`

    Tagged ID of the service account to mint tokens for.

  - `service_account_name: optional string or null`

    Service account's display name at read time. Ignored on writes.

- `applies_to_all_workspaces: optional boolean`

  When true, enable this rule for every workspace in the org (including workspaces created later).

- `attributes: optional map[string] or null`

  CEL expressions `{name: expr}` extracting named values from claims. Not yet supported; any non-empty value is rejected with 400.

- `description: optional string or null`

  Optional free-text description.

  maxLength: 2000

- `token_lifetime_seconds: optional number`

  Lifetime in seconds for access tokens minted via this rule (60-86400). Defaults to 3600 (1h). Minted tokens are capped at `max(60, min(this value, 2 × remaining assertion validity))` seconds.

  minimum: 60, maximum: 86400

- `workspace_id: optional string or null`

  Tagged ID of the workspace to enable this rule for. Required unless `applies_to_all_workspaces` is true. Additional workspaces can be added via the `/federation_rules/{federation_rule_id}/workspaces` sub-resource.

#### Returns

- `FederationRule object`

  Authorization rule binding an external OIDC identity to Anthropic.

  Evaluates the match conditions and mints an OAuth access token for the
  resolved target, scoped to a single workspace where the rule is enabled
  (chosen by the caller at exchange time when the rule is enabled for more
  than one). For rules enabled via `workspace_ids` or
  `applies_to_all_workspaces`, the target service account must be a member
  of that workspace (it is implicitly a member of the default workspace);
  rules carrying only the legacy `workspace_id` binding do not enforce
  this.

  - `type: "federation_rule"`

    default: federation_rule

  - `id: string`

    Tagged ID of the federation rule.

  - `applies_to_all_workspaces: boolean`

    When true, this rule is enabled for every workspace in the org (including ones created after the rule). `workspace_ids` is ignored at exchange time.

  - `archived_at: string or null`

    If set, this rule is archived and rejects token exchange.

    format: date-time

  - `archived_by_actor_id: string or null`

    Tagged ID (`user_`/`svac_`) of the actor that archived this rule.

  - `attributes: map[string] or null`

    CEL expressions extracting named values from claims. Not yet supported; always null.

  - `created_at: string`

    When this rule was created.

    format: date-time

  - `created_by_actor_id: string or null`

    Tagged ID (`user_`/`svac_`) of the actor that created this rule.

  - `description: string or null`

    Optional free-text description.

  - `issuer_id: string`

    Tagged ID of the issuer whose tokens this rule accepts.

  - `issuer_name: string or null`

    Issuer's display name at read time.

  - `match: FederationRuleMatch`

    Conditions the verified JWT must satisfy for this rule to apply. All populated matcher fields must pass.

    - `audience: optional string or null`

      Exact match against the `aud` claim (any element if array). When omitted, the JWT's `aud` must still equal Anthropic's expected audience for the issuer; setting this field overrides that default.

      maxLength: 1024

    - `claims: optional map[string] or null`

      Exact-match `{claim: value}` pairs against top-level claims. Only string-valued claims can be matched; use `condition` for non-string claims.

    - `condition: optional string or null`

      CEL expression over claims for logic the structural fields can't express. Must evaluate to a boolean and may reference only the `claims` variable; a constant-true expression (such as `true`) is rejected with 400.

      maxLength: 4096

    - `subject_prefix: optional string or null`

      Match the verified JWT `sub` claim. Exact match unless the value ends with `*`, in which case it is a prefix match. Example: `repo:my-org/my-repo:ref:refs/heads/main`.

      maxLength: 1024

  - `name: string`

    Admin-chosen slug identifier.

  - `oauth_scope: string`

    Space-separated OAuth scopes granted on the minted token.

  - `target: ServiceAccountTarget`

    What this rule targets. Check `type` before reading the other fields. Tokens minted via a rule whose target `type` is `service_account` act as that service account.

    - `type: "service_account"`

    - `service_account_id: string`

      Tagged ID of the service account to mint tokens for.

    - `service_account_name: optional string or null`

      Service account's display name at read time. Ignored on writes.

  - `token_lifetime_seconds: number`

    Lifetime in seconds of access tokens minted via this rule. Minted tokens are capped at `max(60, min(this value, 2 × remaining assertion validity))` seconds.

  - `updated_at: string`

    When this rule was last updated.

    format: date-time

  - `updated_by_actor_id: string or null`

    Tagged ID (`user_`/`svac_`) of the actor that last updated this rule.

  - `workspace_id: string or null`

    Legacy single-workspace binding. Prefer `workspace_ids` and the `/federation_rules/{federation_rule_id}/workspaces` sub-resource for managing workspace enablement.

  - `workspace_ids: array of string`

    Tagged IDs of the workspaces this rule is enabled for. May be empty for older rules that only carry the legacy `workspace_id` binding. Ignored at exchange time when `applies_to_all_workspaces` is true (the list may still be non-empty).

#### Errors

Any method can also return the general [HTTP errors](https://platform.claude.com/docs/en/api/errors?sdk=http).

Each code below is the value of `error.details.error_code` in the response body.

- `sandbox_egress_restricted` (HTTP status 403)

  The request came from a Claude sandbox with restricted network access, which is not allowed to make this request. Send it from outside the sandbox, or from a sandbox with unrestricted network access.

#### Example

```bash
curl https://api.anthropic.com/v1/organizations/federation_rules \
    -H 'Content-Type: application/json' \
    -H 'anthropic-version: 2026-10-21' \
    -H "Authorization: Bearer $ANTHROPIC_API_KEY" \
    -d '{
          "issuer_id": "fdis_01SDCCSbTxrXDpWc1phhtcfK",
          "match": {
            "claims": {
              "event_name": "push",
              "ref": "refs/heads/main",
              "repository_id": "123456789",
              "repository_owner_id": "987654321"
            }
          },
          "name": "prod-deploy-pipeline",
          "oauth_scope": "workspace:developer",
          "target": {
            "service_account_id": "svac_01SDCCSbTxrXDpWc1phhtcfK",
            "type": "service_account"
          },
          "workspace_id": "wrkspc_01AbCdEfGhJkLmNpQrStUvWx"
        }'
```

##### Response (200)

```json
{
  "id": "fdrl_01SDCCSbTxrXDpWc1phhtcfK",
  "applies_to_all_workspaces": true,
  "archived_at": "2019-12-27T18:11:19.117Z",
  "archived_by_actor_id": "archived_by_actor_id",
  "attributes": {
    "foo": "string"
  },
  "created_at": "2024-10-30T23:58:27.427722Z",
  "created_by_actor_id": "created_by_actor_id",
  "description": "description",
  "issuer_id": "issuer_id",
  "issuer_name": "issuer_name",
  "match": {
    "audience": "audience",
    "claims": {
      "foo": "string"
    },
    "condition": "condition",
    "subject_prefix": "subject_prefix"
  },
  "name": "prod-deploy-pipeline",
  "oauth_scope": "oauth_scope",
  "target": {
    "service_account_id": "svac_01SDCCSbTxrXDpWc1phhtcfK",
    "type": "service_account",
    "service_account_name": "service_account_name"
  },
  "token_lifetime_seconds": 0,
  "type": "federation_rule",
  "updated_at": "2024-10-30T23:58:27.427722Z",
  "updated_by_actor_id": "updated_by_actor_id",
  "workspace_id": "workspace_id",
  "workspace_ids": [
    "string"
  ]
}
```

### List Federation Rules

**GET** `/v1/organizations/federation_rules`

**Requires an OAuth access token with the `org:admin` scope**, from `ant auth login --scope org:admin` or a workload identity federation rule; Admin API keys are not accepted. See [Manage WIF with the Admin API](https://platform.claude.com/docs/en/manage-claude/wif-admin-api?sdk=http).

List federation rules in your organization.

Optionally filter by issuer with `issuer_id`. Archived rules are excluded
unless `include_archived=true`.

#### Query parameters

- `include_archived: optional boolean`

  Include archived resources. Defaults to false.

  default: false

- `issuer_id: optional string`

  Filter to rules referencing this federation issuer.

- `limit: optional number`

  Number of results per page.

  default: 20, minimum: 1, maximum: 100

- `page: optional string`

  Opaque cursor from a previous response's `next_page`.

#### Headers

- `"anthropic-version": optional string`

  The version of the Claude API you want to use.

  Read more about versioning and our version history [here](https://platform.claude.com/docs/en/api/versioning?sdk=http).

#### Returns

- `data: array of FederationRule`

  - `type: "federation_rule"`

    default: federation_rule

  - `id: string`

    Tagged ID of the federation rule.

  - `applies_to_all_workspaces: boolean`

    When true, this rule is enabled for every workspace in the org (including ones created after the rule). `workspace_ids` is ignored at exchange time.

  - `archived_at: string or null`

    If set, this rule is archived and rejects token exchange.

    format: date-time

  - `archived_by_actor_id: string or null`

    Tagged ID (`user_`/`svac_`) of the actor that archived this rule.

  - `attributes: map[string] or null`

    CEL expressions extracting named values from claims. Not yet supported; always null.

  - `created_at: string`

    When this rule was created.

    format: date-time

  - `created_by_actor_id: string or null`

    Tagged ID (`user_`/`svac_`) of the actor that created this rule.

  - `description: string or null`

    Optional free-text description.

  - `issuer_id: string`

    Tagged ID of the issuer whose tokens this rule accepts.

  - `issuer_name: string or null`

    Issuer's display name at read time.

  - `match: FederationRuleMatch`

    Conditions the verified JWT must satisfy for this rule to apply. All populated matcher fields must pass.

    - `audience: optional string or null`

      Exact match against the `aud` claim (any element if array). When omitted, the JWT's `aud` must still equal Anthropic's expected audience for the issuer; setting this field overrides that default.

      maxLength: 1024

    - `claims: optional map[string] or null`

      Exact-match `{claim: value}` pairs against top-level claims. Only string-valued claims can be matched; use `condition` for non-string claims.

    - `condition: optional string or null`

      CEL expression over claims for logic the structural fields can't express. Must evaluate to a boolean and may reference only the `claims` variable; a constant-true expression (such as `true`) is rejected with 400.

      maxLength: 4096

    - `subject_prefix: optional string or null`

      Match the verified JWT `sub` claim. Exact match unless the value ends with `*`, in which case it is a prefix match. Example: `repo:my-org/my-repo:ref:refs/heads/main`.

      maxLength: 1024

  - `name: string`

    Admin-chosen slug identifier.

  - `oauth_scope: string`

    Space-separated OAuth scopes granted on the minted token.

  - `target: ServiceAccountTarget`

    What this rule targets. Check `type` before reading the other fields. Tokens minted via a rule whose target `type` is `service_account` act as that service account.

    - `type: "service_account"`

    - `service_account_id: string`

      Tagged ID of the service account to mint tokens for.

    - `service_account_name: optional string or null`

      Service account's display name at read time. Ignored on writes.

  - `token_lifetime_seconds: number`

    Lifetime in seconds of access tokens minted via this rule. Minted tokens are capped at `max(60, min(this value, 2 × remaining assertion validity))` seconds.

  - `updated_at: string`

    When this rule was last updated.

    format: date-time

  - `updated_by_actor_id: string or null`

    Tagged ID (`user_`/`svac_`) of the actor that last updated this rule.

  - `workspace_id: string or null`

    Legacy single-workspace binding. Prefer `workspace_ids` and the `/federation_rules/{federation_rule_id}/workspaces` sub-resource for managing workspace enablement.

  - `workspace_ids: array of string`

    Tagged IDs of the workspaces this rule is enabled for. May be empty for older rules that only carry the legacy `workspace_id` binding. Ignored at exchange time when `applies_to_all_workspaces` is true (the list may still be non-empty).

- `next_page: string or null`

  Opaque cursor for the next page, or null if no more results.

#### Example

```bash
curl https://api.anthropic.com/v1/organizations/federation_rules \
    -H 'anthropic-version: 2026-10-21' \
    -H "Authorization: Bearer $ANTHROPIC_API_KEY"
```

##### Response (200)

```json
{
  "data": [
    {
      "id": "fdrl_01SDCCSbTxrXDpWc1phhtcfK",
      "applies_to_all_workspaces": true,
      "archived_at": "2019-12-27T18:11:19.117Z",
      "archived_by_actor_id": "archived_by_actor_id",
      "attributes": {
        "foo": "string"
      },
      "created_at": "2024-10-30T23:58:27.427722Z",
      "created_by_actor_id": "created_by_actor_id",
      "description": "description",
      "issuer_id": "issuer_id",
      "issuer_name": "issuer_name",
      "match": {
        "audience": "audience",
        "claims": {
          "foo": "string"
        },
        "condition": "condition",
        "subject_prefix": "subject_prefix"
      },
      "name": "prod-deploy-pipeline",
      "oauth_scope": "oauth_scope",
      "target": {
        "service_account_id": "svac_01SDCCSbTxrXDpWc1phhtcfK",
        "type": "service_account",
        "service_account_name": "service_account_name"
      },
      "token_lifetime_seconds": 0,
      "type": "federation_rule",
      "updated_at": "2024-10-30T23:58:27.427722Z",
      "updated_by_actor_id": "updated_by_actor_id",
      "workspace_id": "workspace_id",
      "workspace_ids": [
        "string"
      ]
    }
  ],
  "next_page": "next_page"
}
```

### Get Federation Rule

**GET** `/v1/organizations/federation_rules/{federation_rule_id}`

**Requires an OAuth access token with the `org:admin` scope**, from `ant auth login --scope org:admin` or a workload identity federation rule; Admin API keys are not accepted. See [Manage WIF with the Admin API](https://platform.claude.com/docs/en/manage-claude/wif-admin-api?sdk=http).

Retrieve a federation rule by its ID (`fdrl_...`).

#### Path parameters

- `federation_rule_id: string`

  ID of the federation rule.

#### Headers

- `"anthropic-version": optional string`

  The version of the Claude API you want to use.

  Read more about versioning and our version history [here](https://platform.claude.com/docs/en/api/versioning?sdk=http).

#### Returns

- `FederationRule object`

  Authorization rule binding an external OIDC identity to Anthropic.

  Evaluates the match conditions and mints an OAuth access token for the
  resolved target, scoped to a single workspace where the rule is enabled
  (chosen by the caller at exchange time when the rule is enabled for more
  than one). For rules enabled via `workspace_ids` or
  `applies_to_all_workspaces`, the target service account must be a member
  of that workspace (it is implicitly a member of the default workspace);
  rules carrying only the legacy `workspace_id` binding do not enforce
  this.

  - `type: "federation_rule"`

    default: federation_rule

  - `id: string`

    Tagged ID of the federation rule.

  - `applies_to_all_workspaces: boolean`

    When true, this rule is enabled for every workspace in the org (including ones created after the rule). `workspace_ids` is ignored at exchange time.

  - `archived_at: string or null`

    If set, this rule is archived and rejects token exchange.

    format: date-time

  - `archived_by_actor_id: string or null`

    Tagged ID (`user_`/`svac_`) of the actor that archived this rule.

  - `attributes: map[string] or null`

    CEL expressions extracting named values from claims. Not yet supported; always null.

  - `created_at: string`

    When this rule was created.

    format: date-time

  - `created_by_actor_id: string or null`

    Tagged ID (`user_`/`svac_`) of the actor that created this rule.

  - `description: string or null`

    Optional free-text description.

  - `issuer_id: string`

    Tagged ID of the issuer whose tokens this rule accepts.

  - `issuer_name: string or null`

    Issuer's display name at read time.

  - `match: FederationRuleMatch`

    Conditions the verified JWT must satisfy for this rule to apply. All populated matcher fields must pass.

    - `audience: optional string or null`

      Exact match against the `aud` claim (any element if array). When omitted, the JWT's `aud` must still equal Anthropic's expected audience for the issuer; setting this field overrides that default.

      maxLength: 1024

    - `claims: optional map[string] or null`

      Exact-match `{claim: value}` pairs against top-level claims. Only string-valued claims can be matched; use `condition` for non-string claims.

    - `condition: optional string or null`

      CEL expression over claims for logic the structural fields can't express. Must evaluate to a boolean and may reference only the `claims` variable; a constant-true expression (such as `true`) is rejected with 400.

      maxLength: 4096

    - `subject_prefix: optional string or null`

      Match the verified JWT `sub` claim. Exact match unless the value ends with `*`, in which case it is a prefix match. Example: `repo:my-org/my-repo:ref:refs/heads/main`.

      maxLength: 1024

  - `name: string`

    Admin-chosen slug identifier.

  - `oauth_scope: string`

    Space-separated OAuth scopes granted on the minted token.

  - `target: ServiceAccountTarget`

    What this rule targets. Check `type` before reading the other fields. Tokens minted via a rule whose target `type` is `service_account` act as that service account.

    - `type: "service_account"`

    - `service_account_id: string`

      Tagged ID of the service account to mint tokens for.

    - `service_account_name: optional string or null`

      Service account's display name at read time. Ignored on writes.

  - `token_lifetime_seconds: number`

    Lifetime in seconds of access tokens minted via this rule. Minted tokens are capped at `max(60, min(this value, 2 × remaining assertion validity))` seconds.

  - `updated_at: string`

    When this rule was last updated.

    format: date-time

  - `updated_by_actor_id: string or null`

    Tagged ID (`user_`/`svac_`) of the actor that last updated this rule.

  - `workspace_id: string or null`

    Legacy single-workspace binding. Prefer `workspace_ids` and the `/federation_rules/{federation_rule_id}/workspaces` sub-resource for managing workspace enablement.

  - `workspace_ids: array of string`

    Tagged IDs of the workspaces this rule is enabled for. May be empty for older rules that only carry the legacy `workspace_id` binding. Ignored at exchange time when `applies_to_all_workspaces` is true (the list may still be non-empty).

#### Example

```bash
curl https://api.anthropic.com/v1/organizations/federation_rules/$FEDERATION_RULE_ID \
    -H 'anthropic-version: 2026-10-21' \
    -H "Authorization: Bearer $ANTHROPIC_API_KEY"
```

##### Response (200)

```json
{
  "id": "fdrl_01SDCCSbTxrXDpWc1phhtcfK",
  "applies_to_all_workspaces": true,
  "archived_at": "2019-12-27T18:11:19.117Z",
  "archived_by_actor_id": "archived_by_actor_id",
  "attributes": {
    "foo": "string"
  },
  "created_at": "2024-10-30T23:58:27.427722Z",
  "created_by_actor_id": "created_by_actor_id",
  "description": "description",
  "issuer_id": "issuer_id",
  "issuer_name": "issuer_name",
  "match": {
    "audience": "audience",
    "claims": {
      "foo": "string"
    },
    "condition": "condition",
    "subject_prefix": "subject_prefix"
  },
  "name": "prod-deploy-pipeline",
  "oauth_scope": "oauth_scope",
  "target": {
    "service_account_id": "svac_01SDCCSbTxrXDpWc1phhtcfK",
    "type": "service_account",
    "service_account_name": "service_account_name"
  },
  "token_lifetime_seconds": 0,
  "type": "federation_rule",
  "updated_at": "2024-10-30T23:58:27.427722Z",
  "updated_by_actor_id": "updated_by_actor_id",
  "workspace_id": "workspace_id",
  "workspace_ids": [
    "string"
  ]
}
```

### Update Federation Rule

**POST** `/v1/organizations/federation_rules/{federation_rule_id}`

**Requires an OAuth access token with the `org:admin` scope**, from `ant auth login --scope org:admin` or a workload identity federation rule; Admin API keys are not accepted. See [Manage WIF with the Admin API](https://platform.claude.com/docs/en/manage-claude/wif-admin-api?sdk=http).

Partially update a federation rule.

`issuer_id` is immutable. `match` and `target` are replaced as whole
objects when set. Referenced service accounts and workspaces must exist
in your organization; invalid references are rejected with a 400 error.
Archived rules cannot be updated; this returns 400. Create a new rule
instead. Rules on well-known shared issuers (GitHub Actions, GitLab,
Buildkite, Terraform Cloud, Google) must constrain tenant identity via
an identity-bearing claim, a tenant-pinning subject prefix (such as
`repo:YOUR_ORG/...`), or a CEL condition referencing one of those
identity claims (e.g. `claims.repository_owner`). On these issuers the
requirement is re-checked on every update; if an existing rule's stored
match does not yet constrain tenant identity, any update (even a rename
or description change) must also supply a conforming `match` in the same
request. With an OAuth token, you can
manage rules whose `oauth_scope` is `workspace:developer` or
`workspace:inference`. For other scopes, you may need a Console session. See
[Permissions and
constraints](https://platform.claude.com/docs/en/manage-claude/wif-admin-api?sdk=http#permissions-and-constraints).

#### Path parameters

- `federation_rule_id: string`

  ID of the federation rule to update.

#### Headers

- `"anthropic-version": optional string`

  The version of the Claude API you want to use.

  Read more about versioning and our version history [here](https://platform.claude.com/docs/en/api/versioning?sdk=http).

#### Body parameters

- `applies_to_all_workspaces: optional boolean or null`

  When true, enables this rule for every workspace in the org (including workspaces created later). Setting `false` is rejected with 400 if no workspace would remain enabled; a rule with only a legacy `workspace_id` binding continues to mint.

- `attributes: optional map[string] or null`

  Replaces the CEL expressions `{name: expr}` extracting named values from claims. Send null to clear them. Not yet supported; any non-empty value is rejected with 400.

- `description: optional string or null`

  Replaces the description. Omit to leave unchanged; send `null` to clear (the field is stored as an empty string).

  maxLength: 2000

- `match: optional FederationRuleMatch or null`

  Replaces the entire match object. All populated matcher fields must pass.

  - `audience: optional string or null`

    Exact match against the `aud` claim (any element if array). When omitted, the JWT's `aud` must still equal Anthropic's expected audience for the issuer; setting this field overrides that default.

    maxLength: 1024

  - `claims: optional map[string] or null`

    Exact-match `{claim: value}` pairs against top-level claims. Only string-valued claims can be matched; use `condition` for non-string claims.

  - `condition: optional string or null`

    CEL expression over claims for logic the structural fields can't express. Must evaluate to a boolean and may reference only the `claims` variable; a constant-true expression (such as `true`) is rejected with 400.

    maxLength: 4096

  - `subject_prefix: optional string or null`

    Match the verified JWT `sub` claim. Exact match unless the value ends with `*`, in which case it is a prefix match. Example: `repo:my-org/my-repo:ref:refs/heads/main`.

    maxLength: 1024

- `name: optional string or null`

  Replaces the slug identifier (lowercase, digits, hyphens). Unique within the organization; a duplicate name returns 409.

  minLength: 1, maxLength: 255

- `oauth_scope: optional string or null`

  Replaces the space-separated OAuth scopes granted on minted tokens. With an OAuth token, you can set `workspace:developer` or `workspace:inference`. To set other scopes, such as `org:admin`, you may need a Console session. See [Permissions and constraints](https://platform.claude.com/docs/en/manage-claude/wif-admin-api?sdk=http#permissions-and-constraints).

  minLength: 1

- `target: optional ServiceAccountTarget or null`

  Replaces the entire target object. Currently always a `service_account` target.

  - `type: "service_account"`

  - `service_account_id: string`

    Tagged ID of the service account to mint tokens for.

  - `service_account_name: optional string or null`

    Service account's display name at read time. Ignored on writes.

- `token_lifetime_seconds: optional number or null`

  Replaces the lifetime in seconds for access tokens minted via this rule (60-86400). Minted tokens are capped at `max(60, min(this value, 2 × remaining assertion validity))` seconds.

  minimum: 60, maximum: 86400

- `workspace_id: optional string or null`

  Replaces the existing single workspace enablement (the previous one is removed). Rejected with 400 if the rule is enabled for more than one workspace; use the `/federation_rules/{federation_rule_id}/workspaces` sub-resource instead.

#### Returns

- `FederationRule object`

  Authorization rule binding an external OIDC identity to Anthropic.

  Evaluates the match conditions and mints an OAuth access token for the
  resolved target, scoped to a single workspace where the rule is enabled
  (chosen by the caller at exchange time when the rule is enabled for more
  than one). For rules enabled via `workspace_ids` or
  `applies_to_all_workspaces`, the target service account must be a member
  of that workspace (it is implicitly a member of the default workspace);
  rules carrying only the legacy `workspace_id` binding do not enforce
  this.

  - `type: "federation_rule"`

    default: federation_rule

  - `id: string`

    Tagged ID of the federation rule.

  - `applies_to_all_workspaces: boolean`

    When true, this rule is enabled for every workspace in the org (including ones created after the rule). `workspace_ids` is ignored at exchange time.

  - `archived_at: string or null`

    If set, this rule is archived and rejects token exchange.

    format: date-time

  - `archived_by_actor_id: string or null`

    Tagged ID (`user_`/`svac_`) of the actor that archived this rule.

  - `attributes: map[string] or null`

    CEL expressions extracting named values from claims. Not yet supported; always null.

  - `created_at: string`

    When this rule was created.

    format: date-time

  - `created_by_actor_id: string or null`

    Tagged ID (`user_`/`svac_`) of the actor that created this rule.

  - `description: string or null`

    Optional free-text description.

  - `issuer_id: string`

    Tagged ID of the issuer whose tokens this rule accepts.

  - `issuer_name: string or null`

    Issuer's display name at read time.

  - `match: FederationRuleMatch`

    Conditions the verified JWT must satisfy for this rule to apply. All populated matcher fields must pass.

    - `audience: optional string or null`

      Exact match against the `aud` claim (any element if array). When omitted, the JWT's `aud` must still equal Anthropic's expected audience for the issuer; setting this field overrides that default.

      maxLength: 1024

    - `claims: optional map[string] or null`

      Exact-match `{claim: value}` pairs against top-level claims. Only string-valued claims can be matched; use `condition` for non-string claims.

    - `condition: optional string or null`

      CEL expression over claims for logic the structural fields can't express. Must evaluate to a boolean and may reference only the `claims` variable; a constant-true expression (such as `true`) is rejected with 400.

      maxLength: 4096

    - `subject_prefix: optional string or null`

      Match the verified JWT `sub` claim. Exact match unless the value ends with `*`, in which case it is a prefix match. Example: `repo:my-org/my-repo:ref:refs/heads/main`.

      maxLength: 1024

  - `name: string`

    Admin-chosen slug identifier.

  - `oauth_scope: string`

    Space-separated OAuth scopes granted on the minted token.

  - `target: ServiceAccountTarget`

    What this rule targets. Check `type` before reading the other fields. Tokens minted via a rule whose target `type` is `service_account` act as that service account.

    - `type: "service_account"`

    - `service_account_id: string`

      Tagged ID of the service account to mint tokens for.

    - `service_account_name: optional string or null`

      Service account's display name at read time. Ignored on writes.

  - `token_lifetime_seconds: number`

    Lifetime in seconds of access tokens minted via this rule. Minted tokens are capped at `max(60, min(this value, 2 × remaining assertion validity))` seconds.

  - `updated_at: string`

    When this rule was last updated.

    format: date-time

  - `updated_by_actor_id: string or null`

    Tagged ID (`user_`/`svac_`) of the actor that last updated this rule.

  - `workspace_id: string or null`

    Legacy single-workspace binding. Prefer `workspace_ids` and the `/federation_rules/{federation_rule_id}/workspaces` sub-resource for managing workspace enablement.

  - `workspace_ids: array of string`

    Tagged IDs of the workspaces this rule is enabled for. May be empty for older rules that only carry the legacy `workspace_id` binding. Ignored at exchange time when `applies_to_all_workspaces` is true (the list may still be non-empty).

#### Errors

Any method can also return the general [HTTP errors](https://platform.claude.com/docs/en/api/errors?sdk=http).

Each code below is the value of `error.details.error_code` in the response body.

- `sandbox_egress_restricted` (HTTP status 403)

  The request came from a Claude sandbox with restricted network access, which is not allowed to make this request. Send it from outside the sandbox, or from a sandbox with unrestricted network access.

#### Example

```bash
curl https://api.anthropic.com/v1/organizations/federation_rules/$FEDERATION_RULE_ID \
    -H 'Content-Type: application/json' \
    -H 'anthropic-version: 2026-10-21' \
    -H "Authorization: Bearer $ANTHROPIC_API_KEY" \
    -d '{}'
```

##### Response (200)

```json
{
  "id": "fdrl_01SDCCSbTxrXDpWc1phhtcfK",
  "applies_to_all_workspaces": true,
  "archived_at": "2019-12-27T18:11:19.117Z",
  "archived_by_actor_id": "archived_by_actor_id",
  "attributes": {
    "foo": "string"
  },
  "created_at": "2024-10-30T23:58:27.427722Z",
  "created_by_actor_id": "created_by_actor_id",
  "description": "description",
  "issuer_id": "issuer_id",
  "issuer_name": "issuer_name",
  "match": {
    "audience": "audience",
    "claims": {
      "foo": "string"
    },
    "condition": "condition",
    "subject_prefix": "subject_prefix"
  },
  "name": "prod-deploy-pipeline",
  "oauth_scope": "oauth_scope",
  "target": {
    "service_account_id": "svac_01SDCCSbTxrXDpWc1phhtcfK",
    "type": "service_account",
    "service_account_name": "service_account_name"
  },
  "token_lifetime_seconds": 0,
  "type": "federation_rule",
  "updated_at": "2024-10-30T23:58:27.427722Z",
  "updated_by_actor_id": "updated_by_actor_id",
  "workspace_id": "workspace_id",
  "workspace_ids": [
    "string"
  ]
}
```

### Archive Federation Rule

**POST** `/v1/organizations/federation_rules/{federation_rule_id}/archive`

**Requires an OAuth access token with the `org:admin` scope**, from `ant auth login --scope org:admin` or a workload identity federation rule; Admin API keys are not accepted. See [Manage WIF with the Admin API](https://platform.claude.com/docs/en/manage-claude/wif-admin-api?sdk=http).

Archive a federation rule.

Token exchange through this rule stops immediately. Idempotent;
re-archiving returns the rule with its original `archived_at`. Archiving
clears the rule's workspace targeting (`workspace_id` and
`workspace_ids` are emptied). Tokens already minted before archive
remain valid until they expire. With an OAuth token, you can
manage rules whose `oauth_scope` is `workspace:developer` or
`workspace:inference`. For other scopes, you may need a Console session. See
[Permissions and
constraints](https://platform.claude.com/docs/en/manage-claude/wif-admin-api?sdk=http#permissions-and-constraints).

#### Path parameters

- `federation_rule_id: string`

  ID of the federation rule to archive.

#### Headers

- `"anthropic-version": optional string`

  The version of the Claude API you want to use.

  Read more about versioning and our version history [here](https://platform.claude.com/docs/en/api/versioning?sdk=http).

#### Returns

- `FederationRule object`

  Authorization rule binding an external OIDC identity to Anthropic.

  Evaluates the match conditions and mints an OAuth access token for the
  resolved target, scoped to a single workspace where the rule is enabled
  (chosen by the caller at exchange time when the rule is enabled for more
  than one). For rules enabled via `workspace_ids` or
  `applies_to_all_workspaces`, the target service account must be a member
  of that workspace (it is implicitly a member of the default workspace);
  rules carrying only the legacy `workspace_id` binding do not enforce
  this.

  - `type: "federation_rule"`

    default: federation_rule

  - `id: string`

    Tagged ID of the federation rule.

  - `applies_to_all_workspaces: boolean`

    When true, this rule is enabled for every workspace in the org (including ones created after the rule). `workspace_ids` is ignored at exchange time.

  - `archived_at: string or null`

    If set, this rule is archived and rejects token exchange.

    format: date-time

  - `archived_by_actor_id: string or null`

    Tagged ID (`user_`/`svac_`) of the actor that archived this rule.

  - `attributes: map[string] or null`

    CEL expressions extracting named values from claims. Not yet supported; always null.

  - `created_at: string`

    When this rule was created.

    format: date-time

  - `created_by_actor_id: string or null`

    Tagged ID (`user_`/`svac_`) of the actor that created this rule.

  - `description: string or null`

    Optional free-text description.

  - `issuer_id: string`

    Tagged ID of the issuer whose tokens this rule accepts.

  - `issuer_name: string or null`

    Issuer's display name at read time.

  - `match: FederationRuleMatch`

    Conditions the verified JWT must satisfy for this rule to apply. All populated matcher fields must pass.

    - `audience: optional string or null`

      Exact match against the `aud` claim (any element if array). When omitted, the JWT's `aud` must still equal Anthropic's expected audience for the issuer; setting this field overrides that default.

      maxLength: 1024

    - `claims: optional map[string] or null`

      Exact-match `{claim: value}` pairs against top-level claims. Only string-valued claims can be matched; use `condition` for non-string claims.

    - `condition: optional string or null`

      CEL expression over claims for logic the structural fields can't express. Must evaluate to a boolean and may reference only the `claims` variable; a constant-true expression (such as `true`) is rejected with 400.

      maxLength: 4096

    - `subject_prefix: optional string or null`

      Match the verified JWT `sub` claim. Exact match unless the value ends with `*`, in which case it is a prefix match. Example: `repo:my-org/my-repo:ref:refs/heads/main`.

      maxLength: 1024

  - `name: string`

    Admin-chosen slug identifier.

  - `oauth_scope: string`

    Space-separated OAuth scopes granted on the minted token.

  - `target: ServiceAccountTarget`

    What this rule targets. Check `type` before reading the other fields. Tokens minted via a rule whose target `type` is `service_account` act as that service account.

    - `type: "service_account"`

    - `service_account_id: string`

      Tagged ID of the service account to mint tokens for.

    - `service_account_name: optional string or null`

      Service account's display name at read time. Ignored on writes.

  - `token_lifetime_seconds: number`

    Lifetime in seconds of access tokens minted via this rule. Minted tokens are capped at `max(60, min(this value, 2 × remaining assertion validity))` seconds.

  - `updated_at: string`

    When this rule was last updated.

    format: date-time

  - `updated_by_actor_id: string or null`

    Tagged ID (`user_`/`svac_`) of the actor that last updated this rule.

  - `workspace_id: string or null`

    Legacy single-workspace binding. Prefer `workspace_ids` and the `/federation_rules/{federation_rule_id}/workspaces` sub-resource for managing workspace enablement.

  - `workspace_ids: array of string`

    Tagged IDs of the workspaces this rule is enabled for. May be empty for older rules that only carry the legacy `workspace_id` binding. Ignored at exchange time when `applies_to_all_workspaces` is true (the list may still be non-empty).

#### Errors

Any method can also return the general [HTTP errors](https://platform.claude.com/docs/en/api/errors?sdk=http).

Each code below is the value of `error.details.error_code` in the response body.

- `sandbox_egress_restricted` (HTTP status 403)

  The request came from a Claude sandbox with restricted network access, which is not allowed to make this request. Send it from outside the sandbox, or from a sandbox with unrestricted network access.

#### Example

```bash
curl https://api.anthropic.com/v1/organizations/federation_rules/$FEDERATION_RULE_ID/archive \
    -X POST \
    -H 'Content-Length: 0' \
    -H 'anthropic-version: 2026-10-21' \
    -H "Authorization: Bearer $ANTHROPIC_API_KEY"
```

##### Response (200)

```json
{
  "id": "fdrl_01SDCCSbTxrXDpWc1phhtcfK",
  "applies_to_all_workspaces": true,
  "archived_at": "2019-12-27T18:11:19.117Z",
  "archived_by_actor_id": "archived_by_actor_id",
  "attributes": {
    "foo": "string"
  },
  "created_at": "2024-10-30T23:58:27.427722Z",
  "created_by_actor_id": "created_by_actor_id",
  "description": "description",
  "issuer_id": "issuer_id",
  "issuer_name": "issuer_name",
  "match": {
    "audience": "audience",
    "claims": {
      "foo": "string"
    },
    "condition": "condition",
    "subject_prefix": "subject_prefix"
  },
  "name": "prod-deploy-pipeline",
  "oauth_scope": "oauth_scope",
  "target": {
    "service_account_id": "svac_01SDCCSbTxrXDpWc1phhtcfK",
    "type": "service_account",
    "service_account_name": "service_account_name"
  },
  "token_lifetime_seconds": 0,
  "type": "federation_rule",
  "updated_at": "2024-10-30T23:58:27.427722Z",
  "updated_by_actor_id": "updated_by_actor_id",
  "workspace_id": "workspace_id",
  "workspace_ids": [
    "string"
  ]
}
```

## Federation › Rules › Workspaces

### Add Federation Rule Workspace

**POST** `/v1/organizations/federation_rules/{federation_rule_id}/workspaces`

**Requires an OAuth access token with the `org:admin` scope**, from `ant auth login --scope org:admin` or a workload identity federation rule; Admin API keys are not accepted. See [Manage WIF with the Admin API](https://platform.claude.com/docs/en/manage-claude/wif-admin-api?sdk=http).

Enable a federation rule for a workspace.

Idempotent; re-enabling returns the existing enablement. The rule and
workspace must both belong to your organization. Membership of the
rule's target service account in this workspace is not checked at
enablement: token exchange into this workspace is rejected unless the
target is a member (it is implicitly a member of the default workspace).
Archived rules are rejected with 400. With an OAuth token, you can
manage rules whose `oauth_scope` is `workspace:developer` or
`workspace:inference`. For other scopes, you may need a Console session. See
[Permissions and
constraints](https://platform.claude.com/docs/en/manage-claude/wif-admin-api?sdk=http#permissions-and-constraints).

#### Path parameters

- `federation_rule_id: string`

  ID of the federation rule.

#### Headers

- `"anthropic-version": optional string`

  The version of the Claude API you want to use.

  Read more about versioning and our version history [here](https://platform.claude.com/docs/en/api/versioning?sdk=http).

#### Body parameters

- `workspace_id: string`

  Tagged ID of the workspace to enable this rule for.

#### Returns

- `FederationRuleWorkspace object`

  - `type: "federation_rule_workspace"`

    default: federation_rule_workspace

  - `created_at: string`

    When this workspace was enabled for the rule.

    format: date-time

  - `created_by_actor_id: string or null`

    Tagged ID (`user_...` or `svac_...`) of the actor that enabled this workspace for the rule, if known.

  - `federation_rule_id: string`

    Tagged ID of the federation rule.

  - `workspace_id: string`

    Tagged ID of the workspace this rule is enabled for.

  - `workspace_name: string or null`

    Workspace display name. Populated when listing; null in the enable response.

#### Errors

Any method can also return the general [HTTP errors](https://platform.claude.com/docs/en/api/errors?sdk=http).

Each code below is the value of `error.details.error_code` in the response body.

- `sandbox_egress_restricted` (HTTP status 403)

  The request came from a Claude sandbox with restricted network access, which is not allowed to make this request. Send it from outside the sandbox, or from a sandbox with unrestricted network access.

#### Example

```bash
curl https://api.anthropic.com/v1/organizations/federation_rules/$FEDERATION_RULE_ID/workspaces \
    -H 'Content-Type: application/json' \
    -H 'anthropic-version: 2026-10-21' \
    -H "Authorization: Bearer $ANTHROPIC_API_KEY" \
    -d '{
          "workspace_id": "wrkspc_01AbCdEfGhJkLmNpQrStUvWx"
        }'
```

##### Response (200)

```json
{
  "created_at": "2024-10-30T23:58:27.427722Z",
  "created_by_actor_id": "created_by_actor_id",
  "federation_rule_id": "federation_rule_id",
  "type": "federation_rule_workspace",
  "workspace_id": "workspace_id",
  "workspace_name": "workspace_name"
}
```

### List Federation Rule Workspaces

**GET** `/v1/organizations/federation_rules/{federation_rule_id}/workspaces`

**Requires an OAuth access token with the `org:admin` scope**, from `ant auth login --scope org:admin` or a workload identity federation rule; Admin API keys are not accepted. See [Manage WIF with the Admin API](https://platform.claude.com/docs/en/manage-claude/wif-admin-api?sdk=http).

List workspaces where this federation rule is enabled.

Returns all workspace enablements in a single response; the `limit` and
`page` parameters are accepted but have no effect, and `next_page` is
always `null`. Returns explicit per-workspace enablements only; for
rules with `applies_to_all_workspaces` or a legacy single
`workspace_id`, check those fields on the rule itself.

#### Path parameters

- `federation_rule_id: string`

  ID of the federation rule.

#### Query parameters

- `limit: optional number`

  Number of results per page.

  default: 20, minimum: 1, maximum: 100

- `page: optional string`

  Opaque cursor from a previous response's `next_page`.

#### Headers

- `"anthropic-version": optional string`

  The version of the Claude API you want to use.

  Read more about versioning and our version history [here](https://platform.claude.com/docs/en/api/versioning?sdk=http).

#### Returns

- `data: array of FederationRuleWorkspace`

  - `type: "federation_rule_workspace"`

    default: federation_rule_workspace

  - `created_at: string`

    When this workspace was enabled for the rule.

    format: date-time

  - `created_by_actor_id: string or null`

    Tagged ID (`user_...` or `svac_...`) of the actor that enabled this workspace for the rule, if known.

  - `federation_rule_id: string`

    Tagged ID of the federation rule.

  - `workspace_id: string`

    Tagged ID of the workspace this rule is enabled for.

  - `workspace_name: string or null`

    Workspace display name. Populated when listing; null in the enable response.

- `next_page: string or null`

  Opaque cursor for the next page; null when there are no more results.

#### Example

```bash
curl https://api.anthropic.com/v1/organizations/federation_rules/$FEDERATION_RULE_ID/workspaces \
    -H 'anthropic-version: 2026-10-21' \
    -H "Authorization: Bearer $ANTHROPIC_API_KEY"
```

##### Response (200)

```json
{
  "data": [
    {
      "created_at": "2024-10-30T23:58:27.427722Z",
      "created_by_actor_id": "created_by_actor_id",
      "federation_rule_id": "federation_rule_id",
      "type": "federation_rule_workspace",
      "workspace_id": "workspace_id",
      "workspace_name": "workspace_name"
    }
  ],
  "next_page": "next_page"
}
```

### Remove Federation Rule Workspace

**DELETE** `/v1/organizations/federation_rules/{federation_rule_id}/workspaces/{workspace_id}`

**Requires an OAuth access token with the `org:admin` scope**, from `ant auth login --scope org:admin` or a workload identity federation rule; Admin API keys are not accepted. See [Manage WIF with the Admin API](https://platform.claude.com/docs/en/manage-claude/wif-admin-api?sdk=http).

Disable a federation rule for a workspace.

Idempotent; succeeds even if the enablement was already removed. With an
OAuth token, you can manage rules whose `oauth_scope` is
`workspace:developer` or `workspace:inference`. For other scopes, you may
need a Console session. See [Permissions and
constraints](https://platform.claude.com/docs/en/manage-claude/wif-admin-api?sdk=http#permissions-and-constraints).

#### Path parameters

- `federation_rule_id: string`

  ID of the federation rule.

- `workspace_id: string`

  ID of the workspace to disable for.

#### Headers

- `"anthropic-version": optional string`

  The version of the Claude API you want to use.

  Read more about versioning and our version history [here](https://platform.claude.com/docs/en/api/versioning?sdk=http).

#### Returns

- `type: "federation_rule_workspace_deleted"`

  default: federation_rule_workspace_deleted

- `federation_rule_id: string`

  Tagged ID of the federation rule.

- `workspace_id: string`

  Tagged ID of the workspace named in the delete request. Removal is idempotent.

#### Errors

Any method can also return the general [HTTP errors](https://platform.claude.com/docs/en/api/errors?sdk=http).

Each code below is the value of `error.details.error_code` in the response body.

- `sandbox_egress_restricted` (HTTP status 403)

  The request came from a Claude sandbox with restricted network access, which is not allowed to make this request. Send it from outside the sandbox, or from a sandbox with unrestricted network access.

#### Example

```bash
curl https://api.anthropic.com/v1/organizations/federation_rules/$FEDERATION_RULE_ID/workspaces/$WORKSPACE_ID \
    -X DELETE \
    -H 'anthropic-version: 2026-10-21' \
    -H "Authorization: Bearer $ANTHROPIC_API_KEY"
```

##### Response (200)

```json
{
  "federation_rule_id": "federation_rule_id",
  "type": "federation_rule_workspace_deleted",
  "workspace_id": "workspace_id"
}
```