---
title: Get Activity Summaries
url: https://platform.claude.com/docs/en/api/organization/analytics/summaries/list
---

# Get Activity Summaries

**GET** `/v1/organizations/analytics/summaries`

Get organization-wide activity summaries for a date range.

Returns one entry per day from `starting_date` (inclusive) to `ending_date`
(exclusive) in `data`, the same `data` / `next_page` envelope as the other
analytics list endpoints; the series is currently returned in full, so
`next_page` is always null.
Data is typically available with a 1-day lag and may be revised by a few
percent over the following days: when `ending_date` is omitted it
defaults to the most recent available day + 1, so the last entry covers
the most recent available day. The series can be scoped to an RBAC group
via `filter[]=rbac_group_id:{id}`. Available to organizations on a Claude
Enterprise plan. Requires an API key with the `read:analytics` scope.

## Query parameters

- `starting_date: string`

  UTC date in YYYY-MM-DD format. Start of the date range (inclusive). Data is typically available with a 1-day lag (varies by query; the error for a too-recent date names the latest available day) and may be revised by a few percent over the following days. No earlier than 2026-01-01.

  format: date

- `ending_date: optional string`

  UTC date in YYYY-MM-DD format. End of the date range (exclusive). Data is typically available with a 1-day lag, so this can be at most today — which is also the default when omitted, making the last entry cover the most recent available day. Data may be revised by a few percent over the following days. The range may span at most 366 days.

  format: date

- `"filter[]": optional array of string`

  Filters as `dimension:value`. Only `rbac_group_id` is supported (e.g. `filter[]=rbac_group_id:{id}`); repeat the param to OR across groups. Scopes the whole day series to members of the matching group(s), re-aggregated from member-level activity — org-wide seat/invite fields and the adoption rates derived from them are null on scoped rows. `rbac_group_id` accepts the tagged id (`rbac_group_...`, as emitted in responses and by the spend-limits API) or a bare group UUID, and matches users who held the group at any point during each UTC day (time-of-usage attribution). At most 100 entries.

  maxItems: 100

- `limit: optional number`

  Number of results per page (1-1000, default 100). The day series (at most 366 entries) is currently returned in full in a single page, so `limit` does not yet shorten it.

  minimum: 1, maximum: 1000

- `page: optional string`

  Opaque cursor from a previous response's `next_page` field. `next_page` is currently always null, so there is never a cursor to send.

## Headers

- `"anthropic-version": optional string`

  The version of the Claude API you want to use.

  Read more about versioning and our version history [here](https://platform.claude.com/docs/en/api/versioning?sdk=http).

## Returns

- `data: array of AnalyticsSingleDayActivitySummary`

  One entry per day in the requested range, ascending by date.

  - `assigned_seat_count: number or null`

    Number of seats currently assigned to members. Null when the response is scoped to an RBAC group — seat assignment is org-wide and has no per-group analogue.

  - `cowork_daily_active_user_count: number`

    Number of users with Cowork activity on the requested day

  - `cowork_monthly_active_user_count: number`

    Number of users with Cowork activity in the 30-day rolling window

  - `cowork_weekly_active_user_count: number`

    Number of users with Cowork activity in the 7-day rolling window

  - `daily_active_user_count: number`

    Number of users with token consumption on the requested day

  - `daily_adoption_rate: number or null`

    Percentage of assigned seats with activity on the requested day (`DAU / assigned_seat_count * 100`). Null when the response is scoped to an RBAC group.

  - `ending_at: string`

    End of the aggregation period (exclusive), UTC midnight in RFC 3339 format (e.g. `2026-01-16T00:00:00Z`).

    format: date-time

  - `monthly_active_user_count: number`

    Number of users with token consumption in the 30-day rolling window

  - `monthly_adoption_rate: number or null`

    Percentage of assigned seats with activity in the 30-day rolling window (`MAU / assigned_seat_count * 100`). Null when the response is scoped to an RBAC group.

  - `pending_invite_count: number or null`

    Number of pending invitations to join the organization. Null when the response is scoped to an RBAC group.

  - `starting_at: string`

    Start of the aggregation period (inclusive), UTC midnight in RFC 3339 format (e.g. `2026-01-15T00:00:00Z`).

    format: date-time

  - `weekly_active_user_count: number`

    Number of users with token consumption in the 7-day rolling window

  - `weekly_adoption_rate: number or null`

    Percentage of assigned seats with activity in the 7-day rolling window (`WAU / assigned_seat_count * 100`). Null when the response is scoped to an RBAC group.

  - `chat_cowork_unified_daily_active_user_count: optional number or null`

    Number of users with activity in Chat and Cowork unified on the requested day. Omitted from the response where Chat and Cowork unified is not available.

  - `chat_cowork_unified_monthly_active_user_count: optional number or null`

    Number of users with activity in Chat and Cowork unified in the 28-day rolling window (30 days when the request filters by `rbac_group_id`). Omitted from the response where Chat and Cowork unified is not available.

  - `chat_cowork_unified_weekly_active_user_count: optional number or null`

    Number of users with activity in Chat and Cowork unified in the 7-day rolling window. Omitted from the response where Chat and Cowork unified is not available.

  - `chat_daily_active_user_count: optional number or null`

    Number of users with claude.ai (chat) activity on the requested day. Omitted from the response while the per-product breakdown is not enabled for this organization.

  - `chat_monthly_active_user_count: optional number or null`

    Number of users with claude.ai (chat) activity in the 30-day rolling window. Omitted from the response while the per-product breakdown is not enabled for this organization.

  - `chat_weekly_active_user_count: optional number or null`

    Number of users with claude.ai (chat) activity in the 7-day rolling window. Omitted from the response while the per-product breakdown is not enabled for this organization.

  - `claude_code_daily_active_user_count: optional number or null`

    Number of users with Claude Code activity on the requested day. Omitted from the response while the per-product breakdown is not enabled for this organization.

  - `claude_code_monthly_active_user_count: optional number or null`

    Number of users with Claude Code activity in the 30-day rolling window. Omitted from the response while the per-product breakdown is not enabled for this organization.

  - `claude_code_weekly_active_user_count: optional number or null`

    Number of users with Claude Code activity in the 7-day rolling window. Omitted from the response while the per-product breakdown is not enabled for this organization.

  - `claude_design_daily_active_user_count: optional number or null`

    Number of users with Claude Design activity on the requested day. Omitted from the response while the per-product breakdown is not enabled for this organization.

  - `claude_design_monthly_active_user_count: optional number or null`

    Number of users with Claude Design activity in the 30-day rolling window. Omitted from the response while the per-product breakdown is not enabled for this organization.

  - `claude_design_weekly_active_user_count: optional number or null`

    Number of users with Claude Design activity in the 7-day rolling window. Omitted from the response while the per-product breakdown is not enabled for this organization.

  - `claude_tag_daily_active_user_count: optional number or null`

    Number of Slack users active in Claude Tag on the requested day. Counts distinct Slack users, including users who have not linked a Claude account, so it can exceed `daily_active_user_count` and `assigned_seat_count`. Null on a day with no measured value, when Claude Tag data cannot be read for the request, and when the response is scoped to an RBAC group, because an unlinked user belongs to no group. Omitted from the response on deployments that do not offer Claude Tag reporting.

  - `claude_tag_monthly_active_user_count: optional number or null`

    Number of Slack users active in Claude Tag in the 28-day rolling window. Counts distinct Slack users, including users who have not linked a Claude account, so it can exceed `daily_active_user_count` and `assigned_seat_count`. Null on a day with no measured value, when Claude Tag data cannot be read for the request, and when the response is scoped to an RBAC group, because an unlinked user belongs to no group. Omitted from the response on deployments that do not offer Claude Tag reporting.

  - `claude_tag_weekly_active_user_count: optional number or null`

    Number of Slack users active in Claude Tag in the 7-day rolling window. Counts distinct Slack users, including users who have not linked a Claude account, so it can exceed `daily_active_user_count` and `assigned_seat_count`. Null on a day with no measured value, when Claude Tag data cannot be read for the request, and when the response is scoped to an RBAC group, because an unlinked user belongs to no group. Omitted from the response on deployments that do not offer Claude Tag reporting.

  - `office_agent_daily_active_user_count: optional number or null`

    Number of users with Claude in Office activity on the requested day. Omitted from the response while the per-product breakdown is not enabled for this organization.

  - `office_agent_monthly_active_user_count: optional number or null`

    Number of users with Claude in Office activity in the 30-day rolling window. Omitted from the response while the per-product breakdown is not enabled for this organization.

  - `office_agent_weekly_active_user_count: optional number or null`

    Number of users with Claude in Office activity in the 7-day rolling window. Omitted from the response while the per-product breakdown is not enabled for this organization.

  - `science_daily_active_user_count: optional number or null`

    Number of users with Claude Science activity on the requested day. Omitted from the response while the per-product breakdown is not enabled for this organization.

  - `science_entitled_user_count: optional number or null`

    Number of users with a Claude Science seat entitlement (per-seat RBAC) at the time of the daily snapshot. The funnel top; independent of the org-level Claude Science toggle. Null when the response is scoped to an RBAC group — entitlement is org-wide and has no per-group analogue. Omitted from the response while the per-product breakdown is not enabled for this organization.

  - `science_monthly_active_user_count: optional number or null`

    Number of users with Claude Science activity in the 30-day rolling window. Omitted from the response while the per-product breakdown is not enabled for this organization.

  - `science_weekly_active_user_count: optional number or null`

    Number of users with Claude Science activity in the 7-day rolling window. Omitted from the response while the per-product breakdown is not enabled for this organization.

- `next_page: string or null`

  Opaque cursor for the next page, or null if no more results. Currently always null: the day series is returned in full.

## Example

```bash
curl -G https://api.anthropic.com/v1/organizations/analytics/summaries \
    -H 'anthropic-version: 2026-10-21' \
    -H "Authorization: Bearer $ANTHROPIC_API_KEY" \
    -d 'starting_date=2026-09-01'
```

### Response (200)

```json
{
  "data": [
    {
      "assigned_seat_count": 0,
      "cowork_daily_active_user_count": 0,
      "cowork_monthly_active_user_count": 0,
      "cowork_weekly_active_user_count": 0,
      "daily_active_user_count": 0,
      "daily_adoption_rate": 0,
      "ending_at": "2019-12-27T18:11:19.117Z",
      "monthly_active_user_count": 0,
      "monthly_adoption_rate": 0,
      "pending_invite_count": 0,
      "starting_at": "2019-12-27T18:11:19.117Z",
      "weekly_active_user_count": 0,
      "weekly_adoption_rate": 0,
      "chat_cowork_unified_daily_active_user_count": 0,
      "chat_cowork_unified_monthly_active_user_count": 0,
      "chat_cowork_unified_weekly_active_user_count": 0,
      "chat_daily_active_user_count": 0,
      "chat_monthly_active_user_count": 0,
      "chat_weekly_active_user_count": 0,
      "claude_code_daily_active_user_count": 0,
      "claude_code_monthly_active_user_count": 0,
      "claude_code_weekly_active_user_count": 0,
      "claude_design_daily_active_user_count": 0,
      "claude_design_monthly_active_user_count": 0,
      "claude_design_weekly_active_user_count": 0,
      "claude_tag_daily_active_user_count": 0,
      "claude_tag_monthly_active_user_count": 0,
      "claude_tag_weekly_active_user_count": 0,
      "office_agent_daily_active_user_count": 0,
      "office_agent_monthly_active_user_count": 0,
      "office_agent_weekly_active_user_count": 0,
      "science_daily_active_user_count": 0,
      "science_entitled_user_count": 0,
      "science_monthly_active_user_count": 0,
      "science_weekly_active_user_count": 0
    }
  ],
  "next_page": "next_page"
}
```