---
title: Get Artifact Activity
url: https://platform.claude.com/docs/en/api/organization/analytics/artifacts/list
---

# Get Artifact Activity

**GET** `/v1/organizations/analytics/artifacts`

Get artifact-creation activity for a given day, broken out by MIME type.

Returns the full (`artifact_type`, `is_shared`) cube for the organization;
`next_page` is null except for grouped queries, which paginate. The cube
can be broken out per product, per member, or per RBAC group via
`group_by[]`, and scoped via `filter[]`. Requires an API key with the
`read:analytics` scope.

## Query parameters

- `date: string`

  UTC date in YYYY-MM-DD format. The day to get artifact activity for. Data is typically available with a 1-day lag (varies by query; the error for a too-recent date names the latest available day) and may be revised by a few percent over the following days. No earlier than 2026-01-01.

  format: date

- `"filter[]": optional array of string`

  Filters as `dimension:value`, e.g. `filter[]=rbac_group_id:{id}`. Repeat the param for OR within a dimension and across dimensions for AND. Supported dimensions on this endpoint: `artifact_type`, `is_shared`, `product`, `rbac_group_id`, `user_id`. Value forms: `artifact_type` is a canonical artifact MIME type (e.g. `text/markdown`) or `other`; `is_shared` is `true` or `false`; `product` is `chat_cowork_unified`, `chat`, `claude_code`, or `cowork` (the surfaces that create artifacts); `rbac_group_id` takes the tagged id (`rbac_group_...`, as emitted in responses and by the spend-limits API) or a bare group UUID, and matches users who held the group at any point during each covered UTC day (time-of-usage attribution); `user_id` takes a tagged user id (`user_...`), as emitted in responses. An unsupported dimension returns 400. At most 100 entries. `chat_cowork_unified` is accepted as a `product` value only where Chat and Cowork unified is available.

  maxItems: 100

- `"group_by[]": optional array of AnalyticsArtifactGroupBy`

  Dimensions to break results out by: `product`, `user_id` and/or `rbac_group_id`. The ungrouped artifact-type cube is finite and returned in full; grouped queries multiply the cube and paginate via `next_page`. `product` takes the values `chat_cowork_unified`, `chat`, `claude_code`, or `cowork` (the surfaces that create artifacts). `rbac_group_id` attributes a user to every group they held at any point during the requested UTC day, so grouped rows are not an exclusive partition. At most 100 entries.

  maxItems: 100

  - `"product"`

  - `"rbac_group_id"`

  - `"user_id"`

- `limit: optional number`

  Maximum rows to return (1-1000, default 100). The ungrouped artifact-type cube is finite and returned in full; `limit` is the page size only when `group_by[]` multiplies the cube.

  minimum: 1, maximum: 1000

- `page: optional string`

  Opaque cursor from a previous response's `next_page` field. Only valid with `group_by[]` — the ungrouped cube is never paginated.

## Headers

- `"anthropic-version": optional string`

  The version of the Claude API you want to use.

  Read more about versioning and our version history [here](https://platform.claude.com/docs/en/api/versioning?sdk=http).

## Returns

- `data: array of AnalyticsArtifactActivity`

  - `artifact_type: string`

    Canonical artifact MIME type (e.g. `text/markdown`, `application/vnd.ant.react`, `image/svg+xml`), or `other`. Claude Code and Cowork artifacts report as `text/html`.

  - `artifacts_created_count: number`

    Number of artifacts created in this bucket on the requested day

  - `distinct_user_count: number`

    Number of distinct users who created artifacts in this bucket on the requested day

  - `is_shared: boolean`

    Whether the artifacts in this bucket have ever been shared (a Claude Code / Cowork artifact is shared once anyone beyond its creator may open it: named members, the whole organization, or anyone with the link).

  - `published_artifacts_created_count: number`

    Number of those artifacts that have been published (for Claude Code / Cowork artifacts: open to anyone with the link); never exceeds `artifacts_created_count`

  - `product: optional string or null`

    Product that produced this row's activity: one of `chat`, `claude_code`, `cowork`, `office_agent`, or `chat_cowork_unified` (Chat and Cowork unified). These are the canonical Cost & Usage product names; an `office_agent` row's per-surface breakdown is in its `office_metrics`. On `/plugins` only `cowork`, `claude_code` and `chat_cowork_unified` occur (the only surfaces with plugin attribution); on `/artifacts` only `chat`, `claude_code`, `cowork` and `chat_cowork_unified` occur (the surfaces that create artifacts); `/apps/chat/projects` does not support the product dimension (a `product` entry in `group_by[]` or `filter[]` there is rejected). Present only when the request grouped by `product`.

  - `rbac_group_id: optional string or null`

    Tagged RBAC group identifier (`rbac_group_...`), matching the spend-limits API spelling. Present only when the request grouped by `rbac_group_id`.

  - `rbac_group_name: optional string or null`

    Resolved RBAC group display name, alongside `rbac_group_id` when name resolution is available. Null if the group has been deleted or its name could not be resolved; `rbac_group_id` remains the stable key.

  - `user_id: optional string or null`

    Tagged user identifier (e.g. `user_...`). Present only when the request grouped by `user_id`.

- `next_page: string or null`

  Cursor for the next page of a grouped query; always null for the ungrouped artifact-type cube, which is returned in full.

## Example

```bash
curl -G https://api.anthropic.com/v1/organizations/analytics/artifacts \
    -H 'anthropic-version: 2026-10-21' \
    -H "Authorization: Bearer $ANTHROPIC_API_KEY" \
    -d 'date=2026-09-01'
```

### Response (200)

```json
{
  "data": [
    {
      "artifact_type": "artifact_type",
      "artifacts_created_count": 0,
      "distinct_user_count": 0,
      "is_shared": true,
      "published_artifacts_created_count": 0,
      "product": "product",
      "rbac_group_id": "rbac_group_id",
      "rbac_group_name": "rbac_group_name",
      "user_id": "user_id"
    }
  ],
  "next_page": "next_page"
}
```