---
title: Get Chat Project Usage
url: https://platform.claude.com/docs/en/api/organization/analytics/apps/chat/projects/list
---

# Get Chat Project Usage

**GET** `/v1/organizations/analytics/apps/chat/projects`

Get per-project activity for a given day, with cursor-based pagination.

Returns activity metrics for each project in the organization, sorted by
project ID. Use `group_by[]` to break projects out per member or per RBAC
group, and `filter[]` to scope results; the parameter descriptions list the
supported dimensions. Available to organizations on a Claude Enterprise
plan. Requires an API key with the `read:analytics` scope.

## Query parameters

- `date: optional string`

  UTC date in YYYY-MM-DD format. The day to get project activity for. Data is typically available with a 1-day lag (varies by query; the error for a too-recent date names the latest available day) and may be revised by a few percent over the following days. No earlier than 2026-01-01.

  format: date

- `ending_date: optional string`

  UTC date in YYYY-MM-DD format. End of the date range (exclusive); only valid with `starting_date`. Data is typically available with a 1-day lag (varies by query; the error for a too-recent date names the latest available day), so this can be at most today — which is also the default when omitted, resolved once when the first page is served and reused for the rest of the pagination sequence. At most 366 days after `starting_date`.

  format: date

- `"filter[]": optional array of string`

  Filters as `dimension:value`, e.g. `filter[]=rbac_group_id:{id}`. Repeat the param for OR within a dimension and across dimensions for AND. Supported dimensions on this endpoint: `project_id`, `rbac_group_id`, `user_id`. Value forms: `project_id` takes a tagged project id (`claude_proj_...`); `rbac_group_id` takes the tagged id (`rbac_group_...`, as emitted in responses and by the spend-limits API) or a bare group UUID, and matches users who held the group at any point during each covered UTC day (time-of-usage attribution); `user_id` takes a tagged user id (`user_...`), as emitted in responses. An unsupported dimension returns 400. At most 100 entries.

  maxItems: 100

- `"group_by[]": optional array of AnalyticsProjectGroupBy`

  Dimensions to break results out by (e.g. `group_by[]=user_id`). Supported on this endpoint: `rbac_group_id`, `user_id`. Grouped rows carry the requested dimension values as additional fields and paginate like ungrouped responses via `next_page`; an unsupported dimension returns 400. `rbac_group_id` attributes a user to every group they held at any point during each covered UTC day, so grouped rows are not an exclusive partition and can sum above org-level totals. At most 100 entries.

  maxItems: 100

  - `"rbac_group_id"`

  - `"user_id"`

- `limit: optional number`

  Number of results per page (1-1000, default 100).

  minimum: 1, maximum: 1000

- `order: optional AnalyticsOrder`

  Sort direction: `asc` or `desc`. Defaults to `asc` for the endpoint's sort column and to `desc` when `order_by` names a metric (a top-N ranking). Applies to `order_by`, or to the endpoint's default sort field when `order_by` is omitted.

  - `"asc"`

  - `"desc"`

- `order_by: optional string`

  Sort field. Supported on this endpoint: `project_id`. An unsupported value returns 400. The default is `project_id`. Sending it, or `order` without `order_by`, returns 400 if the request also has `group_by[]` or a filter on `rbac_group_id` or `user_id`.

- `page: optional string`

  Opaque cursor from a previous response's `next_page` field.

- `starting_date: optional string`

  UTC date in YYYY-MM-DD format. Start of a date range (inclusive). Enables rollup mode: one row per entity aggregated over the whole range — addable counters are summed across days, and a distinct count is never summed where summing could double-count (a field's range value is recomputed exactly over the window, approximate with typical error under 2%, null, or — for the creation-event counts, whose per-day values cannot overlap — a per-day sum that is itself exact; each field's own description says which). Use either `date` or `starting_date`, not both. Data is typically available with a 1-day lag (varies by query; the error for a too-recent date names the latest available day) and may be revised by a few percent over the following days. No earlier than 2026-01-01.

  format: date

## Headers

- `"anthropic-version": optional string`

  The version of the Claude API you want to use.

  Read more about versioning and our version history [here](https://platform.claude.com/docs/en/api/versioning?sdk=http).

## Returns

- `data: array of AnalyticsProjectActivity`

  - `created_at: string or null`

    Project creation timestamp in RFC 3339 format. Null if the project was deleted before attribution was recorded.

    format: date-time

  - `created_by: AnalyticsUser or null`

    User who created the project. Null if the project was deleted before attribution was recorded, or if the creator's account no longer exists.

    - `type: "user"`

      Object type. Always `user`.

      default: user

    - `id: string`

      Tagged user identifier (e.g. `user_...`)

    - `email_address: string`

      Email address of the user

  - `distinct_conversation_count: number or null`

    Number of distinct conversations in the project. Null on aggregated rows where a distinct count cannot be computed.

  - `distinct_user_count: number`

    Number of distinct users who used the project on the requested day, or, in date-range mode, over the requested window — recomputed as an exact distinct count over the window, never a sum of per-day values.

  - `message_count: number`

    Number of messages sent in the project on the requested day

  - `project_id: string`

    Tagged project identifier (e.g. `claude_proj_...`)

  - `project_name: string`

    Name of the project

  - `rbac_group_id: optional string or null`

    Tagged RBAC group identifier (`rbac_group_...`), matching the spend-limits API spelling. Present only when the request grouped by `rbac_group_id`.

  - `rbac_group_name: optional string or null`

    Resolved RBAC group display name, alongside `rbac_group_id` when name resolution is available. Null if the group has been deleted or its name could not be resolved; `rbac_group_id` remains the stable key.

  - `user_id: optional string or null`

    Tagged user identifier (e.g. `user_...`). Present only when the request grouped by `user_id`.

- `next_page: string or null`

  Opaque cursor for the next page, or null if no more results

## Example

```bash
curl https://api.anthropic.com/v1/organizations/analytics/apps/chat/projects \
    -H 'anthropic-version: 2026-10-21' \
    -H "Authorization: Bearer $ANTHROPIC_API_KEY"
```

### Response (200)

```json
{
  "data": [
    {
      "created_at": "2019-12-27T18:11:19.117Z",
      "created_by": {
        "id": "id",
        "email_address": "email_address",
        "type": "user"
      },
      "distinct_conversation_count": 0,
      "distinct_user_count": 0,
      "message_count": 0,
      "project_id": "project_id",
      "project_name": "project_name",
      "rbac_group_id": "rbac_group_id",
      "rbac_group_name": "rbac_group_name",
      "user_id": "user_id"
    }
  ],
  "next_page": "next_page"
}
```