---
title: Get Compliance Settings
url: https://platform.claude.com/docs/en/api/organization/compliance_settings/retrieve
---

# Get Compliance Settings

**GET** `/v1/organizations/compliance_settings`

Retrieve your organization's Compliance Settings.

Compliance Settings is a singleton resource: there is exactly one per
organization, addressed without an identifier. The `state` field reflects
whether the Compliance API is enabled. An organization with a parent
organization reads the state inherited from the parent's configuration, or
`enabled` if the Compliance API is on for that organization by itself.

## Headers

- `"anthropic-version": optional string`

  The version of the Claude API you want to use.

  Read more about versioning and our version history [here](https://platform.claude.com/docs/en/api/versioning?sdk=http).

## Returns

- `OrganizationComplianceSettings object`

  - `type: "compliance_settings"`

    default: compliance_settings

  - `state: ComplianceSettingsState`

    Whether the Compliance API is enabled for this organization.

    - `ComplianceSettingsStateEnabled object`

      - `type: "enabled"`

        default: enabled

    - `ComplianceSettingsStateDisabled object`

      - `type: "disabled"`

        default: disabled

## Example

```bash
curl https://api.anthropic.com/v1/organizations/compliance_settings \
    -H 'anthropic-version: 2026-10-21' \
    -H "Authorization: Bearer $ANTHROPIC_API_KEY"
```

### Response (200)

```json
{
  "state": {
    "type": "enabled"
  },
  "type": "compliance_settings"
}
```

## Example (Claude Platform on AWS)

```bash
curl https://aws-external-anthropic.$AWS_REGION.api.aws/v1/organizations/compliance_settings \
    -H 'anthropic-version: 2026-10-21' \
    --aws-sigv4 "aws:amz:$AWS_REGION:aws-external-anthropic" \
    --user "$AWS_ACCESS_KEY_ID:$AWS_SECRET_ACCESS_KEY" \
    -H "x-amz-security-token: $AWS_SESSION_TOKEN" \
    -H "anthropic-workspace-id: $ANTHROPIC_AWS_WORKSPACE_ID"
```