---
title: Get Connector Usage
url: https://platform.claude.com/docs/en/api/organization/analytics/connectors/list
---

# Get Connector Usage

**GET** `/v1/organizations/analytics/connectors`

Get per-connector usage for a given day, with cursor-based pagination.

Returns connector usage metrics for the organization, sorted by connector
name. Connector names are normalized from their various sources — for
example, "Atlassian MCP server" and "mcp-atlassian" both appear as
"atlassian". Use `group_by[]` to break usage out per member, per RBAC
group, or per product surface, and `filter[]` to scope results; the
parameter descriptions list the supported dimensions. Available to
organizations on a Claude Enterprise plan. Requires an API key with the
`read:analytics` scope.

## Query parameters

- `date: optional string`

  UTC date in YYYY-MM-DD format. The day to get connector usage for. Data is typically available with a 1-day lag (varies by query; the error for a too-recent date names the latest available day) and may be revised by a few percent over the following days. No earlier than 2026-01-01.

  format: date

- `ending_date: optional string`

  UTC date in YYYY-MM-DD format. End of the date range (exclusive); only valid with `starting_date`. Data is typically available with a 1-day lag (varies by query; the error for a too-recent date names the latest available day), so this can be at most today — which is also the default when omitted, resolved once when the first page is served and reused for the rest of the pagination sequence. At most 366 days after `starting_date`.

  format: date

- `"filter[]": optional array of string`

  Filters as `dimension:value`, e.g. `filter[]=rbac_group_id:{id}`. Repeat the param for OR within a dimension and across dimensions for AND. Supported dimensions on this endpoint: `connector_name`, `product`, `rbac_group_id`, `user_id`. Value forms: `connector_name` matches case-insensitively, a display name such as 'GitHub MCP' also matches its normalized stored form ('github'), and for rows whose `connector_name` is an opaque connector id the connector's display name (`connector_display_name`) also matches; `product` is one of `chat_cowork_unified`, `chat`, `claude_code`, `cowork`, or `office_agent`; `rbac_group_id` takes the tagged id (`rbac_group_...`, as emitted in responses and by the spend-limits API) or a bare group UUID, and matches users who held the group at any point during each covered UTC day (time-of-usage attribution); `user_id` takes a tagged user id (`user_...`), as emitted in responses. An unsupported dimension returns 400. At most 100 entries. `chat_cowork_unified` is accepted as a `product` value only where Chat and Cowork unified is available.

  maxItems: 100

- `"group_by[]": optional array of AnalyticsConnectorGroupBy`

  Dimensions to break results out by (e.g. `group_by[]=user_id`). Supported on this endpoint: `product`, `rbac_group_id`, `user_id`. Grouped rows carry the requested dimension values as additional fields and paginate like ungrouped responses via `next_page`; an unsupported dimension returns 400. `rbac_group_id` attributes a user to every group they held at any point during each covered UTC day, so grouped rows are not an exclusive partition and can sum above org-level totals. At most 100 entries.

  maxItems: 100

  - `"product"`

  - `"rbac_group_id"`

  - `"user_id"`

- `limit: optional number`

  Number of results per page (1-1000, default 100).

  minimum: 1, maximum: 1000

- `order: optional AnalyticsOrder`

  Sort direction: `asc` or `desc`. Defaults to `asc` for the endpoint's sort column and to `desc` when `order_by` names a metric (a top-N ranking). Applies to `order_by`, or to the endpoint's default sort field when `order_by` is omitted.

  - `"asc"`

  - `"desc"`

- `order_by: optional string`

  Sort field. Supported on this endpoint: `connector_name`, `distinct_user_count`, `read_call_count`, `unclassified_call_count`, `write_call_count`. An unsupported value returns 400. The default is `connector_name`. Sending it, or `order` without `order_by`, returns 400 if the request also has `group_by[]` or a filter on `product`, `rbac_group_id`, or `user_id`. `read_call_count`, `write_call_count`, and `unclassified_call_count` return 400 when the requested dates include a day before 2026-05-29.

- `page: optional string`

  Opaque cursor from a previous response's `next_page` field.

- `starting_date: optional string`

  UTC date in YYYY-MM-DD format. Start of a date range (inclusive). Enables rollup mode: one row per entity aggregated over the whole range — addable counters are summed across days, and a distinct count is never summed where summing could double-count (a field's range value is recomputed exactly over the window, approximate with typical error under 2%, null, or — for the creation-event counts, whose per-day values cannot overlap — a per-day sum that is itself exact; each field's own description says which). Use either `date` or `starting_date`, not both. Data is typically available with a 1-day lag (varies by query; the error for a too-recent date names the latest available day) and may be revised by a few percent over the following days. No earlier than 2026-01-01.

  format: date

## Headers

- `"anthropic-version": optional string`

  The version of the Claude API you want to use.

  Read more about versioning and our version history [here](https://platform.claude.com/docs/en/api/versioning?sdk=http).

## Returns

- `data: array of AnalyticsConnectorActivity`

  - `chat_metrics: AnalyticsConnectorChatMetrics`

    Claude.ai activity metrics for a single connector on a given day.

    - `distinct_conversation_connector_used_count: number or null`

      Number of distinct conversations in which the connector was used. Approximate (typical error <2%) in date-range mode. Null on aggregated rows where a distinct count cannot be computed.

  - `claude_code_metrics: AnalyticsConnectorClaudeCodeMetrics`

    Claude Code activity metrics for a single connector on a given day.

    - `distinct_session_connector_used_count: number or null`

      Number of distinct Claude Code sessions in which the connector was used. Approximate (typical error <2%) in date-range mode. Null on aggregated rows where a distinct count cannot be computed.

  - `connector_display_name: string or null`

    Human-readable display name for rows whose `connector_name` is an opaque connector id rather than a readable name, resolved at request time from the organization's connectors (including connectors that have since been removed). `connector_name` remains the row's stable key for sorting and pagination, and `filter[]=connector_name:{value}` also matches these rows by display name. Display names are not unique, and the same connector's claude.ai usage can appear under a separate row with a readable `connector_name`. Null when `connector_name` is already a readable name, when the id cannot be resolved to one of the organization's connectors, or when display-name resolution is not enabled for this organization.

  - `connector_name: string`

    Name of the connector. Some rows carry an opaque connector id here instead of a readable name; `connector_display_name` holds the resolved name for those rows.

  - `cowork_metrics: AnalyticsConnectorCoworkMetrics`

    Cowork activity metrics for a single connector on a given day.

    - `distinct_session_connector_used_count: number or null`

      Number of distinct Cowork sessions in which the connector was used. Approximate (typical error <2%) in date-range mode. Null on aggregated rows where a distinct count cannot be computed.

  - `distinct_user_count: number`

    Number of distinct users who used the connector on the requested day, or, in date-range mode, over the requested window — recomputed as an exact distinct count over the window, never a sum of per-day values.

  - `individual_auth_distinct_user_count: number or null`

    Number of distinct users whose use of this connector on the requested day ran on their own individual credential, connected through their own consent flow. Companion bucket to `managed_auth_distinct_user_count`, which carries the measurement, attribution, and null rules. Users whose requests used no stored credential count in neither bucket.

  - `managed_auth_distinct_user_count: number or null`

    Number of distinct users whose use of this connector on the requested day ran on Enterprise Managed Auth (an organization-managed credential provisioned through the organization's identity provider), read from the token record each request used. Null, never 0, when managed-auth reporting is not enabled for the organization, the value cannot be attributed to the row, no credentialed requests and no managed-token mint events (a managed credential being provisioned for a user's use of the connector) were observed that day, or the day predates 2026-07-01, the first day the backing data exists (forward-only data, no backfill). When credentialed requests or mint events were observed and attributed, both managed-auth fields populate, reporting 0 for a bucket with no users; the two counts are independent, not a partition — a user whose requests that day used both kinds of credential counts in both. Mint events carry user but not surface attribution, so they count as observed auth activity on `user_id` and `rbac_group_id` cuts — attributed to the user the credential was provisioned for — but never on a cut that references `product` (group or filter). Date-range rollup mode (`starting_date`/`ending_date`) computes both fields exactly over the window — distinct users with at least one qualifying day — when the whole window starts on or after 2026-07-01, with the null-versus-0 and mint-event rules applying with the window in place of the day; a range starting earlier reports every managed-auth field as null, never a partial-window value.

  - `office_metrics: AnalyticsConnectorOfficeMetrics`

    Office Agent activity metrics for a single connector on a given day, broken out by Office product.

    - `excel: AnalyticsConnectorOfficeProductMetrics`

      Office Agent activity metrics for a single connector on a given day within one Office product.

      - `distinct_session_connector_used_count: number or null`

        Number of distinct Office Agent sessions in which the connector was used. Approximate (typical error <2%) in date-range mode. Null on aggregated rows where a distinct count cannot be computed.

    - `outlook: AnalyticsConnectorOfficeProductMetrics`

      Office Agent activity metrics for a single connector on a given day within one Office product.

    - `powerpoint: AnalyticsConnectorOfficeProductMetrics`

      Office Agent activity metrics for a single connector on a given day within one Office product.

    - `word: AnalyticsConnectorOfficeProductMetrics`

      Office Agent activity metrics for a single connector on a given day within one Office product.

  - `read_call_count: number or null`

    Number of connector tool calls on the requested day whose trusted read-only annotation marked them read-only. Call count, not distinct users. Every call recorded on a classified surface lands in exactly one of `read_call_count`, `write_call_count`, or `unclassified_call_count`, so the three sum to the day's classified calls. Classification is forward-only per surface: claude.ai from 2026-06-01, Claude Code from 2026-05-30, Claude in Office from 2026-05-29, Cowork from 2026-06-02 (Cowork clients predating annotation forwarding land in `unclassified_call_count`). Null, never 0, when the value cannot be stated: the read/write split is not enabled for this organization, or the day predates 2026-05-29. For a date-range total, sum the per-day values, but treat a window that extends before 2026-05-29 as null rather than summing only its covered days — date-range rollup mode (`starting_date`/`ending_date`) applies both rules server-side.

  - `unclassified_call_count: number or null`

    Number of connector tool calls on the requested day with no trusted read-only annotation — the annotation is optional in the MCP spec and is discarded when connector access controls are active, so unclassified calls are common. This field shows how much of the day's classified activity the read/write split actually covers. Call count, not distinct users. One of the three call-classification buckets; see `read_call_count` for the per-surface data-start dates, null conditions, and date-range guidance.

  - `write_call_count: number or null`

    Number of connector tool calls on the requested day whose trusted read-only annotation marked them not read-only. Call count, not distinct users. One of the three call-classification buckets; see `read_call_count` for the per-surface data-start dates, null conditions, and date-range guidance.

  - `chat_cowork_unified_metrics: optional AnalyticsConnectorChatCoworkUnifiedMetrics or null`

    Connector use recorded while members had Chat and Cowork unified (Cowork's features inside claude.ai chat) turned on, split into chat conversations and Cowork sessions. A count is null in date-range mode where it cannot be computed. Omitted from the response where Chat and Cowork unified is not available.

    - `chat: AnalyticsConnectorChatCoworkUnifiedChatMetrics`

      A connector's use in chat conversations recorded while members had
      Chat and Cowork unified turned on.

      - `distinct_conversation_connector_used_count: number or null`

        Same measure as `chat_metrics.distinct_conversation_connector_used_count`, for activity recorded while members had Chat and Cowork unified turned on. Approximate (typical error <2%) in date-range mode. Null on aggregated rows where a distinct count cannot be computed.

    - `sessions: AnalyticsConnectorChatCoworkUnifiedSessionsMetrics`

      A connector's use in Cowork sessions recorded while members had
      Chat and Cowork unified turned on.

      - `distinct_session_connector_used_count: number or null`

        Same measure as `cowork_metrics.distinct_session_connector_used_count`, for activity recorded while members had Chat and Cowork unified turned on. Approximate (typical error <2%) in date-range mode. Null on aggregated rows where a distinct count cannot be computed.

  - `product: optional string or null`

    Product that produced this row's activity: one of `chat`, `claude_code`, `cowork`, `office_agent`, or `chat_cowork_unified` (Chat and Cowork unified). These are the canonical Cost & Usage product names; an `office_agent` row's per-surface breakdown is in its `office_metrics`. On `/plugins` only `cowork`, `claude_code` and `chat_cowork_unified` occur (the only surfaces with plugin attribution); on `/artifacts` only `chat`, `claude_code`, `cowork` and `chat_cowork_unified` occur (the surfaces that create artifacts); `/apps/chat/projects` does not support the product dimension (a `product` entry in `group_by[]` or `filter[]` there is rejected). Present only when the request grouped by `product`.

  - `rbac_group_id: optional string or null`

    Tagged RBAC group identifier (`rbac_group_...`), matching the spend-limits API spelling. Present only when the request grouped by `rbac_group_id`.

  - `rbac_group_name: optional string or null`

    Resolved RBAC group display name, alongside `rbac_group_id` when name resolution is available. Null if the group has been deleted or its name could not be resolved; `rbac_group_id` remains the stable key.

  - `user_id: optional string or null`

    Tagged user identifier (e.g. `user_...`). Present only when the request grouped by `user_id`.

- `next_page: string or null`

  Opaque cursor for the next page, or null if no more results

## Example

```bash
curl https://api.anthropic.com/v1/organizations/analytics/connectors \
    -H 'anthropic-version: 2026-10-21' \
    -H "Authorization: Bearer $ANTHROPIC_API_KEY"
```

### Response (200)

```json
{
  "data": [
    {
      "chat_metrics": {
        "distinct_conversation_connector_used_count": 0
      },
      "claude_code_metrics": {
        "distinct_session_connector_used_count": 0
      },
      "connector_display_name": "connector_display_name",
      "connector_name": "connector_name",
      "cowork_metrics": {
        "distinct_session_connector_used_count": 0
      },
      "distinct_user_count": 0,
      "individual_auth_distinct_user_count": 0,
      "managed_auth_distinct_user_count": 0,
      "office_metrics": {
        "excel": {
          "distinct_session_connector_used_count": 0
        },
        "outlook": {
          "distinct_session_connector_used_count": 0
        },
        "powerpoint": {
          "distinct_session_connector_used_count": 0
        },
        "word": {
          "distinct_session_connector_used_count": 0
        }
      },
      "read_call_count": 0,
      "unclassified_call_count": 0,
      "write_call_count": 0,
      "chat_cowork_unified_metrics": {
        "chat": {
          "distinct_conversation_connector_used_count": 0
        },
        "sessions": {
          "distinct_session_connector_used_count": 0
        }
      },
      "product": "product",
      "rbac_group_id": "rbac_group_id",
      "rbac_group_name": "rbac_group_name",
      "user_id": "user_id"
    }
  ],
  "next_page": "next_page"
}
```