---
title: Get Current Organization
url: https://platform.claude.com/docs/en/api/organization/retrieve
---

# Get Current Organization

**GET** `/v1/organizations/me`

Retrieve information about the organization associated with the authenticated API key.

## Headers

- `"anthropic-version": optional string`

  The version of the Claude API you want to use.

  Read more about versioning and our version history [here](https://platform.claude.com/docs/en/api/versioning?sdk=http).

## Returns

- `OrganizationInfo object`

  - `type: "organization"`

    Object type.

    For Organizations, this is always `"organization"`.

    default: organization

  - `id: string`

    ID of the Organization.

    format: uuid

  - `name: string`

    Name of the Organization.

## Example

```bash
curl https://api.anthropic.com/v1/organizations/me \
    -H 'anthropic-version: 2026-10-21' \
    -H "Authorization: Bearer $ANTHROPIC_API_KEY"
```

### Response (200)

```json
{
  "id": "12345678-1234-5678-1234-567812345678",
  "name": "Organization Name",
  "type": "organization"
}
```