---
title: Get External Key
url: https://platform.claude.com/docs/en/api/organization/external_keys/retrieve
---

# Get External Key

**GET** `/v1/organizations/external_keys/{external_key_id}`

Retrieve a single external key config in the caller's organization by ID.

## Path parameters

- `external_key_id: string`

  ID of the External Key.

  maxLength: 2048

## Headers

- `"anthropic-version": optional string`

  The version of the Claude API you want to use.

  Read more about versioning and our version history [here](https://platform.claude.com/docs/en/api/versioning?sdk=http).

## Returns

- `ExternalKey object`

  CMEK external key config belonging to the caller's organization.

  Configs are organization-scoped. Workspaces attach to a config; once any
  workspace references it, the provider fields become effectively immutable
  (existing encrypted data needs the config for decrypt).

  - `type: "external_key"`

    default: external_key

  - `id: string`

    Identifier of the external key config: a tagged ID prefixed `ekey_`, or, on Claude Platform on AWS, an AWS KMS key's ARN.

  - `attachment: ExternalKeyAttachedAttachment or ExternalKeyUnattachedAttachment`

    Whether any workspace uses this config to encrypt its data — counting live and archived workspaces (an archived workspace's data remains encrypted under the config), excluding deleted ones. Only an attached config is used by the encryption path; an `unattached` config is inert and can be deleted.

    - `ExternalKeyAttachedAttachment object`

      - `type: "attached"`

        default: attached

    - `ExternalKeyUnattachedAttachment object`

      - `type: "unattached"`

        default: unattached

  - `created_at: string`

    format: date-time

  - `display_name: string or null`

    Human-friendly display name. Null if none was set.

  - `geo: string`

    Data residency geo. Selects the region this key is used in.

  - `provider_config: AWSExternalKeyConfig or GCPExternalKeyConfig or AzureExternalKeyConfig`

    KMS provider identity and auth coordinates.

    - `AWSExternalKeyConfig object`

      - `type: "aws"`

      - `kms_arn: string`

        Full ARN of the AWS KMS key. On Claude Platform on AWS, alias ARNs are rejected, and your organization's own key must be a single-Region key.

        maxLength: 2048

      - `region: optional string or null`

        AWS region. Derived from `kms_arn` if omitted.

      - `role_arn: optional string or null`

        **Deprecated**: Leave this field out.

        IAM role ARN. This field is ignored.

    - `GCPExternalKeyConfig object`

      - `type: "gcp"`

      - `key_name: string`

        Full resource name of the Cloud KMS key.

    - `AzureExternalKeyConfig object`

      - `type: "azure"`

      - `key_name: string`

        Name of the key within the vault.

      - `tenant_id: string`

        Azure AD tenant ID.

      - `vault_uri: string`

        Key Vault data-plane URI — `https://{vault-name}.vault.azure.net` or `https://{hsm-name}.managedhsm.azure.net`.

      - `client_id: optional string or null`

        Azure AD application (client) ID. Omit to use Anthropic's multitenant app. Provide only if using a single-tenant app registration in the customer's directory.

  - `updated_at: string`

    format: date-time

  - `user_profile_id: string or null`

    ID of the user profile the key is bound to, or null if the key is not bound to one. A key bound to a user profile can only be attached to a Workspace that has the same user profile. A key that isn't bound can only be attached to a Workspace that has no user profile.

## Example

```bash
curl https://api.anthropic.com/v1/organizations/external_keys/$EXTERNAL_KEY_ID \
    -H 'anthropic-version: 2026-10-21' \
    -H "Authorization: Bearer $ANTHROPIC_API_KEY"
```

### Response (200)

```json
{
  "id": "ekey_01SDCCSbTxrXDpWc1phhtcfK",
  "attachment": {
    "type": "attached"
  },
  "created_at": "2024-10-30T23:58:27.427722Z",
  "display_name": "prod-us-key",
  "geo": "us",
  "provider_config": {
    "kms_arn": "arn:aws:kms:us-east-1:111122223333:key/abcd1234-5678-90ab-cdef-000011112222",
    "type": "aws",
    "region": "us-east-1",
    "role_arn": "arn:aws:iam::111122223333:role/anthropic-cmek"
  },
  "type": "external_key",
  "updated_at": "2024-10-30T23:58:27.427722Z",
  "user_profile_id": "uprof_01SDCCSbTxrXDpWc1phhtcfK"
}
```

## Example (Claude Platform on AWS)

```bash
curl https://aws-external-anthropic.$AWS_REGION.api.aws/v1/organizations/external_keys/$EXTERNAL_KEY_ID \
    -H 'anthropic-version: 2026-10-21' \
    --aws-sigv4 "aws:amz:$AWS_REGION:aws-external-anthropic" \
    --user "$AWS_ACCESS_KEY_ID:$AWS_SECRET_ACCESS_KEY" \
    -H "x-amz-security-token: $AWS_SESSION_TOKEN" \
    -H "anthropic-workspace-id: $ANTHROPIC_AWS_WORKSPACE_ID"
```

## Example (Google Cloud, Anthropic managed)

```bash
curl https://claude.googleapis.com/v1/projects/$ANTHROPIC_GOOGLE_CLOUD_PROJECT/locations/global/claudeOrganization/invoke/v1/organizations/external_keys/$EXTERNAL_KEY_ID \
    -H 'anthropic-version: 2026-10-21' \
    -H "Authorization: Bearer $(gcloud auth application-default print-access-token)"
```