---
title: Get Federation Issuer
url: https://platform.claude.com/docs/en/api/organization/federation/issuers/retrieve
---

# Get Federation Issuer

**GET** `/v1/organizations/federation_issuers/{federation_issuer_id}`

**Requires an OAuth access token with the `org:admin` scope**, from `ant auth login --scope org:admin` or a workload identity federation rule; Admin API keys are not accepted. See [Manage WIF with the Admin API](https://platform.claude.com/docs/en/manage-claude/wif-admin-api?sdk=http).

Retrieve a federation issuer by its ID (`fdis_...`).

## Path parameters

- `federation_issuer_id: string`

  ID of the federation issuer.

## Headers

- `"anthropic-version": optional string`

  The version of the Claude API you want to use.

  Read more about versioning and our version history [here](https://platform.claude.com/docs/en/api/versioning?sdk=http).

## Returns

- `FederationIssuer object`

  Registered external OIDC identity provider.

  Records an external IdP the organization trusts for the RFC 7523
  jwt-bearer grant. The `issuer_url` must match the JWT `iss` claim exactly.

  - `type: "federation_issuer"`

    default: federation_issuer

  - `id: string`

    Tagged ID of the federation issuer.

  - `archived_at: string or null`

    If set, all rules referencing this issuer reject token exchange.

    format: date-time

  - `archived_by_actor_id: string or null`

    Tagged ID (`user_`/`svac_`) of the actor that archived this issuer.

  - `check_jti: boolean`

    Whether the jwt-bearer exchange enforces JTI single-use (replay protection) for tokens from this issuer. Applies only to assertions carrying a `jti` claim; tokens without one are accepted without single-use enforcement.

  - `created_at: string`

    When this issuer was created.

    format: date-time

  - `created_by_actor_id: string or null`

    Tagged ID (`user_`/`svac_`) of the actor that created this issuer.

  - `issuer_url: string`

    The `iss` claim value. Incoming JWTs must match exactly.

  - `jwks: JWKSDiscovery or JWKSExplicitURL or JWKSInline`

    How signing keys are obtained for signature verification.

    - `JWKSDiscovery object`

      JWKS via the issuer's OIDC discovery document.

      - `type: "discovery"`

      - `ca_cert_pem: optional string or null`

        Optional custom CA (PEM) for TLS verification of the JWKS fetch.

        maxLength: 8192

      - `discovery_base: optional string or null`

        Set when the discovery URL differs from `issuer_url`.

    - `JWKSExplicitURL object`

      JWKS fetched from a fixed endpoint.

      - `type: "explicit_url"`

      - `url: string`

        JWKS endpoint.

        minLength: 1

      - `ca_cert_pem: optional string or null`

        Optional custom CA (PEM) for TLS verification of the JWKS fetch.

        maxLength: 8192

    - `JWKSInline object`

      JWKS supplied directly; no network fetch.

      - `type: "inline"`

      - `keys: array of map[unknown]`

        Inline JWK objects.

        minItems: 1

  - `jwks_polling_disabled_at: string or null`

    If set, Anthropic's JWKS poller has paused polling for this issuer after repeated fetch failures. Re-enable by sending `jwks_polling_disabled: false` via the issuer update endpoint (POST) once the upstream JWKS endpoint is fixed. You may need a Console session for this if the issuer backs a rule with any scope other than `workspace:developer` or `workspace:inference`. See [Permissions and constraints](https://platform.claude.com/docs/en/manage-claude/wif-admin-api?sdk=http#permissions-and-constraints).

    format: date-time

  - `max_jwt_lifetime_seconds: number`

    Maximum allowed iat→exp spread for assertions from this issuer (1-176400 seconds, i.e. up to 49h). Assertions must carry both `iat` and `exp`; a missing `iat` is rejected.

  - `name: string`

    Admin-chosen slug identifier.

  - `poll_status: FederationIssuerPollStatus or null`

    Live state of Anthropic's JWKS polling for this issuer. Populated on both single-issuer retrieval and list responses, including archived issuers. Typically null for inline-key issuers (no polling), or when poll status is temporarily unavailable or polling has not started yet.

    - `consecutive_failures: number`

      Consecutive fetch failures since the last success.

    - `last_fetched_at: string or null`

      When the last successful fetch completed.

      format: date-time

    - `next_poll_at: string or null`

      When the next fetch is scheduled. Null if paused.

      format: date-time

  - `updated_at: string`

    When this issuer was last updated.

    format: date-time

  - `updated_by_actor_id: string or null`

    Tagged ID (`user_`/`svac_`) of the actor that last updated this issuer.

## Example

```bash
curl https://api.anthropic.com/v1/organizations/federation_issuers/$FEDERATION_ISSUER_ID \
    -H 'anthropic-version: 2026-10-21' \
    -H "Authorization: Bearer $ANTHROPIC_API_KEY"
```

### Response (200)

```json
{
  "id": "fdis_01SDCCSbTxrXDpWc1phhtcfK",
  "archived_at": "2019-12-27T18:11:19.117Z",
  "archived_by_actor_id": "archived_by_actor_id",
  "check_jti": true,
  "created_at": "2024-10-30T23:58:27.427722Z",
  "created_by_actor_id": "created_by_actor_id",
  "issuer_url": "https://token.actions.githubusercontent.com",
  "jwks": {
    "type": "discovery",
    "ca_cert_pem": "ca_cert_pem",
    "discovery_base": "discovery_base"
  },
  "jwks_polling_disabled_at": "2019-12-27T18:11:19.117Z",
  "max_jwt_lifetime_seconds": 0,
  "name": "github-actions",
  "poll_status": {
    "consecutive_failures": 0,
    "last_fetched_at": "2019-12-27T18:11:19.117Z",
    "next_poll_at": "2019-12-27T18:11:19.117Z"
  },
  "type": "federation_issuer",
  "updated_at": "2024-10-30T23:58:27.427722Z",
  "updated_by_actor_id": "updated_by_actor_id"
}
```