---
title: Get Federation Rule
url: https://platform.claude.com/docs/en/api/organization/federation/rules/retrieve
---

# Get Federation Rule

**GET** `/v1/organizations/federation_rules/{federation_rule_id}`

**Requires an OAuth access token with the `org:admin` scope**, from `ant auth login --scope org:admin` or a workload identity federation rule; Admin API keys are not accepted. See [Manage WIF with the Admin API](https://platform.claude.com/docs/en/manage-claude/wif-admin-api?sdk=http).

Retrieve a federation rule by its ID (`fdrl_...`).

## Path parameters

- `federation_rule_id: string`

  ID of the federation rule.

## Headers

- `"anthropic-version": optional string`

  The version of the Claude API you want to use.

  Read more about versioning and our version history [here](https://platform.claude.com/docs/en/api/versioning?sdk=http).

## Returns

- `FederationRule object`

  Authorization rule binding an external OIDC identity to Anthropic.

  Evaluates the match conditions and mints an OAuth access token for the
  resolved target, scoped to a single workspace where the rule is enabled
  (chosen by the caller at exchange time when the rule is enabled for more
  than one). For rules enabled via `workspace_ids` or
  `applies_to_all_workspaces`, the target service account must be a member
  of that workspace (it is implicitly a member of the default workspace);
  rules carrying only the legacy `workspace_id` binding do not enforce
  this.

  - `type: "federation_rule"`

    default: federation_rule

  - `id: string`

    Tagged ID of the federation rule.

  - `applies_to_all_workspaces: boolean`

    When true, this rule is enabled for every workspace in the org (including ones created after the rule). `workspace_ids` is ignored at exchange time.

  - `archived_at: string or null`

    If set, this rule is archived and rejects token exchange.

    format: date-time

  - `archived_by_actor_id: string or null`

    Tagged ID (`user_`/`svac_`) of the actor that archived this rule.

  - `attributes: map[string] or null`

    CEL expressions extracting named values from claims. Not yet supported; always null.

  - `created_at: string`

    When this rule was created.

    format: date-time

  - `created_by_actor_id: string or null`

    Tagged ID (`user_`/`svac_`) of the actor that created this rule.

  - `description: string or null`

    Optional free-text description.

  - `issuer_id: string`

    Tagged ID of the issuer whose tokens this rule accepts.

  - `issuer_name: string or null`

    Issuer's display name at read time.

  - `match: FederationRuleMatch`

    Conditions the verified JWT must satisfy for this rule to apply. All populated matcher fields must pass.

    - `audience: optional string or null`

      Exact match against the `aud` claim (any element if array). When omitted, the JWT's `aud` must still equal Anthropic's expected audience for the issuer; setting this field overrides that default.

      maxLength: 1024

    - `claims: optional map[string] or null`

      Exact-match `{claim: value}` pairs against top-level claims. Only string-valued claims can be matched; use `condition` for non-string claims.

    - `condition: optional string or null`

      CEL expression over claims for logic the structural fields can't express. Must evaluate to a boolean and may reference only the `claims` variable; a constant-true expression (such as `true`) is rejected with 400.

      maxLength: 4096

    - `subject_prefix: optional string or null`

      Match the verified JWT `sub` claim. Exact match unless the value ends with `*`, in which case it is a prefix match. Example: `repo:my-org/my-repo:ref:refs/heads/main`.

      maxLength: 1024

  - `name: string`

    Admin-chosen slug identifier.

  - `oauth_scope: string`

    Space-separated OAuth scopes granted on the minted token.

  - `target: ServiceAccountTarget`

    What this rule targets. Check `type` before reading the other fields. Tokens minted via a rule whose target `type` is `service_account` act as that service account.

    - `type: "service_account"`

    - `service_account_id: string`

      Tagged ID of the service account to mint tokens for.

    - `service_account_name: optional string or null`

      Service account's display name at read time. Ignored on writes.

  - `token_lifetime_seconds: number`

    Lifetime in seconds of access tokens minted via this rule. Minted tokens are capped at `max(60, min(this value, 2 × remaining assertion validity))` seconds.

  - `updated_at: string`

    When this rule was last updated.

    format: date-time

  - `updated_by_actor_id: string or null`

    Tagged ID (`user_`/`svac_`) of the actor that last updated this rule.

  - `workspace_id: string or null`

    Legacy single-workspace binding. Prefer `workspace_ids` and the `/federation_rules/{federation_rule_id}/workspaces` sub-resource for managing workspace enablement.

  - `workspace_ids: array of string`

    Tagged IDs of the workspaces this rule is enabled for. May be empty for older rules that only carry the legacy `workspace_id` binding. Ignored at exchange time when `applies_to_all_workspaces` is true (the list may still be non-empty).

## Example

```bash
curl https://api.anthropic.com/v1/organizations/federation_rules/$FEDERATION_RULE_ID \
    -H 'anthropic-version: 2026-10-21' \
    -H "Authorization: Bearer $ANTHROPIC_API_KEY"
```

### Response (200)

```json
{
  "id": "fdrl_01SDCCSbTxrXDpWc1phhtcfK",
  "applies_to_all_workspaces": true,
  "archived_at": "2019-12-27T18:11:19.117Z",
  "archived_by_actor_id": "archived_by_actor_id",
  "attributes": {
    "foo": "string"
  },
  "created_at": "2024-10-30T23:58:27.427722Z",
  "created_by_actor_id": "created_by_actor_id",
  "description": "description",
  "issuer_id": "issuer_id",
  "issuer_name": "issuer_name",
  "match": {
    "audience": "audience",
    "claims": {
      "foo": "string"
    },
    "condition": "condition",
    "subject_prefix": "subject_prefix"
  },
  "name": "prod-deploy-pipeline",
  "oauth_scope": "oauth_scope",
  "target": {
    "service_account_id": "svac_01SDCCSbTxrXDpWc1phhtcfK",
    "type": "service_account",
    "service_account_name": "service_account_name"
  },
  "token_lifetime_seconds": 0,
  "type": "federation_rule",
  "updated_at": "2024-10-30T23:58:27.427722Z",
  "updated_by_actor_id": "updated_by_actor_id",
  "workspace_id": "workspace_id",
  "workspace_ids": [
    "string"
  ]
}
```