---
title: Get Invite
url: https://platform.claude.com/docs/en/api/organization/invites/retrieve
---

# Get Invite

**GET** `/v1/organizations/invites/{invite_id}`

Retrieve an invite by ID.

## Path parameters

- `invite_id: string`

  ID of the Invite.

## Headers

- `"anthropic-version": optional string`

  The version of the Claude API you want to use.

  Read more about versioning and our version history [here](https://platform.claude.com/docs/en/api/versioning?sdk=http).

## Returns

- `OrganizationInvite object`

  - `type: "invite"`

    Object type.

    For Invites, this is always `"invite"`.

    default: invite

  - `id: string`

    ID of the Invite.

  - `accepted_at: string or null`

    RFC 3339 datetime string indicating when the Invite was accepted, or null.

    format: date-time

  - `created_by: OrganizationInviteActor or null`

    Who sent the Invite: a User, a service account, an API key or Anthropic. Null if the sender isn't recorded.

    - `OrganizationInviteUserActor object`

      - `type: "user_actor"`

        Actor type. Always `"user_actor"` for a User.

        default: user_actor

      - `user_id: string`

        ID of the User who sent the Invite.

    - `OrganizationInviteServiceAccountActor object`

      - `type: "service_account_actor"`

        Actor type. Always `"service_account_actor"` for a service account.

        default: service_account_actor

      - `service_account_id: string`

        ID of the service account that sent the Invite.

    - `OrganizationInviteAdminAPIKeyActor object`

      - `type: "admin_api_key_actor"`

        Actor type. Always `"admin_api_key_actor"` for an Admin API key.

        default: admin_api_key_actor

      - `admin_api_key_id: string`

        ID of the Admin API key that sent the Invite.

    - `OrganizationInviteAPIActor object`

      - `type: "api_actor"`

        Actor type. Always `"api_actor"` for an API key.

        default: api_actor

      - `api_key_id: string`

        ID of the API key that sent the Invite.

    - `OrganizationInviteAnthropicActor object`

      - `type: "anthropic_actor"`

        Actor type. Always `"anthropic_actor"` for Anthropic staff.

        default: anthropic_actor

      - `email_address: unknown or null`

        Always null. Anthropic staff aren't named.

  - `email: string`

    Email of the User being invited.

  - `expires_at: string`

    RFC 3339 datetime string indicating when the Invite expires.

    format: date-time

  - `invited_at: string`

    RFC 3339 datetime string indicating when the Invite was created.

    format: date-time

  - `rbac_group_ids: array of string`

    RBAC group IDs recorded on the Invite (Claude Enterprise organizations), to be assigned to the User when the Invite is accepted. `[]` when none.

  - `role: OrganizationRole`

    Organization role of the User.

    - `"admin"`

    - `"billing"`

    - `"claude_code_user"`

    - `"developer"`

    - `"managed"`

    - `"membership_admin"`

    - `"owner"`

    - `"primary_owner"`

    - `"user"`

  - `status: "accepted" or "deleted" or "expired" or "pending"`

    Status of the Invite.

    - `"accepted"`

    - `"deleted"`

    - `"expired"`

    - `"pending"`

## Example

```bash
curl https://api.anthropic.com/v1/organizations/invites/$INVITE_ID \
    -H 'anthropic-version: 2026-10-21' \
    -H "Authorization: Bearer $ANTHROPIC_API_KEY"
```

### Response (200)

```json
{
  "id": "invite_015gWxCN9Hfg2QhZwTK7Mdeu",
  "accepted_at": "2019-12-27T18:11:19.117Z",
  "created_by": {
    "type": "user_actor",
    "user_id": "user_01WxYzAbCdEfGhJkMnPqRsTu"
  },
  "email": "user@example.com",
  "expires_at": "2024-11-20T23:58:27.427722Z",
  "invited_at": "2024-10-30T23:58:27.427722Z",
  "rbac_group_ids": [
    "string"
  ],
  "role": "admin",
  "status": "pending",
  "type": "invite"
}
```