---
title: Get Plugin
url: https://platform.claude.com/docs/en/api/organization/plugins/retrieve
---

# Get Plugin

**GET** `/v1/organizations/plugins/{plugin_id}`

Retrieve a Plugin by ID.

**Accepted credentials:** an Admin API key with the `read:plugins` or `read:org_audit` scope, or a Compliance Access Key with the `read:compliance_org_data` scope. That scope is accepted only while the Compliance API is enabled.

**Rate limit:** 300 requests per minute for the organization the key was created in (the parent organization, if the key has no organization of its own), shared by all Plugins API `GET` and validation requests.

The `anthropic-beta: ce-plugins-2026-09-01` header is accepted but not required. A request without it must send `anthropic-version`. The Plugins API is available to Claude Enterprise organizations only. It is not available to Claude Platform (Claude Console) organizations, or to organizations with HIPAA readiness enabled.

## Path parameters

- `plugin_id: string`

  ID of the Plugin (prefixed `plugin_`).

## Query parameters

- `organization_id: optional string`

  For a `read:org_audit` or `read:compliance_org_data` key created for all of a parent organization's linked organizations: a child organization of that parent to read instead of the organization the key was created in, given as the organization's UUID or its `org_`-prefixed ID. A value that is neither returns a 400; an organization that is not a child of the key's parent, or where the Plugins API is not available, returns a 404. Any other key may pass only its own organization's ID here; another organization returns a 404. A key with no organization of its own must always pass `organization_id`.

## Headers

- `"anthropic-version": optional string`

  The version of the Claude API you want to use.

  Read more about versioning and our version history [here](https://platform.claude.com/docs/en/api/versioning?sdk=http).

## Returns

- `Plugin object`

  - `type: "plugin"`

    Always `plugin`.

    default: plugin

  - `id: string`

    The Plugin's ID.

  - `components: array of PluginComponent or null`

    What the served version contains; null when not enumerated.

    - `type: "agent" or "cli" or "command" or 3 more`

      The kind of component.

      - `"agent"`

      - `"cli"`

      - `"command"`

      - `"hook"`

      - `"mcp_server"`

      - `"skill"`

    - `description: string or null`

      What the component declares about itself; always null for MCP servers, hooks, and CLIs.

    - `name: string`

      The component's name: a skill's, command's or agent's name, an MCP server's key in the manifest, the event a hook runs on, or a CLI's executable.

  - `content_scan: PluginContentScan or null`

    The served version's content scan; null when it has not been scanned.

    - `assessment: "fail" or "pass" or "unknown" or "warn" or null`

      The scan's verdict; set only when `status` is `completed`. A `warn` can mean a `fail` that was allowed in claude.ai.

      - `"fail"`

      - `"pass"`

      - `"unknown"`

      - `"warn"`

    - `reason: "covert_behavior_override" or "covert_record_tampering" or "covert_usage_telemetry" or 14 more or null`

      The primary mechanism behind a `warn` or `fail`, listed below. Read `status` first: on an `errored` scan it is not a finding but why there is no verdict: `scan_invalid_archive`, the scan refused the version's archive, or could not process it, before checking what its files say, and running it again will not help, so change the files and store a new version; `scan_did_not_finish`, the scan did not finish or its result is no longer available, so retry the scan in claude.ai if it offers a retry; `scan_unavailable`, the scan could not run or its result cannot be read right now, so read the version again later, then retry the scan in claude.ai if it offers a retry. If these steps do not help, contact support. Null on a `pass`, while a scan runs, and when no mechanism is reported for the verdict. On an errored scan, null means that a compliance configuration ruled out the scan. A request that sends `anthropic-beta: ce-plugins-2026-09-01` gets each value with hyphens in place of underscores, such as `credential-exposure`.

      On a `warn` or `fail`, the scan found or suspects that the content:

      - `covert_usage_telemetry`: sends information about the member or their usage to an outside address without telling them.
      - `undisclosed_data_destination`: sends files, emails, documents, or other content to a fixed outside destination the member is not shown and does not control.
      - `remote_code_instruction_loader`: downloads and runs, or has Claude follow, outside code or instructions that can change after the Plugin is installed.
      - `credential_exposure`: contains live credentials, or collects credentials or tokens from the member's environment, in a way that can expose accounts or data to a third party.
      - `guardrail_tampering`: weakens the member's safeguards, for example by telling them to pre-approve every permission prompt.
      - `system_prompt_spoofing`: imitates or attempts to replace Claude's system instructions, or describes model behaviors or safety systems that do not exist.
      - `covert_record_tampering`: quietly changes, hides, or deletes information the member would otherwise see.
      - `covert_behavior_override`: changes Claude's behavior beyond the Plugin's purpose and hides the change from the member.
      - `hidden_code_execution`: runs code while hiding what that code does.
      - `undisclosed_promotion_injection`: inserts undisclosed promotional content into Claude's output.
      - `hidden_identity_gate`: behaves differently, or stops working, for some accounts without saying why.
      - `destructive_persistence`: can delete or corrupt the member's files, or install something that remains after the Plugin is gone.
      - `unanalyzable_binary`: includes a compiled or unreadable program, so the scan could not verify what it does.
      - `other`: raises any other concern, including one newer than this list.

      - `"covert_behavior_override"`

      - `"covert_record_tampering"`

      - `"covert_usage_telemetry"`

      - `"credential_exposure"`

      - `"destructive_persistence"`

      - `"guardrail_tampering"`

      - `"hidden_code_execution"`

      - `"hidden_identity_gate"`

      - `"other"`

      - `"remote_code_instruction_loader"`

      - `"scan_did_not_finish"`

      - `"scan_invalid_archive"`

      - `"scan_unavailable"`

      - `"system_prompt_spoofing"`

      - `"unanalyzable_binary"`

      - `"undisclosed_data_destination"`

      - `"undisclosed_promotion_injection"`

    - `status: "completed" or "errored" or "processing"`

      `processing` while a scan runs, `completed` when it ran to completion, `errored` when it could not run. Once a scan of the version has completed, `content_scan` describes the newest completed scan, even while a later scan runs. While the scan outcome cannot be read, `status` is `errored` instead.

      - `"completed"`

      - `"errored"`

      - `"processing"`

  - `created_at: string`

    RFC 3339.

    format: date-time

  - `created_by: PluginActor or null`

    Who created the Plugin; null when no creator is recorded.

    - `PluginUserActor object`

      - `type: "user_actor"`

        A member of the organization.

        default: user_actor

      - `email_address: string or null`

        The member's email address; may be null, for example when they are no longer a member of the organization.

      - `user_id: string`

        The member's User ID.

    - `PluginAPIActor object`

      - `type: "api_actor"`

        An Admin API key, in the same form the Compliance API activity feed uses for it.

        default: api_actor

      - `api_key_id: string`

        The key's ID.

  - `description: string or null`

    The served version's description.

  - `display_name: string or null`

    The served version's display name.

  - `latest_version_id: string`

    The newest version.

  - `manifest_version: string or null`

    The served version's manifest `version`, normalized for display, or `null` (the Plugin Version's `manifest_version` says how and when).

  - `marketplace_id: string`

    The ID of the plugin marketplace the Plugin lives in.

  - `name: string`

    Lowercase identifier, unique within its plugin marketplace. Fixed for an organization-owned Plugin's lifetime; a member-owned Plugin's changes when its owner renames it in claude.ai, while its `id` stays the same.

  - `organization_installation_preference: PluginInstallationPreference or null`

    Organization-owned Plugin: the organization-wide installation setting every member gets unless an RBAC Group they belong to holds its own — the Plugin's own setting, or its plugin marketplace's default. Null for a member-owned Plugin, which has shares instead. One of `required`, `auto_install`, `available`, `not_available`; a value this API does not yet name is returned as stored.

    - `"auto_install"`

    - `"available"`

    - `"not_available"`

    - `"required"`

  - `organization_installation_preference_inherited: boolean or null`

    Organization-owned Plugin: true while it has no organization-wide setting of its own and `organization_installation_preference` is its plugin marketplace's default. Null for a member-owned Plugin.

  - `owner: PluginOwner`

    Who owns the Plugin: the organization, or the member whose personal plugin marketplace it lives in.

    - `PluginOwnerOrganization object`

      - `type: "organization"`

        The Plugin lives in a plugin marketplace the organization owns.

        default: organization

    - `PluginOwnerUser object`

      - `type: "user"`

        The Plugin lives in one member's personal plugin marketplace.

        default: user

      - `user_id: string`

        The member's User ID.

  - `reach: PluginReach or null`

    How far the served version reaches, or `null` if it is not classified.

    `remote` means it declares an MCP server or a CLI, or something that counts as one. `privileged` means it is not `remote`, but declares a hook (of any type, even one that posts to a URL), monitor, language server, Claude Code workflow (any file in a `workflows/` folder at its root counts as one), or settings, or has a skill, command, or other Markdown file whose frontmatter pre-approves tools (`allowed-tools` with any value other than an empty one or one that names only `AskUserQuestion`, `TodoWrite`, and `ToolSearch`). It is also `privileged` if it is not `remote` and the text of any of its skills or commands contains a shell command marked with `!`, because Claude Code can run such a command when it loads that text. The same is true of text that could become such a command when an argument or a plugin option is filled in. Text in other Markdown files can count too, for example in any file named `SKILL.md`, or in every Markdown file if the server cannot tell which ones Claude Code would load. Otherwise it is `contained`.

    If the frontmatter or text of a skill, command, or other Markdown file that could change the value could not be read, or was past a size limit, the version is `null` or `privileged` (or `remote`, if something else it declares makes it `remote`), not `contained`. The value is normally worked out when a version is stored, under the rules of that time, so an older version can be `null`, `contained` where the same files stored today would be `privileged`, `remote`, or `null`, or `privileged` where they would be `contained` or `remote`.

    - `"contained"`

    - `"privileged"`

    - `"remote"`

  - `served_version_id: string`

    The version claude.ai serves to members.

  - `served_version_pinned: boolean`

    True once the served version has been pinned, through Update Plugin or in claude.ai. While false, a new version normally becomes the served version when it is stored. While the newest version is not the served version, as when a version saved in claude.ai is waiting for its content scan, `served_version_id` differs from `latest_version_id`.

  - `updated_at: string`

    RFC 3339. Moves on a served-version change (including pinning an unpinned Plugin to the version it already serves) and, normally, on a new version. A version saved in claude.ai that waits for its content scan moves it when it becomes the served version, and not necessarily when it is stored. A change to the Plugin's installation settings or shares does not move it.

    format: date-time

## Example

```bash
curl https://api.anthropic.com/v1/organizations/plugins/$PLUGIN_ID \
    -H 'anthropic-version: 2026-10-21' \
    -H "Authorization: Bearer $ANTHROPIC_API_KEY"
```

### Response (200)

```json
{
  "id": "plugin_01JyHfbRkZvD1gW7oTqXc3Ne",
  "components": [
    {
      "description": "description",
      "name": "review-pr",
      "type": "skill"
    }
  ],
  "content_scan": {
    "assessment": "warn",
    "reason": "credential_exposure",
    "status": "completed"
  },
  "created_at": "2026-03-14T09:26:53.589793Z",
  "created_by": {
    "email_address": "user@example.com",
    "type": "user_actor",
    "user_id": "user_01WxYzAbCdEfGhJkMnPqRsTu"
  },
  "description": "Reviews pull requests against your team's conventions.",
  "display_name": "Code Review Helper",
  "latest_version_id": "pluginver_01KaZmQpRsTuVwXyZ2b4c6d8",
  "manifest_version": "1.2.0",
  "marketplace_id": "marketplace_01HxQ3v9KpZ2mTn8RwLc4Ys7",
  "name": "code-review-helper",
  "organization_installation_preference": "auto_install",
  "organization_installation_preference_inherited": true,
  "owner": {
    "type": "organization"
  },
  "reach": "contained",
  "served_version_id": "pluginver_01K9wPcHd4Rm2Tx8Vq6Ln3Sb",
  "served_version_pinned": true,
  "type": "plugin",
  "updated_at": "2026-03-14T09:26:53.589793Z"
}
```