---
title: Get Plugin Marketplace
url: https://platform.claude.com/docs/en/api/organization/plugin_marketplaces/retrieve
---

# Get Plugin Marketplace

**GET** `/v1/organizations/plugin_marketplaces/{marketplace_id}`

Retrieve a plugin marketplace by ID.

**Accepted credentials:** an Admin API key with the `read:plugins` or `read:org_audit` scope, or a Compliance Access Key with the `read:compliance_org_data` scope. That scope is accepted only while the Compliance API is enabled.

**Rate limit:** 300 requests per minute for the organization the key was created in (the parent organization, if the key has no organization of its own), shared by all Plugins API `GET` and validation requests.

The `anthropic-beta: ce-plugins-2026-09-01` header is accepted but not required. A request without it must send `anthropic-version`. The Plugins API is available to Claude Enterprise organizations only. It is not available to Claude Platform (Claude Console) organizations, or to organizations with HIPAA readiness enabled.

## Path parameters

- `marketplace_id: string`

  ID of the plugin marketplace (prefixed `marketplace_`).

## Query parameters

- `organization_id: optional string`

  For a `read:org_audit` or `read:compliance_org_data` key created for all of a parent organization's linked organizations: a child organization of that parent to read instead of the organization the key was created in, given as the organization's UUID or its `org_`-prefixed ID. A value that is neither returns a 400; an organization that is not a child of the key's parent, or where the Plugins API is not available, returns a 404. Any other key may pass only its own organization's ID here; another organization returns a 404. A key with no organization of its own must always pass `organization_id`.

## Headers

- `"anthropic-version": optional string`

  The version of the Claude API you want to use.

  Read more about versioning and our version history [here](https://platform.claude.com/docs/en/api/versioning?sdk=http).

## Returns

- `PluginMarketplace object`

  - `type: "plugin_marketplace"`

    Always `plugin_marketplace`.

    default: plugin_marketplace

  - `id: string`

    The plugin marketplace's ID, prefixed `marketplace_`.

  - `created_at: string`

    RFC 3339.

    format: date-time

  - `default_installation_preference: PluginInstallationPreference or null`

    Organization plugin marketplace: the organization-wide setting every Plugin in it with no setting of its own gets. Null for a member's personal plugin marketplace. One of `required`, `auto_install`, `available`, `not_available`; a value this API does not yet name is returned as stored.

    - `"auto_install"`

    - `"available"`

    - `"not_available"`

    - `"required"`

  - `last_sync_ended_at: string or null`

    RFC 3339. When the most recent synchronization attempt to finish did so, whatever its outcome; for a repository plugin marketplace no synchronization has run on yet, when it was created. Null for a plugin marketplace that is not synchronized from a repository.

    format: date-time

  - `last_sync_read_sha: string or null`

    The commit the last synchronization attempt that reached the repository read, whether or not its content was then accepted (see `sync_status`); an attempt that ends `failed_auth` or `failed_transient` leaves it unchanged. Null until an attempt has first read the repository, and for a plugin marketplace that is not synchronized from a repository.

  - `name: string`

    Fixed for the plugin marketplace's lifetime.

  - `owner: PluginOwner`

    The organization, or the member whose personal plugin marketplace it is.

    - `PluginOwnerOrganization object`

      - `type: "organization"`

        The Plugin lives in a plugin marketplace the organization owns.

        default: organization

    - `PluginOwnerUser object`

      - `type: "user"`

        The Plugin lives in one member's personal plugin marketplace.

        default: user

      - `user_id: string`

        The member's User ID.

  - `source: PluginMarketplaceSource`

    Where the plugin marketplace's Plugins come from: `manual` when they are uploaded; `github`, `gitlab` or `public_git` when they are synchronized from the Git repository the owner connected, into which nothing can be uploaded; `directory` is Anthropic's own catalog, which this API does not list. A value this API does not yet name is returned as stored.

    - `"directory"`

    - `"github"`

    - `"gitlab"`

    - `"manual"`

    - `"public_git"`

  - `sync_status: "failed_auth" or "failed_content" or "failed_limits" or 3 more or null`

    Outcome of the plugin marketplace's most recent synchronization: one of `success`, `in_progress`, `failed_content`, `failed_transient`, `failed_auth`, `failed_limits`; a value this API does not yet name is returned as stored. Null until a synchronization is first attempted — so always for a `manual` plugin marketplace.

    - `"failed_auth"`

    - `"failed_content"`

    - `"failed_limits"`

    - `"failed_transient"`

    - `"in_progress"`

    - `"success"`

## Example

```bash
curl https://api.anthropic.com/v1/organizations/plugin_marketplaces/$MARKETPLACE_ID \
    -H 'anthropic-version: 2026-10-21' \
    -H "Authorization: Bearer $ANTHROPIC_API_KEY"
```

### Response (200)

```json
{
  "id": "marketplace_01HxQ3v9KpZ2mTn8RwLc4Ys7",
  "created_at": "2026-03-14T09:26:53.589793Z",
  "default_installation_preference": "auto_install",
  "last_sync_ended_at": "2026-03-14T09:26:53.589793Z",
  "last_sync_read_sha": "9fceb02d0ae598e95dc970b74767f19372d61af8",
  "name": "engineering-tools",
  "owner": {
    "type": "organization"
  },
  "source": "directory",
  "sync_status": "success",
  "type": "plugin_marketplace"
}
```