---
title: Get Plugin Usage
url: https://platform.claude.com/docs/en/api/organization/analytics/plugins/list
---

# Get Plugin Usage

**GET** `/v1/organizations/analytics/plugins`

Get per-plugin install + invocation usage for a given day, with pagination.

Returns plugin usage metrics for the organization across Claude Code,
Cowork, and Chat and Cowork unified (Cowork's features inside claude.ai
chat), sorted by plugin name. The `plugin_name` value `third-party` is an
aggregate bucket, not a plugin: it collects plugin activity, from any
surface, for which the reporting client did not provide a plugin name — so
an organization's own plugins can contribute both to their own named rows
and to this bucket.

The `plugin_name` value `anthropic-skills` is usually not a plugin that
members installed. It collects use of skills that the Claude desktop app
adds to some of the Cowork and Claude Code sessions it runs, such as
Anthropic's built-in skills and skills enabled on a member's account.
Skills used in chat or in cloud sessions almost never add to this row. So
it can fall even when skill use does not, for example when work moves to
chat or cloud sessions after Chat and Cowork unified is turned on.

Skill use recorded without any plugin is in no `/plugins` row.
`third-party` does not collect it, because that row is for plugins whose
name was not provided. Outside those desktop sessions, this can include
skills enabled on a member's account. Use `/skills` to track skill use.

Use `group_by[]` to break usage out per member, per RBAC group, or per
product surface, and `filter[]` to scope results; the parameter
descriptions list the supported dimensions. Requires an API key with the
`read:analytics` scope. `starting_date` / `ending_date` select
range-rollup mode like `/skills`.

## Query parameters

- `date: optional string`

  UTC date in YYYY-MM-DD format. The day to get plugin usage for. Data is typically available with a 1-day lag (varies by query; the error for a too-recent date names the latest available day) and may be revised by a few percent over the following days. No earlier than 2026-01-01.

  format: date

- `ending_date: optional string`

  UTC date in YYYY-MM-DD format. End of the date range (exclusive); only valid with `starting_date`. Data is typically available with a 1-day lag (varies by query; the error for a too-recent date names the latest available day), so this can be at most today — which is also the default when omitted, resolved once when the first page is served and reused for the rest of the pagination sequence. At most 366 days after `starting_date`.

  format: date

- `"filter[]": optional array of string`

  Filters as `dimension:value`, e.g. `filter[]=rbac_group_id:{id}`. Repeat the param for OR within a dimension and across dimensions for AND. Supported dimensions on this endpoint: `plugin_name`, `product`, `rbac_group_id`, `user_id`. Value forms: `plugin_name` matches case-insensitively; `product` is `chat_cowork_unified`, `claude_code`, or `cowork` (the only surfaces with plugin attribution); `rbac_group_id` takes the tagged id (`rbac_group_...`, as emitted in responses and by the spend-limits API) or a bare group UUID, and matches users who held the group at any point during each covered UTC day (time-of-usage attribution); `user_id` takes a tagged user id (`user_...`), as emitted in responses. An unsupported dimension returns 400. At most 100 entries. `chat_cowork_unified` is accepted as a `product` value only where Chat and Cowork unified is available.

  maxItems: 100

- `"group_by[]": optional array of AnalyticsPluginGroupBy`

  Dimensions to break results out by (e.g. `group_by[]=user_id`). Supported on this endpoint: `product`, `rbac_group_id`, `user_id`. On this endpoint `product` takes the values `chat_cowork_unified`, `claude_code`, or `cowork` only (the surfaces with plugin attribution). Grouped rows carry the requested dimension values as additional fields and paginate like ungrouped responses via `next_page`; an unsupported dimension returns 400. `rbac_group_id` attributes a user to every group they held at any point during each covered UTC day, so grouped rows are not an exclusive partition and can sum above org-level totals. At most 100 entries.

  maxItems: 100

  - `"product"`

  - `"rbac_group_id"`

  - `"user_id"`

- `limit: optional number`

  Number of results per page (1-1000, default 100).

  minimum: 1, maximum: 1000

- `order: optional AnalyticsOrder`

  Sort direction: `asc` or `desc`. Defaults to `asc` for the endpoint's sort column and to `desc` when `order_by` names a metric (a top-N ranking). Applies to `order_by`, or to the endpoint's default sort field when `order_by` is omitted.

  - `"asc"`

  - `"desc"`

- `order_by: optional string`

  Sort field. Supported on this endpoint: `plugin_name`, `distinct_user_count`, `install_count`, `invocation_count`. An unsupported value returns 400. The default is `plugin_name`. Sending it, or `order` without `order_by`, returns 400 if the request also has `group_by[]` or a filter on `product`, `rbac_group_id`, or `user_id`.

- `page: optional string`

  Opaque cursor from a previous response's `next_page` field.

- `starting_date: optional string`

  UTC date in YYYY-MM-DD format. Start of a date range (inclusive). Enables rollup mode: one row per entity aggregated over the whole range — addable counters are summed across days, and a distinct count is never summed where summing could double-count (a field's range value is recomputed exactly over the window, approximate with typical error under 2%, null, or — for the creation-event counts, whose per-day values cannot overlap — a per-day sum that is itself exact; each field's own description says which). Use either `date` or `starting_date`, not both. Data is typically available with a 1-day lag (varies by query; the error for a too-recent date names the latest available day) and may be revised by a few percent over the following days. No earlier than 2026-01-01.

  format: date

## Headers

- `"anthropic-version": optional string`

  The version of the Claude API you want to use.

  Read more about versioning and our version history [here](https://platform.claude.com/docs/en/api/versioning?sdk=http).

## Returns

- `data: array of AnalyticsPluginActivity`

  - `claude_code_metrics: AnalyticsPluginClaudeCodeMetrics`

    Claude Code activity metrics for a single plugin on a given day.

    - `distinct_session_plugin_used_count: number or null`

      Number of distinct Claude Code sessions in which the plugin was invoked. Null on aggregated rows where a distinct count cannot be computed.

  - `cowork_metrics: AnalyticsPluginCoworkMetrics`

    Cowork activity metrics for a single plugin on a given day.

    - `distinct_session_plugin_used_count: number or null`

      Number of distinct Cowork sessions in which the plugin was invoked. Null on aggregated rows where a distinct count cannot be computed.

  - `distinct_user_count: number`

    Number of distinct users with recorded install or invocation activity for the plugin on the requested day (install-only users count), or, in date-range mode, over the requested window — recomputed as an exact distinct count over the window, never a sum of per-day values.

  - `install_count: number or null`

    Number of distinct users who installed the plugin on the requested day, or, in date-range mode, over the requested window — recomputed as an exact distinct count over the window, never a sum of per-day values.

  - `invocation_count: number`

    Number of plugin invocations on the requested day

  - `organization_plugin_id: string or null`

    ID of the organization's own plugin that matches this row, or null if there's no match or the ID is unknown. The Plugins API uses the same ID. Usage reported for this ID may include other plugins with the same name. A future API version will move this ID to `plugin_id`.

  - `plugin_id: string or null`

    Same as `qualified_plugin_name`. A future API version will return the plugin's ID here instead.

  - `plugin_name: string`

    Name of the plugin

  - `qualified_plugin_name: string or null`

    Plugin and marketplace name (e.g. `serena@claude-plugins-official`). Null if it isn't known.

  - `chat_cowork_unified_metrics: optional AnalyticsPluginChatCoworkUnifiedMetrics or null`

    Plugin use recorded while members had Chat and Cowork unified (Cowork's features inside claude.ai chat) turned on. A count is null in date-range mode where it cannot be computed. Omitted from the response where Chat and Cowork unified is not available.

    - `distinct_session_plugin_used_count: number or null`

      Same measure as `cowork_metrics.distinct_session_plugin_used_count`, for activity recorded while members had Chat and Cowork unified turned on. Null on aggregated rows where a distinct count cannot be computed.

  - `product: optional string or null`

    Product that produced this row's activity: one of `chat`, `claude_code`, `cowork`, `office_agent`, or `chat_cowork_unified` (Chat and Cowork unified). These are the canonical Cost & Usage product names; an `office_agent` row's per-surface breakdown is in its `office_metrics`. On `/plugins` only `cowork`, `claude_code` and `chat_cowork_unified` occur (the only surfaces with plugin attribution); on `/artifacts` only `chat`, `claude_code`, `cowork` and `chat_cowork_unified` occur (the surfaces that create artifacts); `/apps/chat/projects` does not support the product dimension (a `product` entry in `group_by[]` or `filter[]` there is rejected). Present only when the request grouped by `product`.

  - `rbac_group_id: optional string or null`

    Tagged RBAC group identifier (`rbac_group_...`), matching the spend-limits API spelling. Present only when the request grouped by `rbac_group_id`.

  - `rbac_group_name: optional string or null`

    Resolved RBAC group display name, alongside `rbac_group_id` when name resolution is available. Null if the group has been deleted or its name could not be resolved; `rbac_group_id` remains the stable key.

  - `user_id: optional string or null`

    Tagged user identifier (e.g. `user_...`). Present only when the request grouped by `user_id`.

- `next_page: string or null`

  Opaque cursor for the next page, or null if no more results

## Example

```bash
curl https://api.anthropic.com/v1/organizations/analytics/plugins \
    -H 'anthropic-version: 2026-10-21' \
    -H "Authorization: Bearer $ANTHROPIC_API_KEY"
```

### Response (200)

```json
{
  "data": [
    {
      "claude_code_metrics": {
        "distinct_session_plugin_used_count": 0
      },
      "cowork_metrics": {
        "distinct_session_plugin_used_count": 0
      },
      "distinct_user_count": 0,
      "install_count": 0,
      "invocation_count": 0,
      "organization_plugin_id": "organization_plugin_id",
      "plugin_id": "plugin_id",
      "plugin_name": "plugin_name",
      "qualified_plugin_name": "qualified_plugin_name",
      "chat_cowork_unified_metrics": {
        "distinct_session_plugin_used_count": 0
      },
      "product": "product",
      "rbac_group_id": "rbac_group_id",
      "rbac_group_name": "rbac_group_name",
      "user_id": "user_id"
    }
  ],
  "next_page": "next_page"
}
```