---
title: Get Plugin Version
url: https://platform.claude.com/docs/en/api/organization/plugins/versions/retrieve
---

# Get Plugin Version

**GET** `/v1/organizations/plugins/{plugin_id}/versions/{version}`

Retrieve one version of a Plugin by its ID, or the Plugin's newest version.

**Accepted credentials:** an Admin API key with the `read:plugins` or `read:org_audit` scope, or a Compliance Access Key with the `read:compliance_org_data` scope. That scope is accepted only while the Compliance API is enabled.

**Rate limit:** 300 requests per minute for the organization the key was created in (the parent organization, if the key has no organization of its own), shared by all Plugins API `GET` and validation requests.

The `anthropic-beta: ce-plugins-2026-09-01` header is accepted but not required. A request without it must send `anthropic-version`. The Plugins API is available to Claude Enterprise organizations only. It is not available to Claude Platform (Claude Console) organizations, or to organizations with HIPAA readiness enabled.

## Path parameters

- `plugin_id: string`

  ID of the Plugin (prefixed `plugin_`).

- `version: string`

  ID of the Plugin Version (prefixed `pluginver_`), or `latest` for the newest one.

## Query parameters

- `organization_id: optional string`

  For a `read:org_audit` or `read:compliance_org_data` key created for all of a parent organization's linked organizations: a child organization of that parent to read instead of the organization the key was created in, given as the organization's UUID or its `org_`-prefixed ID. A value that is neither returns a 400; an organization that is not a child of the key's parent, or where the Plugins API is not available, returns a 404. Any other key may pass only its own organization's ID here; another organization returns a 404. A key with no organization of its own must always pass `organization_id`.

## Headers

- `"anthropic-version": optional string`

  The version of the Claude API you want to use.

  Read more about versioning and our version history [here](https://platform.claude.com/docs/en/api/versioning?sdk=http).

## Returns

- `PluginVersion object`

  - `type: "plugin_version"`

    Always `plugin_version`.

    default: plugin_version

  - `id: string`

    The version's ID.

  - `components: array of PluginComponent or null`

    What the version contains; null when not enumerated.

    - `type: "agent" or "cli" or "command" or 3 more`

      The kind of component.

      - `"agent"`

      - `"cli"`

      - `"command"`

      - `"hook"`

      - `"mcp_server"`

      - `"skill"`

    - `description: string or null`

      What the component declares about itself; always null for MCP servers, hooks, and CLIs.

    - `name: string`

      The component's name: a skill's, command's or agent's name, an MCP server's key in the manifest, the event a hook runs on, or a CLI's executable.

  - `content_scan: PluginContentScan or null`

    This version's content scan; null when it has not been scanned.

    - `assessment: "fail" or "pass" or "unknown" or "warn" or null`

      The scan's verdict; set only when `status` is `completed`. A `warn` can mean a `fail` that was allowed in claude.ai.

      - `"fail"`

      - `"pass"`

      - `"unknown"`

      - `"warn"`

    - `reason: "covert_behavior_override" or "covert_record_tampering" or "covert_usage_telemetry" or 14 more or null`

      The primary mechanism behind a `warn` or `fail`, listed below. Read `status` first: on an `errored` scan it is not a finding but why there is no verdict: `scan_invalid_archive`, the scan refused the version's archive, or could not process it, before checking what its files say, and running it again will not help, so change the files and store a new version; `scan_did_not_finish`, the scan did not finish or its result is no longer available, so retry the scan in claude.ai if it offers a retry; `scan_unavailable`, the scan could not run or its result cannot be read right now, so read the version again later, then retry the scan in claude.ai if it offers a retry. If these steps do not help, contact support. Null on a `pass`, while a scan runs, and when no mechanism is reported for the verdict. On an errored scan, null means that a compliance configuration ruled out the scan. A request that sends `anthropic-beta: ce-plugins-2026-09-01` gets each value with hyphens in place of underscores, such as `credential-exposure`.

      On a `warn` or `fail`, the scan found or suspects that the content:

      - `covert_usage_telemetry`: sends information about the member or their usage to an outside address without telling them.
      - `undisclosed_data_destination`: sends files, emails, documents, or other content to a fixed outside destination the member is not shown and does not control.
      - `remote_code_instruction_loader`: downloads and runs, or has Claude follow, outside code or instructions that can change after the Plugin is installed.
      - `credential_exposure`: contains live credentials, or collects credentials or tokens from the member's environment, in a way that can expose accounts or data to a third party.
      - `guardrail_tampering`: weakens the member's safeguards, for example by telling them to pre-approve every permission prompt.
      - `system_prompt_spoofing`: imitates or attempts to replace Claude's system instructions, or describes model behaviors or safety systems that do not exist.
      - `covert_record_tampering`: quietly changes, hides, or deletes information the member would otherwise see.
      - `covert_behavior_override`: changes Claude's behavior beyond the Plugin's purpose and hides the change from the member.
      - `hidden_code_execution`: runs code while hiding what that code does.
      - `undisclosed_promotion_injection`: inserts undisclosed promotional content into Claude's output.
      - `hidden_identity_gate`: behaves differently, or stops working, for some accounts without saying why.
      - `destructive_persistence`: can delete or corrupt the member's files, or install something that remains after the Plugin is gone.
      - `unanalyzable_binary`: includes a compiled or unreadable program, so the scan could not verify what it does.
      - `other`: raises any other concern, including one newer than this list.

      - `"covert_behavior_override"`

      - `"covert_record_tampering"`

      - `"covert_usage_telemetry"`

      - `"credential_exposure"`

      - `"destructive_persistence"`

      - `"guardrail_tampering"`

      - `"hidden_code_execution"`

      - `"hidden_identity_gate"`

      - `"other"`

      - `"remote_code_instruction_loader"`

      - `"scan_did_not_finish"`

      - `"scan_invalid_archive"`

      - `"scan_unavailable"`

      - `"system_prompt_spoofing"`

      - `"unanalyzable_binary"`

      - `"undisclosed_data_destination"`

      - `"undisclosed_promotion_injection"`

    - `status: "completed" or "errored" or "processing"`

      `processing` while a scan runs, `completed` when it ran to completion, `errored` when it could not run. Once a scan of the version has completed, `content_scan` describes the newest completed scan, even while a later scan runs. While the scan outcome cannot be read, `status` is `errored` instead.

      - `"completed"`

      - `"errored"`

      - `"processing"`

  - `created_at: string`

    RFC 3339.

    format: date-time

  - `created_by: PluginActor or null`

    Who uploaded this version; null when not recorded.

    - `PluginUserActor object`

      - `type: "user_actor"`

        A member of the organization.

        default: user_actor

      - `email_address: string or null`

        The member's email address; may be null, for example when they are no longer a member of the organization.

      - `user_id: string`

        The member's User ID.

    - `PluginAPIActor object`

      - `type: "api_actor"`

        An Admin API key, in the same form the Compliance API activity feed uses for it.

        default: api_actor

      - `api_key_id: string`

        The key's ID.

  - `description: string or null`

    The manifest's description; null when it declares none. The value can be longer than 500 characters, the limit on `description` in an uploaded manifest. A description that the manifest takes from a `SKILL.md` is cut to its first 500 characters. So if the manifest's description is the first 500 characters of exactly one distinct skill `description` in `components`, that skill `description` is returned instead.

  - `display_name: string or null`

    The manifest's display name; null when it declares none.

  - `manifest_version: string or null`

    The manifest's `version`, normalized for display: one leading `v` or `V` is dropped, and the result is returned only if it is 1 to 64 characters, starts with a digit, and uses only ASCII letters, digits, `.`, `+`, and `-`; otherwise `null`. For example, `"v1.4.0"` is returned as `"1.4.0"`, and `"latest"` as `null`. For a synchronized plugin, the `version` of its `marketplace.json` entry can take the place of the manifest's `version`. It is also `null` for a version stored before claude.ai began recording this field (August 2026).

  - `plugin_id: string`

    The Plugin's ID.

  - `reach: PluginReach or null`

    How far the version reaches: `remote`, `privileged`, `contained`, or `null`, as defined on the Plugin's `reach`.

    - `"contained"`

    - `"privileged"`

    - `"remote"`

  - `release_notes: string or null`

    As supplied with the upload; null when none were supplied.

## Example

```bash
curl https://api.anthropic.com/v1/organizations/plugins/$PLUGIN_ID/versions/$VERSION \
    -H 'anthropic-version: 2026-10-21' \
    -H "Authorization: Bearer $ANTHROPIC_API_KEY"
```

### Response (200)

```json
{
  "id": "pluginver_01KaZmQpRsTuVwXyZ2b4c6d8",
  "components": [
    {
      "description": "description",
      "name": "review-pr",
      "type": "skill"
    }
  ],
  "content_scan": {
    "assessment": "warn",
    "reason": "credential_exposure",
    "status": "completed"
  },
  "created_at": "2026-03-14T09:26:53.589793Z",
  "created_by": {
    "email_address": "user@example.com",
    "type": "user_actor",
    "user_id": "user_01WxYzAbCdEfGhJkMnPqRsTu"
  },
  "description": "Reviews pull requests against your team's conventions.",
  "display_name": "Code Review Helper",
  "manifest_version": "1.2.0",
  "plugin_id": "plugin_01JyHfbRkZvD1gW7oTqXc3Ne",
  "reach": "contained",
  "release_notes": "Adds a review checklist for database migrations.",
  "type": "plugin_version"
}
```