---
title: Get RBAC Group
url: https://platform.claude.com/docs/en/api/organization/rbac_groups/retrieve
---

# Get RBAC Group

**GET** `/v1/organizations/rbac_groups/{rbac_group_id}`

Retrieve an RBAC Group by ID.

The RBAC Groups API is available to Claude Enterprise organizations only.

## Path parameters

- `rbac_group_id: string`

  ID of the RBAC Group.

## Headers

- `"anthropic-version": optional string`

  The version of the Claude API you want to use.

  Read more about versioning and our version history [here](https://platform.claude.com/docs/en/api/versioning?sdk=http).

## Returns

- `RBACGroup object`

  - `type: "rbac_group"`

    Object type.

    For RBAC Groups, this is always `"rbac_group"`.

    default: rbac_group

  - `id: string`

    ID of the RBAC Group.

  - `created_at: string`

    RFC 3339 timestamp of when the RBAC Group was created.

    format: date-time

  - `name: string`

    Name of the RBAC Group. Not uniqueness-enforced.

  - `role_ids: array of string or null`

    RBAC Role IDs attached to this RBAC Group. Role attachment is managed in the admin settings and is read-only on this API. `null` means role data was temporarily unavailable — retry to distinguish from an empty list.

  - `source_type: "direct" or "scim"`

    How the RBAC Group was created: `"direct"` for groups created directly (for example, in the organization's admin settings), `"scim"` for groups provisioned by the identity provider.

    - `"direct"`

    - `"scim"`

  - `updated_at: string`

    RFC 3339 timestamp of when the RBAC Group was last updated.

    format: date-time

## Example

```bash
curl https://api.anthropic.com/v1/organizations/rbac_groups/$RBAC_GROUP_ID \
    -H 'anthropic-version: 2026-10-21' \
    -H "Authorization: Bearer $ANTHROPIC_API_KEY"
```

### Response (200)

```json
{
  "id": "rbac_group_012rppKaSVsmTo6NqRDXQXNF",
  "created_at": "2024-10-30T23:58:27.427722Z",
  "name": "Engineering",
  "role_ids": [
    "rbac_role_016J8xVtKpDq3Wy9ZmN2hR4s"
  ],
  "source_type": "direct",
  "type": "rbac_group",
  "updated_at": "2024-10-30T23:58:27.427722Z"
}
```