---
title: Get RBAC Role
url: https://platform.claude.com/docs/en/api/organization/rbac_roles/retrieve
---

# Get RBAC Role

**GET** `/v1/organizations/rbac_roles/{rbac_role_id}`

Retrieve an RBAC Role by ID.

The RBAC Roles API is available to Claude Enterprise organizations only.

## Path parameters

- `rbac_role_id: string`

  ID of the RBAC Role.

## Headers

- `"anthropic-version": optional string`

  The version of the Claude API you want to use.

  Read more about versioning and our version history [here](https://platform.claude.com/docs/en/api/versioning?sdk=http).

## Returns

- `RBACRole object`

  - `type: "rbac_role"`

    Object type.

    For RBAC Roles, this is always `"rbac_role"`.

    default: rbac_role

  - `id: string`

    ID of the RBAC Role.

  - `created_at: string`

    RFC 3339 datetime string indicating when the RBAC Role was created.

    format: date-time

  - `display_name: string`

    Name of the RBAC Role. For a built-in role, this is Anthropic's name for the access that the role grants. Anthropic may change this name, so to keep a lasting reference to a role, store its `id`.

  - `source: RBACRoleSource`

    Whether the RBAC Role is built-in or custom. More values of `type` may be added, so do not treat every role that is not `built_in` as `custom`.

    - `RBACRoleSourceBuiltIn object`

      - `type: "built_in"`

        Anthropic provisions the RBAC Role, and the organization's administrators cannot change or delete it.

        default: built_in

    - `RBACRoleSourceCustom object`

      - `type: "custom"`

        The organization's administrators can change and delete the RBAC Role.

        default: custom

  - `updated_at: string`

    RFC 3339 datetime string indicating when the RBAC Role was last updated.

    format: date-time

## Errors

Any method can also return the general [HTTP errors](https://platform.claude.com/docs/en/api/errors?sdk=http).

Each code below is the value of `error.details.error_code` in the response body.

- `organization_type_not_supported` (HTTP status 400)

  The endpoint does not support the organization's type. Each endpoint's description says which organization types it supports.

- `parent_organization_required` (HTTP status 400)

  The endpoint serves only organizations that belong to a parent organization, and this organization belongs to none.

- `rbac_role_not_found` (HTTP status 404)

  No RBAC Role with this ID was found.

## Example

```bash
curl https://api.anthropic.com/v1/organizations/rbac_roles/$RBAC_ROLE_ID \
    -H 'anthropic-version: 2026-10-21' \
    -H "Authorization: Bearer $ANTHROPIC_API_KEY"
```

### Response (200)

```json
{
  "id": "rbac_role_016J8xVtKpDq3Wy9ZmN2hR4s",
  "created_at": "2024-10-30T23:58:27.427722Z",
  "display_name": "Project Editor",
  "source": {
    "type": "built_in"
  },
  "type": "rbac_role",
  "updated_at": "2024-10-30T23:58:27.427722Z"
}
```