---
title: Get Service Account
url: https://platform.claude.com/docs/en/api/organization/service_accounts/retrieve
---

# Get Service Account

**GET** `/v1/organizations/service_accounts/{service_account_id}`

**Requires an OAuth access token with the `org:admin` scope**, from `ant auth login --scope org:admin` or a workload identity federation rule; Admin API keys are not accepted. See [Manage WIF with the Admin API](https://platform.claude.com/docs/en/manage-claude/wif-admin-api?sdk=http).

Retrieve a service account by its ID (`svac_...`).

## Path parameters

- `service_account_id: string`

  ID of the service account.

## Headers

- `"anthropic-version": optional string`

  The version of the Claude API you want to use.

  Read more about versioning and our version history [here](https://platform.claude.com/docs/en/api/versioning?sdk=http).

## Returns

- `ServiceAccount object`

  Named non-human identity within the caller's organization.

  A service account is a pure identity: name + org. Authorization lives on
  whatever references it (federation rules).

  - `type: "service_account"`

    default: service_account

  - `id: string`

    Tagged ID of the service account.

  - `archived_at: string or null`

    If set, this service account is archived.

    format: date-time

  - `archived_by_actor_id: string or null`

    Tagged ID (`user_`/`svac_`) of the actor that archived this service account.

  - `created_at: string`

    When this service account was created.

    format: date-time

  - `created_by_actor_id: string or null`

    Tagged ID (`user_`/`svac_`) of the actor that created this service account.

  - `description: string or null`

    Optional free-text description.

  - `name: string`

    Admin-chosen slug identifier.

  - `organization_role: "admin" or "developer"`

    Org-level role. A token with `org:admin` scope can do only what the service account's roles allow. Rules granting `org:admin` are managed in the Console.

    - `"admin"`

    - `"developer"`

  - `updated_at: string`

    When this service account was last updated.

    format: date-time

  - `updated_by_actor_id: string or null`

    Tagged ID (`user_`/`svac_`) of the actor that last updated this service account.

## Example

```bash
curl https://api.anthropic.com/v1/organizations/service_accounts/$SERVICE_ACCOUNT_ID \
    -H 'anthropic-version: 2026-10-21' \
    -H "Authorization: Bearer $ANTHROPIC_API_KEY"
```

### Response (200)

```json
{
  "id": "svac_01SDCCSbTxrXDpWc1phhtcfK",
  "archived_at": "2019-12-27T18:11:19.117Z",
  "archived_by_actor_id": "archived_by_actor_id",
  "created_at": "2024-10-30T23:58:27.427722Z",
  "created_by_actor_id": "created_by_actor_id",
  "description": "description",
  "name": "ci-deploy-bot",
  "organization_role": "admin",
  "type": "service_account",
  "updated_at": "2024-10-30T23:58:27.427722Z",
  "updated_by_actor_id": "updated_by_actor_id"
}
```