---
title: Get Service Account Workspace Member
url: https://platform.claude.com/docs/en/api/organization/workspaces/service_accounts/retrieve
---

# Get Service Account Workspace Member

**GET** `/v1/organizations/workspaces/{workspace_id}/service_accounts/{service_account_id}`

**Requires an OAuth access token with the `org:admin` scope**, from `ant auth login --scope org:admin` or a workload identity federation rule; Admin API keys are not accepted. See [Manage WIF with the Admin API](https://platform.claude.com/docs/en/manage-claude/wif-admin-api?sdk=http).

Retrieve a service account's membership in a workspace.

Returns the membership record, including the service account's
`workspace_role` in this workspace. Archived workspaces return 400. For
the default workspace, returns the implicit (`implicit: true`)
membership when no explicit membership exists; an explicitly added
membership is returned with its assigned role. An archived service
account returns 404.

## Path parameters

- `workspace_id: string`

  ID of the workspace.

- `service_account_id: string`

  ID of the service account.

## Headers

- `"anthropic-version": optional string`

  The version of the Claude API you want to use.

  Read more about versioning and our version history [here](https://platform.claude.com/docs/en/api/versioning?sdk=http).

## Returns

- `ServiceAccountWorkspaceMember object`

  - `type: "service_account_workspace_member"`

    default: service_account_workspace_member

  - `created_by_actor_id: string or null`

    Tagged ID (`user_...`/`svac_...`) of the actor who created this membership.

  - `implicit: boolean or null`

    True when this is the implicit default-workspace membership every service account has when no explicit membership exists. Implicit memberships have role `workspace_user` and cannot be removed.

  - `service_account_id: string`

    Tagged service account ID (`svac_...`).

  - `workspace_id: string`

    Tagged workspace ID (`wrkspc_...`).

  - `workspace_role: WorkspaceRole`

    Role of the service account in this workspace. Service accounts cannot hold the `workspace_billing` role.

    - `"workspace_admin"`

    - `"workspace_billing"`

    - `"workspace_developer"`

    - `"workspace_restricted_developer"`

    - `"workspace_user"`

## Example

```bash
curl https://api.anthropic.com/v1/organizations/workspaces/$WORKSPACE_ID/service_accounts/$SERVICE_ACCOUNT_ID \
    -H 'anthropic-version: 2026-10-21' \
    -H "Authorization: Bearer $ANTHROPIC_API_KEY"
```

### Response (200)

```json
{
  "created_by_actor_id": "created_by_actor_id",
  "implicit": true,
  "service_account_id": "service_account_id",
  "type": "service_account_workspace_member",
  "workspace_id": "workspace_id",
  "workspace_role": "workspace_admin"
}
```