---
title: Get Skill Usage
url: https://platform.claude.com/docs/en/api/organization/analytics/skills/list
---

# Get Skill Usage

**GET** `/v1/organizations/analytics/skills`

Get per-skill usage for a given day, with cursor-based pagination.

Returns skill usage metrics for the organization, sorted by skill name.
Use `group_by[]` to break usage out per member, per RBAC group, or per
product surface, and `filter[]` to scope results; the parameter
descriptions list the supported dimensions. Available to organizations
on a Claude Enterprise plan. Requires an API key with the
`read:analytics` scope.

## Query parameters

- `date: optional string`

  UTC date in YYYY-MM-DD format. The day to get skill usage for. Data is typically available with a 1-day lag (varies by query; the error for a too-recent date names the latest available day) and may be revised by a few percent over the following days. No earlier than 2026-01-01.

  format: date

- `ending_date: optional string`

  UTC date in YYYY-MM-DD format. End of the date range (exclusive); only valid with `starting_date`. Data is typically available with a 1-day lag (varies by query; the error for a too-recent date names the latest available day), so this can be at most today — which is also the default when omitted, resolved once when the first page is served and reused for the rest of the pagination sequence. At most 366 days after `starting_date`.

  format: date

- `"filter[]": optional array of string`

  Filters as `dimension:value`, e.g. `filter[]=rbac_group_id:{id}`. Repeat the param for OR within a dimension and across dimensions for AND. Supported dimensions on this endpoint: `product`, `rbac_group_id`, `share_status`, `skill_name`, `user_id`. Value forms: `product` is one of `chat_cowork_unified`, `chat`, `claude_code`, `cowork`, or `office_agent`; `rbac_group_id` takes the tagged id (`rbac_group_...`, as emitted in responses and by the spend-limits API) or a bare group UUID, and matches users who held the group at any point during each covered UTC day (time-of-usage attribution); `share_status` is one of `organization`, `private`, or `public`; `skill_name` matches case-insensitively; `user_id` takes a tagged user id (`user_...`), as emitted in responses. An unsupported dimension returns 400. At most 100 entries. `chat_cowork_unified` is accepted as a `product` value only where Chat and Cowork unified is available.

  maxItems: 100

- `"group_by[]": optional array of AnalyticsSkillGroupBy`

  Dimensions to break results out by (e.g. `group_by[]=user_id`). Supported on this endpoint: `product`, `rbac_group_id`, `user_id`. Grouped rows carry the requested dimension values as additional fields and paginate like ungrouped responses via `next_page`; an unsupported dimension returns 400. `rbac_group_id` attributes a user to every group they held at any point during each covered UTC day, so grouped rows are not an exclusive partition and can sum above org-level totals. At most 100 entries.

  maxItems: 100

  - `"product"`

  - `"rbac_group_id"`

  - `"user_id"`

- `limit: optional number`

  Number of results per page (1-1000, default 100).

  minimum: 1, maximum: 1000

- `order: optional AnalyticsOrder`

  Sort direction: `asc` or `desc`. Defaults to `asc` for the endpoint's sort column and to `desc` when `order_by` names a metric (a top-N ranking). Applies to `order_by`, or to the endpoint's default sort field when `order_by` is omitted.

  - `"asc"`

  - `"desc"`

- `order_by: optional string`

  Sort field. Supported on this endpoint: `skill_name`, `attributed_list_price`, `distinct_user_count`, `estimated_overage_spend`, `invocation_count`. An unsupported value returns 400. The default is `skill_name`. Sending it, or `order` without `order_by`, returns 400 if the request also has `group_by[]` or a filter on `product`, `rbac_group_id`, or `user_id`.

- `page: optional string`

  Opaque cursor from a previous response's `next_page` field.

- `starting_date: optional string`

  UTC date in YYYY-MM-DD format. Start of a date range (inclusive). Enables rollup mode: one row per entity aggregated over the whole range — addable counters are summed across days, and a distinct count is never summed where summing could double-count (a field's range value is recomputed exactly over the window, approximate with typical error under 2%, null, or — for the creation-event counts, whose per-day values cannot overlap — a per-day sum that is itself exact; each field's own description says which). Use either `date` or `starting_date`, not both. Data is typically available with a 1-day lag (varies by query; the error for a too-recent date names the latest available day) and may be revised by a few percent over the following days. No earlier than 2026-01-01.

  format: date

## Headers

- `"anthropic-version": optional string`

  The version of the Claude API you want to use.

  Read more about versioning and our version history [here](https://platform.claude.com/docs/en/api/versioning?sdk=http).

## Returns

- `data: array of AnalyticsSkillActivity`

  - `attributed_list_price: string or null`

    List-price (rate-card) value of the member requests attributed to this skill, as a decimal string in the minor unit of `currency` (cents for USD), from Claude Code, Cowork, and Office Agent request-level attribution — the value of requests that involved the skill, not the skill's incremental cost. Unlike `estimated_overage_spend` this reflects usage value regardless of how it was funded — seat-covered usage counts — but it is undiscounted and does not tie to billed spend or the organization's spend reporting. claude.ai chat usage carries no request-level attribution and contributes nothing: the field is null on `chat` product rows and on `office_agent` product cuts dated before 2026-06-18 (the Office Agent attribution data-start), and on ungrouped rows it covers the Claude Code + Cowork + Office Agent share only (null when no attributable usage exists). Also null under the same conditions as `estimated_overage_spend` (spend reporting not enabled for this organization, `office_agent` product cuts before the 2026-06-18 data-start). "0" means attributable usage existed but none was attributed to this skill. Addable across days: date-range rollup mode returns the window's sum. On `group_by[]` and `filter[]` shapes both amounts can total below the ungrouped value for the same skill over the same date or range: spend attributed to a member–skill pair with no counted usage on that day is excluded from those cuts.

  - `chat_metrics: AnalyticsSkillChatMetrics`

    Claude.ai activity metrics for a single skill on a given day.

    - `distinct_conversation_skill_used_count: number or null`

      Number of distinct conversations in which the skill was used. A skill counts as used only when it is explicitly activated — the model (or the user, via the skill's slash command) invokes it, reading its instructions into context as part of that activation. Skills that are merely installed or listed as available, or whose content reaches the context without an activation (preloaded, hook-injected, or read as a plain file), are not counted. Approximate (typical error <2%) in date-range mode. Null on aggregated rows where a distinct count cannot be computed.

  - `claude_code_metrics: AnalyticsSkillClaudeCodeMetrics`

    Claude Code activity metrics for a single skill on a given day.

    - `distinct_session_skill_used_count: number or null`

      Number of distinct Claude Code sessions in which the skill was used. A skill counts as used only when it is explicitly activated — the model (or the user, via the skill's slash command) invokes it, reading its instructions into context as part of that activation. Skills that are merely installed or listed as available, or whose content reaches the context without an activation (preloaded, hook-injected, or read as a plain file), are not counted. Approximate (typical error <2%) in date-range mode. Null on aggregated rows where a distinct count cannot be computed.

  - `cowork_metrics: AnalyticsSkillCoworkMetrics`

    Cowork activity metrics for a single skill on a given day.

    - `distinct_session_skill_used_count: number or null`

      Number of distinct Cowork sessions in which the skill was used. A skill counts as used only when it is explicitly activated — the model (or the user, via the skill's slash command) invokes it, reading its instructions into context as part of that activation. Skills that are merely installed or listed as available, or whose content reaches the context without an activation (preloaded, hook-injected, or read as a plain file), are not counted. Approximate (typical error <2%) in date-range mode. Null on aggregated rows where a distinct count cannot be computed.

  - `currency: string or null`

    Currency for this row's monetary fields (`estimated_overage_spend` and `attributed_list_price`), as an uppercase ISO-4217 code. Always "USD" when either amount is populated; null whenever both amounts are null.

  - `distinct_user_count: number`

    Number of distinct users who used the skill on the requested day, or, in date-range mode, over the requested window — recomputed as an exact distinct count over the window, never a sum of per-day values. A skill counts as used only when it is explicitly activated — the model (or the user, via the skill's slash command) invokes it, reading its instructions into context as part of that activation. Skills that are merely installed or listed as available, or whose content reaches the context without an activation (preloaded, hook-injected, or read as a plain file), are not counted.

  - `enable_count: number or null`

    Distinct accounts that enabled this skill on the requested day (claude.ai only — the skill analog of plugin `install_count`). The count is org-wide: null when enable reporting is not enabled for this organization, or when the request scopes to `user_id` / `rbac_group_id` / `product` via `group_by[]` or `filter[]` (an org-wide count would be misleading on per-cut rows). A distinct count, not an event count: summing across days double-counts members who enable the skill on more than one day, so it is also null in date-range rollup mode (`starting_date`/`ending_date`).

  - `estimated_overage_spend: string or null`

    Estimated overage spend attributed to this skill, as a decimal string in the minor unit of `currency` (cents for USD; "1250" is $12.50, fractional cents possible) — an allocation of each member's daily post-discount, pre-credit metered overage spend (the same cost basis as the organization's spend reporting and the Cost & Usage API, so per-skill figures are directly comparable; spend with no skill attribution — including any member-day without skill invocations — is not represented, so skill rows sum to at most those totals) across the skills the member used. Overage only: usage covered by included seat allowances bills nothing and allocates $0 here — see `attributed_list_price` for the funding-independent usage-value companion. Claude Code, Cowork, and Office Agent spend use request-level skill attribution; claude.ai chat spend is approximated proportionally to skill-invoking messages. An estimate, not a billing number — and the cost of the requests/messages that involved the skill, not the skill's incremental cost (the same request would still have cost something without the skill active). "0" means no overage spend was attributed; null when spend reporting is not enabled for this organization, on `office_agent` product cuts dated before 2026-06-18 (the Office Agent attribution data-start). Addable across days: date-range rollup mode (`starting_date`/`ending_date`) returns the window's sum. With `group_by[]=user_id` each row carries the user's own attributed spend. On `group_by[]` and `filter[]` shapes both amounts can total below the ungrouped value for the same skill over the same date or range: spend attributed to a member–skill pair with no counted usage on that day is excluded from those cuts.

  - `invocation_count: number or null`

    Total number of times this skill was invoked on the requested day (the skill analog of plugin `invocation_count`). Unlike `distinct_user_count` — which answers '\# of users' — this is the true '# of uses'. A skill counts as used only when it is explicitly activated — the model (or the user, via the skill's slash command) invokes it, reading its instructions into context as part of that activation. Skills that are merely installed or listed as available, or whose content reaches the context without an activation (preloaded, hook-injected, or read as a plain file), are not counted. Null when invocation reporting is not enabled for this organization. Sum across a date range for total uses in the window — date-range rollup mode (`starting_date`/`ending_date`) returns this sum directly.

  - `office_metrics: AnalyticsSkillOfficeMetrics`

    Office Agent activity metrics for a single skill on a given day, broken out by Office product.

    - `excel: AnalyticsSkillOfficeProductMetrics`

      Office Agent activity metrics for a single skill on a given day within one Office product.

      - `distinct_session_skill_used_count: number or null`

        Number of distinct Office Agent sessions in which the skill was used. A skill counts as used only when it is explicitly activated — the model (or the user, via the skill's slash command) invokes it, reading its instructions into context as part of that activation. Skills that are merely installed or listed as available, or whose content reaches the context without an activation (preloaded, hook-injected, or read as a plain file), are not counted. Approximate (typical error <2%) in date-range mode. Null on aggregated rows where a distinct count cannot be computed.

    - `outlook: AnalyticsSkillOfficeProductMetrics`

      Office Agent activity metrics for a single skill on a given day within one Office product.

    - `powerpoint: AnalyticsSkillOfficeProductMetrics`

      Office Agent activity metrics for a single skill on a given day within one Office product.

    - `word: AnalyticsSkillOfficeProductMetrics`

      Office Agent activity metrics for a single skill on a given day within one Office product.

  - `plugin_id: string or null`

    ID of the plugin that the skill came from, as the Plugins API returns it. Null if that isn't known, and for Anthropic's plugins.

  - `share_status: "organization" or "private" or "public" or null`

    Skill share status (claude.ai only): one of `private`, `organization`, or `public`. Null for skills used only in Claude Code or Office (no per-skill share-status concept) and when share-status reporting is not yet available for the organization. Filterable via `filter[]=share_status:{value}`.

    - `"organization"`

    - `"private"`

    - `"public"`

  - `skill_display_name: string or null`

    Human-readable display name for rows whose `skill_name` is an opaque skill id (user/organization skill types and plugin-delivered skills, whose user-defined names usage reports generally withhold). Organization-shared skills and skills delivered by the organization's own plugins (its plugin marketplaces and its library) resolve; plugin skill names are shown without their 'plugin:' prefix. The literal 'unknown' bucket row gets a fixed 'Unknown skill' label. For a member's own skill (private or personal-plugin) it is null, except when the skill's owner used it from Claude Code or Cowork in the requested period: then it shows the name that client reported at the time. Apart from that, the names of members' own skills are not disclosed to analytics-key holders. Also null for Anthropic-provided plugin skills (not resolved), for an organization skill or plugin whose name can no longer be found (for example, one since deleted), when `skill_name` is already a display name, or when display-name resolution is not enabled for this organization.

  - `skill_name: string`

    Name of the skill

  - `chat_cowork_unified_metrics: optional AnalyticsSkillChatCoworkUnifiedMetrics or null`

    Skill use recorded while members had Chat and Cowork unified (Cowork's features inside claude.ai chat) turned on, split into chat conversations and Cowork sessions. A count is null in date-range mode where it cannot be computed. Omitted from the response where Chat and Cowork unified is not available.

    - `chat: AnalyticsSkillChatCoworkUnifiedChatMetrics`

      A skill's use in chat conversations recorded while members had
      Chat and Cowork unified turned on.

      - `distinct_conversation_skill_used_count: number or null`

        Same measure as `chat_metrics.distinct_conversation_skill_used_count`, for activity recorded while members had Chat and Cowork unified turned on. Approximate (typical error <2%) in date-range mode. Null on aggregated rows where a distinct count cannot be computed.

    - `sessions: AnalyticsSkillChatCoworkUnifiedSessionsMetrics`

      A skill's use in Cowork sessions recorded while members had Chat
      and Cowork unified turned on.

      - `distinct_session_skill_used_count: number or null`

        Same measure as `cowork_metrics.distinct_session_skill_used_count`, for activity recorded while members had Chat and Cowork unified turned on. Approximate (typical error <2%) in date-range mode. Null on aggregated rows where a distinct count cannot be computed.

  - `product: optional string or null`

    Product that produced this row's activity: one of `chat`, `claude_code`, `cowork`, `office_agent`, or `chat_cowork_unified` (Chat and Cowork unified). These are the canonical Cost & Usage product names; an `office_agent` row's per-surface breakdown is in its `office_metrics`. On `/plugins` only `cowork`, `claude_code` and `chat_cowork_unified` occur (the only surfaces with plugin attribution); on `/artifacts` only `chat`, `claude_code`, `cowork` and `chat_cowork_unified` occur (the surfaces that create artifacts); `/apps/chat/projects` does not support the product dimension (a `product` entry in `group_by[]` or `filter[]` there is rejected). Present only when the request grouped by `product`.

  - `rbac_group_id: optional string or null`

    Tagged RBAC group identifier (`rbac_group_...`), matching the spend-limits API spelling. Present only when the request grouped by `rbac_group_id`.

  - `rbac_group_name: optional string or null`

    Resolved RBAC group display name, alongside `rbac_group_id` when name resolution is available. Null if the group has been deleted or its name could not be resolved; `rbac_group_id` remains the stable key.

  - `user_id: optional string or null`

    Tagged user identifier (e.g. `user_...`). Present only when the request grouped by `user_id`.

- `next_page: string or null`

  Opaque cursor for the next page, or null if no more results

## Example

```bash
curl https://api.anthropic.com/v1/organizations/analytics/skills \
    -H 'anthropic-version: 2026-10-21' \
    -H "Authorization: Bearer $ANTHROPIC_API_KEY"
```

### Response (200)

```json
{
  "data": [
    {
      "attributed_list_price": "attributed_list_price",
      "chat_metrics": {
        "distinct_conversation_skill_used_count": 0
      },
      "claude_code_metrics": {
        "distinct_session_skill_used_count": 0
      },
      "cowork_metrics": {
        "distinct_session_skill_used_count": 0
      },
      "currency": "currency",
      "distinct_user_count": 0,
      "enable_count": 0,
      "estimated_overage_spend": "estimated_overage_spend",
      "invocation_count": 0,
      "office_metrics": {
        "excel": {
          "distinct_session_skill_used_count": 0
        },
        "outlook": {
          "distinct_session_skill_used_count": 0
        },
        "powerpoint": {
          "distinct_session_skill_used_count": 0
        },
        "word": {
          "distinct_session_skill_used_count": 0
        }
      },
      "plugin_id": "plugin_id",
      "share_status": "organization",
      "skill_display_name": "skill_display_name",
      "skill_name": "skill_name",
      "chat_cowork_unified_metrics": {
        "chat": {
          "distinct_conversation_skill_used_count": 0
        },
        "sessions": {
          "distinct_session_skill_used_count": 0
        }
      },
      "product": "product",
      "rbac_group_id": "rbac_group_id",
      "rbac_group_name": "rbac_group_name",
      "user_id": "user_id"
    }
  ],
  "next_page": "next_page"
}
```