---
title: Get Spend Limit Increase Request
url: https://platform.claude.com/docs/en/api/organization/spend_limits/increase_requests/retrieve
---

# Get Spend Limit Increase Request

**GET** `/v1/organizations/spend_limit_increase_requests/{spend_limit_increase_request_id}`

Retrieve a spend limit increase request.

While `pending`, the response includes a live `spend_summary` for the
requester at the request's period.

## Path parameters

- `spend_limit_increase_request_id: string`

  ID of the spend limit increase request.

## Headers

- `"anthropic-version": optional string`

  The version of the Claude API you want to use.

  Read more about versioning and our version history [here](https://platform.claude.com/docs/en/api/versioning?sdk=http).

## Returns

- `SpendLimitIncreaseRequest object`

  - `type: "spend_limit_increase_request"`

    default: spend_limit_increase_request

  - `id: string`

  - `actor: SpendLimitIncreaseRequestActor`

    Who submitted the increase request.

    - `SpendLimitUserActor object`

      A user within the organization. `name` and `email_address` are
      null when the underlying account is unavailable or has been deleted;
      `deleted` is true only for deleted accounts.

      - `type: "user_actor"`

        Actor type. Always `user_actor`.

        default: user_actor

      - `deleted: boolean`

        True only when the underlying account has been deleted.

        default: false

      - `email_address: string or null`

        The user's email address. Null when the account is unavailable or has been deleted.

      - `name: string or null`

        The user's current display name. Null when the account is unavailable, has been deleted, or has no name set.

      - `user_id: string`

        Tagged ID of the user.

    - `SpendLimitScopedAPIKeyActor object`

      A scoped Admin API key acting on behalf of the organization.

      - `type: "scoped_api_key_actor"`

        default: scoped_api_key_actor

      - `scoped_api_key_id: string`

  - `created_at: string`

    format: date-time

  - `period: SpendLimitPeriod`

    - `"daily"`

    - `"monthly"`

    - `"weekly"`

  - `resolution: SpendLimitIncreaseRequestResolution or null`

    How the request was resolved, or `null` while it is pending.

    - `SpendLimitIncreaseRequestDecisionResolution object`

      The request was resolved in some way other than automatic approval: an
      approve or deny call to this API, an admin's action in claude.ai, or an
      action by Anthropic.

      - `type: "decision"`

        Always `decision` for this variant.

        default: decision

    - `SpendLimitIncreaseRequestAutoApprovalResolution object`

      The request was approved automatically under the organization's
      auto-approval setting. The member's per-user limit for the request's
      `period` was raised by a fixed amount for the rest of that period. While
      the raise is in place, that limit's `auto_raise` field says when it
      expires.

      - `type: "auto_approval"`

        Always `auto_approval` for this variant.

        default: auto_approval

      - `amount: string`

        The per-user limit the approval set, as a non-negative integer decimal string in the minor unit of `currency`.

      - `currency: string`

        ISO 4217 code of the currency of `amount` and `increase_amount`.

      - `increase_amount: string`

        What the approval added to the limit that stopped the member, as a non-negative integer decimal string in the minor unit of `currency`.

  - `resolved_at: string or null`

    format: date-time

  - `resolved_by: SpendLimitIncreaseRequestResolvedBy or null`

    Who approved or denied the increase request.

    - `SpendLimitUserActor object`

      A user within the organization. `name` and `email_address` are
      null when the underlying account is unavailable or has been deleted;
      `deleted` is true only for deleted accounts.

    - `SpendLimitScopedAPIKeyActor object`

      A scoped Admin API key acting on behalf of the organization.

  - `spend_summary: SpendSummary or null`

    Per-member effective-limit report row (`GET /spend_limits/effective`).

    - `actor: SpendLimitUserActor or SpendLimitScopedAPIKeyActor`

      - `SpendLimitUserActor object`

        A user within the organization. `name` and `email_address` are
        null when the underlying account is unavailable or has been deleted;
        `deleted` is true only for deleted accounts.

      - `SpendLimitScopedAPIKeyActor object`

        A scoped Admin API key acting on behalf of the organization.

    - `amount: string or null`

      Effective limit amount as a non-negative integer decimal string in the minor unit of `currency` (cents for USD). `null` means no limit applies for this row's `period` — each period resolves independently, so another period may still cap this member.

    - `auto_raise: SpendLimitAutoRaise or null`

      The `auto_raise` of the limit that `spend_limit_id` identifies: `null` unless `source` is the member's own per-user limit (type `user`) and that limit has an automatic raise.

      - `expires_at: string`

        RFC 3339 datetime at which the raise expires: the start of the limit's next period. The limit keeps the raised amount until Anthropic reverts it some time later, so this can be in the past.

        format: date-time

      - `reverts_to: SpendLimitAutoRaiseRevertsTo`

        What the revert does: restore the member's earlier per-user amount, or remove this limit so an inherited one applies again.

        - `SpendLimitAutoRaiseRevertsToAmount object`

          The member had a per-user limit before the raise. The revert restores
          this amount.

          - `type: "amount"`

            Always `amount` for this variant.

            default: amount

          - `amount: string`

            The per-user limit the member had before the raise, as a non-negative integer decimal string in the minor unit of the limit's `currency`.

        - `SpendLimitAutoRaiseRevertsToInherited object`

          The member had no per-user limit for this period before the raise. The
          revert removes this limit, and any inherited limit applies again.

          - `type: "inherited"`

            Always `inherited` for this variant.

            default: inherited

      - `spend_limit_increase_request_id: string`

        Tagged ID (`slir_...`) of the spend-limit increase request whose automatic approval set this limit.

    - `currency: string`

      ISO 4217 code of the organization's billing currency; the unit for `amount` and `period_to_date_spend`.

    - `period: SpendLimitPeriod`

      Period this row's effective limit and spend are reported for.

    - `period_to_date_spend: string`

      The member's spend so far in the current period, as a non-negative decimal string in the minor unit of `currency` (cents for USD). May carry fractional minor units up to three decimal places (e.g. `"12050.5"`) — metered usage is not rounded to whole cents. Reads as `"0"` when the spend reading is temporarily unavailable.

    - `scope: SpendLimitUserScope or SpendLimitSeatTierScope or SpendLimitRBACGroupScope or 4 more`

      - `SpendLimitUserScope object`

        Scope selecting a single member of the organization.

        - `type: "user"`

          Scope type. Always `user` for this scope.

          default: user

        - `user_id: string`

          Tagged ID of the member the spend limit applies to.

      - `SpendLimitSeatTierScope object`

        - `type: "seat_tier"`

          default: seat_tier

        - `seat_tier: string`

      - `SpendLimitRBACGroupScope object`

        - `type: "rbac_group"`

          default: rbac_group

        - `rbac_group_id: string`

      - `SpendLimitOrganizationServiceScope object`

        - `type: "organization_service"`

          default: organization_service

        - `service: string`

      - `SpendLimitOrganizationScope object`

        - `type: "organization"`

          default: organization

      - `SpendLimitWorkspaceScope object`

        Scope selecting one workspace of a Claude Console organization.

        - `type: "workspace"`

          Scope type. Always `workspace` for this scope.

          default: workspace

        - `workspace_id: string`

          Tagged ID of the workspace the spend limit applies to.

      - `SpendLimitUsageTierScope object`

        Scope of the monthly spend cap Anthropic sets for a Claude Console
        organization from its usage tier, or a higher cap Anthropic granted the
        organization. Read-only; its `created_at` and `updated_at` are the
        organization's creation time, so `amount` can change while `updated_at` stays
        the same.

        - `type: "usage_tier"`

          Scope type. Always `usage_tier` for this scope.

          default: usage_tier

    - `source: SpendLimitUserScope or SpendLimitSeatTierScope or SpendLimitRBACGroupScope or 4 more`

      - `SpendLimitUserScope object`

        Scope selecting a single member of the organization.

      - `SpendLimitSeatTierScope object`

      - `SpendLimitRBACGroupScope object`

      - `SpendLimitOrganizationServiceScope object`

      - `SpendLimitOrganizationScope object`

      - `SpendLimitWorkspaceScope object`

        Scope selecting one workspace of a Claude Console organization.

      - `SpendLimitUsageTierScope object`

        Scope of the monthly spend cap Anthropic sets for a Claude Console
        organization from its usage tier, or a higher cap Anthropic granted the
        organization. Read-only; its `created_at` and `updated_at` are the
        organization's creation time, so `amount` can change while `updated_at` stays
        the same.

    - `spend_limit_id: string`

  - `status: SpendLimitIncreaseRequestStatus`

    - `"approved"`

    - `"denied"`

    - `"pending"`

## Example

```bash
curl https://api.anthropic.com/v1/organizations/spend_limit_increase_requests/$SPEND_LIMIT_INCREASE_REQUEST_ID \
    -H 'anthropic-version: 2026-10-21' \
    -H "Authorization: Bearer $ANTHROPIC_API_KEY"
```

### Response (200)

```json
{
  "id": "id",
  "actor": {
    "deleted": true,
    "email_address": "email_address",
    "name": "name",
    "type": "user_actor",
    "user_id": "user_01WxYzAbCdEfGhJkMnPqRsTu"
  },
  "created_at": "2019-12-27T18:11:19.117Z",
  "period": "daily",
  "resolution": {
    "type": "decision"
  },
  "resolved_at": "2019-12-27T18:11:19.117Z",
  "resolved_by": {
    "deleted": true,
    "email_address": "email_address",
    "name": "name",
    "type": "user_actor",
    "user_id": "user_01WxYzAbCdEfGhJkMnPqRsTu"
  },
  "spend_summary": {
    "actor": {
      "deleted": true,
      "email_address": "email_address",
      "name": "name",
      "type": "user_actor",
      "user_id": "user_01WxYzAbCdEfGhJkMnPqRsTu"
    },
    "amount": "50000",
    "auto_raise": {
      "expires_at": "2019-12-27T18:11:19.117Z",
      "reverts_to": {
        "amount": "50000",
        "type": "amount"
      },
      "spend_limit_increase_request_id": "spend_limit_increase_request_id"
    },
    "currency": "USD",
    "period": "daily",
    "period_to_date_spend": "12050.5",
    "scope": {
      "type": "user",
      "user_id": "user_01WxYzAbCdEfGhJkMnPqRsTu"
    },
    "source": {
      "type": "user",
      "user_id": "user_01WxYzAbCdEfGhJkMnPqRsTu"
    },
    "spend_limit_id": "spend_limit_id"
  },
  "status": "approved",
  "type": "spend_limit_increase_request"
}
```