---
title: Get User
url: https://platform.claude.com/docs/en/api/organization/users/retrieve
---

# Get User

**GET** `/v1/organizations/users/{user_id}`

Retrieve a member of the organization by user ID.

## Path parameters

- `user_id: string`

  ID of the User.

## Headers

- `"anthropic-version": optional string`

  The version of the Claude API you want to use.

  Read more about versioning and our version history [here](https://platform.claude.com/docs/en/api/versioning?sdk=http).

## Returns

- `OrganizationUser object`

  - `type: "user"`

    Object type.

    For Users, this is always `"user"`.

    default: user

  - `id: string`

    ID of the User.

  - `added_at: string`

    RFC 3339 datetime string indicating when the User joined the Organization.

    format: date-time

  - `email: string`

    Email of the User.

  - `name: string`

    Name of the User.

  - `role: OrganizationRole`

    Organization role of the User.

    - `"admin"`

    - `"billing"`

    - `"claude_code_user"`

    - `"developer"`

    - `"managed"`

    - `"membership_admin"`

    - `"owner"`

    - `"primary_owner"`

    - `"user"`

## Example

```bash
curl https://api.anthropic.com/v1/organizations/users/$USER_ID \
    -H 'anthropic-version: 2026-10-21' \
    -H "Authorization: Bearer $ANTHROPIC_API_KEY"
```

### Response (200)

```json
{
  "id": "user_01WxYzAbCdEfGhJkMnPqRsTu",
  "added_at": "2024-10-30T23:58:27.427722Z",
  "email": "user@example.com",
  "name": "Jane Doe",
  "role": "admin",
  "type": "user"
}
```