---
title: Get Workspace
url: https://platform.claude.com/docs/en/api/organization/workspaces/retrieve
---

# Get Workspace

**GET** `/v1/organizations/workspaces/{workspace_id}`

Get Workspace

## Path parameters

- `workspace_id: string`

  ID of the Workspace.

## Headers

- `"anthropic-version": optional string`

  The version of the Claude API you want to use.

  Read more about versioning and our version history [here](https://platform.claude.com/docs/en/api/versioning?sdk=http).

## Returns

- `Workspace object`

  - `type: "workspace"`

    Object type.

    For Workspaces, this is always `"workspace"`.

    default: workspace

  - `id: string`

    ID of the Workspace.

  - `archived_at: string or null`

    RFC 3339 datetime string indicating when the Workspace was archived, or `null` if the Workspace is not archived.

    format: date-time

  - `compartment_id: string`

    Identifier for this Workspace's encryption compartment. When you configure an
    AWS KMS customer-managed encryption key (CMEK) that isn't bound to a user
    profile, reference this value in your KMS key-policy condition so the key is
    scoped to this compartment. On GCP and Azure, Anthropic enforces the compartment
    binding automatically; you do not need to reference this value in your key
    configuration. See the CMEK integration guide for the required key
    configuration; unless your organization is on Claude Platform on AWS, it
    includes a separate value used during key validation. On Claude Platform on AWS
    there is no separate validation value: your organization's own key is validated
    against this Workspace's own value when it is attached, so if its key policy
    uses the compartment condition, add this value to it before attaching the key.

  - `created_at: string`

    RFC 3339 datetime string indicating when the Workspace was created.

    format: date-time

  - `data_residency: DataResidency`

    Data residency configuration.

    - `allowed_inference_geos: array of AllowedInferenceGeo or "unrestricted"`

      Permitted inference geo values. 'unrestricted' means all geos are allowed.

      - `Geos = array of AllowedInferenceGeo`

        - `"global"`

        - `"us"`

      - `"unrestricted"`

    - `default_inference_geo: "global" or "us"`

      Default inference geo applied when requests omit the parameter.

      - `"global"`

      - `"us"`

    - `workspace_geo: "us"`

      Geographic region for workspace data storage. Immutable after creation.

  - `display_color: string`

    Hex color code representing the Workspace in the Anthropic Console.

  - `external_key_id: string or null`

    ID of the customer-managed encryption key (CMEK) configuration to use for this
    Workspace. Setting this field requires CMEK to be enabled for your
    organization. When set, data stored for this Workspace is encrypted with the
    referenced key. Create key configurations with the External Keys API. On
    Claude Platform on AWS the value for an AWS KMS key is the key's ARN, and your
    organization's own key must be a single-Region key in the same Region as the
    Workspace. If that key is outside the Workspace's AWS account, it can be attached
    only by updating an active Workspace. On that platform the key is validated
    against this Workspace when it is attached, so a key-policy problem is reported
    as an error on this request. This field is write-once: once a key is attached to
    a Workspace it cannot be detached or replaced. To rotate key material, rotate
    the underlying key on your cloud KMS; the `external_key_id` stays the same.

  - `name: string`

    Name of the Workspace.

  - `tags: map[string]`

    User-defined tags as string key-value pairs. Keys may not begin with `anthropic`.

  - `user_profile_id: string or null`

    ID of the user profile attached to the Workspace, or null if it has none. Every inference request through a Workspace that has a user profile must name that profile.

## Example

```bash
curl https://api.anthropic.com/v1/organizations/workspaces/$WORKSPACE_ID \
    -H 'anthropic-version: 2026-10-21' \
    -H "Authorization: Bearer $ANTHROPIC_API_KEY"
```

### Response (200)

```json
{
  "id": "wrkspc_01AbCdEfGhJkLmNpQrStUvWx",
  "archived_at": "2024-11-01T23:59:27.427722Z",
  "compartment_id": "f8a7b6c5-4d3e-4f1a-8b9c-0d1e2f3a4b5c",
  "created_at": "2024-10-30T23:58:27.427722Z",
  "data_residency": {
    "allowed_inference_geos": "unrestricted",
    "default_inference_geo": "global",
    "workspace_geo": "us"
  },
  "display_color": "#6C5BB9",
  "external_key_id": "ekey_01SDCCSbTxrXDpWc1phhtcfK",
  "name": "Workspace Name",
  "tags": {
    "env": "prod",
    "team": "platform"
  },
  "type": "workspace",
  "user_profile_id": "uprof_01SDCCSbTxrXDpWc1phhtcfK"
}
```

## Example (Claude Platform on AWS)

```bash
curl https://aws-external-anthropic.$AWS_REGION.api.aws/v1/organizations/workspaces/$WORKSPACE_ID \
    -H 'anthropic-version: 2026-10-21' \
    --aws-sigv4 "aws:amz:$AWS_REGION:aws-external-anthropic" \
    --user "$AWS_ACCESS_KEY_ID:$AWS_SECRET_ACCESS_KEY" \
    -H "x-amz-security-token: $AWS_SESSION_TOKEN" \
    -H "anthropic-workspace-id: $ANTHROPIC_AWS_WORKSPACE_ID"
```

## Example (Google Cloud, Anthropic managed)

```bash
curl https://claude.googleapis.com/v1/projects/$ANTHROPIC_GOOGLE_CLOUD_PROJECT/locations/global/claudeOrganization/invoke/v1/organizations/workspaces/$WORKSPACE_ID \
    -H 'anthropic-version: 2026-10-21' \
    -H "Authorization: Bearer $(gcloud auth application-default print-access-token)"
```