---
title: Get Workspace Member
url: https://platform.claude.com/docs/en/api/organization/workspaces/members/retrieve
---

# Get Workspace Member

**GET** `/v1/organizations/workspaces/{workspace_id}/members/{user_id}`

Get Workspace Member

## Path parameters

- `workspace_id: string`

  ID of the Workspace.

- `user_id: string`

  ID of the User.

## Headers

- `"anthropic-version": optional string`

  The version of the Claude API you want to use.

  Read more about versioning and our version history [here](https://platform.claude.com/docs/en/api/versioning?sdk=http).

## Returns

- `WorkspaceMember object`

  - `type: "workspace_member"`

    Object type.

    For Workspace Members, this is always `"workspace_member"`.

    default: workspace_member

  - `user_id: string`

    ID of the User.

  - `workspace_id: string`

    ID of the Workspace.

  - `workspace_role: WorkspaceRole`

    Role of the Workspace Member.

    - `"workspace_admin"`

    - `"workspace_billing"`

    - `"workspace_developer"`

    - `"workspace_restricted_developer"`

    - `"workspace_user"`

## Example

```bash
curl https://api.anthropic.com/v1/organizations/workspaces/$WORKSPACE_ID/members/$USER_ID \
    -H 'anthropic-version: 2026-10-21' \
    -H "Authorization: Bearer $ANTHROPIC_API_KEY"
```

### Response (200)

```json
{
  "type": "workspace_member",
  "user_id": "user_01WxYzAbCdEfGhJkMnPqRsTu",
  "workspace_id": "wrkspc_01AbCdEfGhJkLmNpQrStUvWx",
  "workspace_role": "workspace_admin"
}
```