---
title: Increase Requests
url: https://platform.claude.com/docs/en/api/organization/spend_limits/increase_requests
---

# Increase Requests

## List Spend Limit Increase Requests

**GET** `/v1/organizations/spend_limit_increase_requests`

List spend limit increase requests, most recent first.

Pending requests include a live `spend_summary` for the requester.
Requests whose requester is no longer a member are excluded.

### Query parameters

- `"actor_ids[]": optional array of string`

  Filter by requester, as `user_...` tagged IDs.

- `limit: optional number`

  default: 20, minimum: 1, maximum: 1000

- `page: optional string`

  Opaque cursor from a previous response's `next_page`.

- `"status[]": optional array of SpendLimitIncreaseRequestStatus`

  Filter by status. Omit to return all.

  - `"approved"`

  - `"denied"`

  - `"pending"`

### Headers

- `"anthropic-version": optional string`

  The version of the Claude API you want to use.

  Read more about versioning and our version history [here](https://platform.claude.com/docs/en/api/versioning?sdk=http).

### Returns

- `data: array of SpendLimitIncreaseRequest`

  - `type: "spend_limit_increase_request"`

    default: spend_limit_increase_request

  - `id: string`

  - `actor: SpendLimitIncreaseRequestActor`

    Who submitted the increase request.

    - `SpendLimitUserActor object`

      A user within the organization. `name` and `email_address` are
      null when the underlying account is unavailable or has been deleted;
      `deleted` is true only for deleted accounts.

      - `type: "user_actor"`

        Actor type. Always `user_actor`.

        default: user_actor

      - `deleted: boolean`

        True only when the underlying account has been deleted.

        default: false

      - `email_address: string or null`

        The user's email address. Null when the account is unavailable or has been deleted.

      - `name: string or null`

        The user's current display name. Null when the account is unavailable, has been deleted, or has no name set.

      - `user_id: string`

        Tagged ID of the user.

    - `SpendLimitScopedAPIKeyActor object`

      A scoped Admin API key acting on behalf of the organization.

      - `type: "scoped_api_key_actor"`

        default: scoped_api_key_actor

      - `scoped_api_key_id: string`

  - `created_at: string`

    format: date-time

  - `period: SpendLimitPeriod`

    - `"daily"`

    - `"monthly"`

    - `"weekly"`

  - `resolution: SpendLimitIncreaseRequestResolution or null`

    How the request was resolved, or `null` while it is pending.

    - `SpendLimitIncreaseRequestDecisionResolution object`

      The request was resolved in some way other than automatic approval: an
      approve or deny call to this API, an admin's action in claude.ai, or an
      action by Anthropic.

      - `type: "decision"`

        Always `decision` for this variant.

        default: decision

    - `SpendLimitIncreaseRequestAutoApprovalResolution object`

      The request was approved automatically under the organization's
      auto-approval setting. The member's per-user limit for the request's
      `period` was raised by a fixed amount for the rest of that period. While
      the raise is in place, that limit's `auto_raise` field says when it
      expires.

      - `type: "auto_approval"`

        Always `auto_approval` for this variant.

        default: auto_approval

      - `amount: string`

        The per-user limit the approval set, as a non-negative integer decimal string in the minor unit of `currency`.

      - `currency: string`

        ISO 4217 code of the currency of `amount` and `increase_amount`.

      - `increase_amount: string`

        What the approval added to the limit that stopped the member, as a non-negative integer decimal string in the minor unit of `currency`.

  - `resolved_at: string or null`

    format: date-time

  - `resolved_by: SpendLimitIncreaseRequestResolvedBy or null`

    Who approved or denied the increase request.

    - `SpendLimitUserActor object`

      A user within the organization. `name` and `email_address` are
      null when the underlying account is unavailable or has been deleted;
      `deleted` is true only for deleted accounts.

    - `SpendLimitScopedAPIKeyActor object`

      A scoped Admin API key acting on behalf of the organization.

  - `spend_summary: SpendSummary or null`

    Per-member effective-limit report row (`GET /spend_limits/effective`).

    - `actor: SpendLimitUserActor or SpendLimitScopedAPIKeyActor`

      - `SpendLimitUserActor object`

        A user within the organization. `name` and `email_address` are
        null when the underlying account is unavailable or has been deleted;
        `deleted` is true only for deleted accounts.

      - `SpendLimitScopedAPIKeyActor object`

        A scoped Admin API key acting on behalf of the organization.

    - `amount: string or null`

      Effective limit amount as a non-negative integer decimal string in the minor unit of `currency` (cents for USD). `null` means no limit applies for this row's `period` — each period resolves independently, so another period may still cap this member.

    - `auto_raise: SpendLimitAutoRaise or null`

      The `auto_raise` of the limit that `spend_limit_id` identifies: `null` unless `source` is the member's own per-user limit (type `user`) and that limit has an automatic raise.

      - `expires_at: string`

        RFC 3339 datetime at which the raise expires: the start of the limit's next period. The limit keeps the raised amount until Anthropic reverts it some time later, so this can be in the past.

        format: date-time

      - `reverts_to: SpendLimitAutoRaiseRevertsTo`

        What the revert does: restore the member's earlier per-user amount, or remove this limit so an inherited one applies again.

        - `SpendLimitAutoRaiseRevertsToAmount object`

          The member had a per-user limit before the raise. The revert restores
          this amount.

          - `type: "amount"`

            Always `amount` for this variant.

            default: amount

          - `amount: string`

            The per-user limit the member had before the raise, as a non-negative integer decimal string in the minor unit of the limit's `currency`.

        - `SpendLimitAutoRaiseRevertsToInherited object`

          The member had no per-user limit for this period before the raise. The
          revert removes this limit, and any inherited limit applies again.

          - `type: "inherited"`

            Always `inherited` for this variant.

            default: inherited

      - `spend_limit_increase_request_id: string`

        Tagged ID (`slir_...`) of the spend-limit increase request whose automatic approval set this limit.

    - `currency: string`

      ISO 4217 code of the organization's billing currency; the unit for `amount` and `period_to_date_spend`.

    - `period: SpendLimitPeriod`

      Period this row's effective limit and spend are reported for.

    - `period_to_date_spend: string`

      The member's spend so far in the current period, as a non-negative decimal string in the minor unit of `currency` (cents for USD). May carry fractional minor units up to three decimal places (e.g. `"12050.5"`) — metered usage is not rounded to whole cents. Reads as `"0"` when the spend reading is temporarily unavailable.

    - `scope: SpendLimitUserScope or SpendLimitSeatTierScope or SpendLimitRBACGroupScope or 4 more`

      - `SpendLimitUserScope object`

        Scope selecting a single member of the organization.

        - `type: "user"`

          Scope type. Always `user` for this scope.

          default: user

        - `user_id: string`

          Tagged ID of the member the spend limit applies to.

      - `SpendLimitSeatTierScope object`

        - `type: "seat_tier"`

          default: seat_tier

        - `seat_tier: string`

      - `SpendLimitRBACGroupScope object`

        - `type: "rbac_group"`

          default: rbac_group

        - `rbac_group_id: string`

      - `SpendLimitOrganizationServiceScope object`

        - `type: "organization_service"`

          default: organization_service

        - `service: string`

      - `SpendLimitOrganizationScope object`

        - `type: "organization"`

          default: organization

      - `SpendLimitWorkspaceScope object`

        Scope selecting one workspace of a Claude Console organization.

        - `type: "workspace"`

          Scope type. Always `workspace` for this scope.

          default: workspace

        - `workspace_id: string`

          Tagged ID of the workspace the spend limit applies to.

      - `SpendLimitUsageTierScope object`

        Scope of the monthly spend cap Anthropic sets for a Claude Console
        organization from its usage tier, or a higher cap Anthropic granted the
        organization. Read-only; its `created_at` and `updated_at` are the
        organization's creation time, so `amount` can change while `updated_at` stays
        the same.

        - `type: "usage_tier"`

          Scope type. Always `usage_tier` for this scope.

          default: usage_tier

    - `source: SpendLimitUserScope or SpendLimitSeatTierScope or SpendLimitRBACGroupScope or 4 more`

      - `SpendLimitUserScope object`

        Scope selecting a single member of the organization.

      - `SpendLimitSeatTierScope object`

      - `SpendLimitRBACGroupScope object`

      - `SpendLimitOrganizationServiceScope object`

      - `SpendLimitOrganizationScope object`

      - `SpendLimitWorkspaceScope object`

        Scope selecting one workspace of a Claude Console organization.

      - `SpendLimitUsageTierScope object`

        Scope of the monthly spend cap Anthropic sets for a Claude Console
        organization from its usage tier, or a higher cap Anthropic granted the
        organization. Read-only; its `created_at` and `updated_at` are the
        organization's creation time, so `amount` can change while `updated_at` stays
        the same.

    - `spend_limit_id: string`

  - `status: SpendLimitIncreaseRequestStatus`

    - `"approved"`

    - `"denied"`

    - `"pending"`

- `next_page: string or null`

### Example

```bash
curl https://api.anthropic.com/v1/organizations/spend_limit_increase_requests \
    -H 'anthropic-version: 2026-10-21' \
    -H "Authorization: Bearer $ANTHROPIC_API_KEY"
```

#### Response (200)

```json
{
  "data": [
    {
      "id": "id",
      "actor": {
        "deleted": true,
        "email_address": "email_address",
        "name": "name",
        "type": "user_actor",
        "user_id": "user_01WxYzAbCdEfGhJkMnPqRsTu"
      },
      "created_at": "2019-12-27T18:11:19.117Z",
      "period": "daily",
      "resolution": {
        "type": "decision"
      },
      "resolved_at": "2019-12-27T18:11:19.117Z",
      "resolved_by": {
        "deleted": true,
        "email_address": "email_address",
        "name": "name",
        "type": "user_actor",
        "user_id": "user_01WxYzAbCdEfGhJkMnPqRsTu"
      },
      "spend_summary": {
        "actor": {
          "deleted": true,
          "email_address": "email_address",
          "name": "name",
          "type": "user_actor",
          "user_id": "user_01WxYzAbCdEfGhJkMnPqRsTu"
        },
        "amount": "50000",
        "auto_raise": {
          "expires_at": "2019-12-27T18:11:19.117Z",
          "reverts_to": {
            "amount": "50000",
            "type": "amount"
          },
          "spend_limit_increase_request_id": "spend_limit_increase_request_id"
        },
        "currency": "USD",
        "period": "daily",
        "period_to_date_spend": "12050.5",
        "scope": {
          "type": "user",
          "user_id": "user_01WxYzAbCdEfGhJkMnPqRsTu"
        },
        "source": {
          "type": "user",
          "user_id": "user_01WxYzAbCdEfGhJkMnPqRsTu"
        },
        "spend_limit_id": "spend_limit_id"
      },
      "status": "approved",
      "type": "spend_limit_increase_request"
    }
  ],
  "next_page": "next_page"
}
```

## Get Spend Limit Increase Request

**GET** `/v1/organizations/spend_limit_increase_requests/{spend_limit_increase_request_id}`

Retrieve a spend limit increase request.

While `pending`, the response includes a live `spend_summary` for the
requester at the request's period.

### Path parameters

- `spend_limit_increase_request_id: string`

  ID of the spend limit increase request.

### Headers

- `"anthropic-version": optional string`

  The version of the Claude API you want to use.

  Read more about versioning and our version history [here](https://platform.claude.com/docs/en/api/versioning?sdk=http).

### Returns

- `SpendLimitIncreaseRequest object`

  - `type: "spend_limit_increase_request"`

    default: spend_limit_increase_request

  - `id: string`

  - `actor: SpendLimitIncreaseRequestActor`

    Who submitted the increase request.

    - `SpendLimitUserActor object`

      A user within the organization. `name` and `email_address` are
      null when the underlying account is unavailable or has been deleted;
      `deleted` is true only for deleted accounts.

      - `type: "user_actor"`

        Actor type. Always `user_actor`.

        default: user_actor

      - `deleted: boolean`

        True only when the underlying account has been deleted.

        default: false

      - `email_address: string or null`

        The user's email address. Null when the account is unavailable or has been deleted.

      - `name: string or null`

        The user's current display name. Null when the account is unavailable, has been deleted, or has no name set.

      - `user_id: string`

        Tagged ID of the user.

    - `SpendLimitScopedAPIKeyActor object`

      A scoped Admin API key acting on behalf of the organization.

      - `type: "scoped_api_key_actor"`

        default: scoped_api_key_actor

      - `scoped_api_key_id: string`

  - `created_at: string`

    format: date-time

  - `period: SpendLimitPeriod`

    - `"daily"`

    - `"monthly"`

    - `"weekly"`

  - `resolution: SpendLimitIncreaseRequestResolution or null`

    How the request was resolved, or `null` while it is pending.

    - `SpendLimitIncreaseRequestDecisionResolution object`

      The request was resolved in some way other than automatic approval: an
      approve or deny call to this API, an admin's action in claude.ai, or an
      action by Anthropic.

      - `type: "decision"`

        Always `decision` for this variant.

        default: decision

    - `SpendLimitIncreaseRequestAutoApprovalResolution object`

      The request was approved automatically under the organization's
      auto-approval setting. The member's per-user limit for the request's
      `period` was raised by a fixed amount for the rest of that period. While
      the raise is in place, that limit's `auto_raise` field says when it
      expires.

      - `type: "auto_approval"`

        Always `auto_approval` for this variant.

        default: auto_approval

      - `amount: string`

        The per-user limit the approval set, as a non-negative integer decimal string in the minor unit of `currency`.

      - `currency: string`

        ISO 4217 code of the currency of `amount` and `increase_amount`.

      - `increase_amount: string`

        What the approval added to the limit that stopped the member, as a non-negative integer decimal string in the minor unit of `currency`.

  - `resolved_at: string or null`

    format: date-time

  - `resolved_by: SpendLimitIncreaseRequestResolvedBy or null`

    Who approved or denied the increase request.

    - `SpendLimitUserActor object`

      A user within the organization. `name` and `email_address` are
      null when the underlying account is unavailable or has been deleted;
      `deleted` is true only for deleted accounts.

    - `SpendLimitScopedAPIKeyActor object`

      A scoped Admin API key acting on behalf of the organization.

  - `spend_summary: SpendSummary or null`

    Per-member effective-limit report row (`GET /spend_limits/effective`).

    - `actor: SpendLimitUserActor or SpendLimitScopedAPIKeyActor`

      - `SpendLimitUserActor object`

        A user within the organization. `name` and `email_address` are
        null when the underlying account is unavailable or has been deleted;
        `deleted` is true only for deleted accounts.

      - `SpendLimitScopedAPIKeyActor object`

        A scoped Admin API key acting on behalf of the organization.

    - `amount: string or null`

      Effective limit amount as a non-negative integer decimal string in the minor unit of `currency` (cents for USD). `null` means no limit applies for this row's `period` — each period resolves independently, so another period may still cap this member.

    - `auto_raise: SpendLimitAutoRaise or null`

      The `auto_raise` of the limit that `spend_limit_id` identifies: `null` unless `source` is the member's own per-user limit (type `user`) and that limit has an automatic raise.

      - `expires_at: string`

        RFC 3339 datetime at which the raise expires: the start of the limit's next period. The limit keeps the raised amount until Anthropic reverts it some time later, so this can be in the past.

        format: date-time

      - `reverts_to: SpendLimitAutoRaiseRevertsTo`

        What the revert does: restore the member's earlier per-user amount, or remove this limit so an inherited one applies again.

        - `SpendLimitAutoRaiseRevertsToAmount object`

          The member had a per-user limit before the raise. The revert restores
          this amount.

          - `type: "amount"`

            Always `amount` for this variant.

            default: amount

          - `amount: string`

            The per-user limit the member had before the raise, as a non-negative integer decimal string in the minor unit of the limit's `currency`.

        - `SpendLimitAutoRaiseRevertsToInherited object`

          The member had no per-user limit for this period before the raise. The
          revert removes this limit, and any inherited limit applies again.

          - `type: "inherited"`

            Always `inherited` for this variant.

            default: inherited

      - `spend_limit_increase_request_id: string`

        Tagged ID (`slir_...`) of the spend-limit increase request whose automatic approval set this limit.

    - `currency: string`

      ISO 4217 code of the organization's billing currency; the unit for `amount` and `period_to_date_spend`.

    - `period: SpendLimitPeriod`

      Period this row's effective limit and spend are reported for.

    - `period_to_date_spend: string`

      The member's spend so far in the current period, as a non-negative decimal string in the minor unit of `currency` (cents for USD). May carry fractional minor units up to three decimal places (e.g. `"12050.5"`) — metered usage is not rounded to whole cents. Reads as `"0"` when the spend reading is temporarily unavailable.

    - `scope: SpendLimitUserScope or SpendLimitSeatTierScope or SpendLimitRBACGroupScope or 4 more`

      - `SpendLimitUserScope object`

        Scope selecting a single member of the organization.

        - `type: "user"`

          Scope type. Always `user` for this scope.

          default: user

        - `user_id: string`

          Tagged ID of the member the spend limit applies to.

      - `SpendLimitSeatTierScope object`

        - `type: "seat_tier"`

          default: seat_tier

        - `seat_tier: string`

      - `SpendLimitRBACGroupScope object`

        - `type: "rbac_group"`

          default: rbac_group

        - `rbac_group_id: string`

      - `SpendLimitOrganizationServiceScope object`

        - `type: "organization_service"`

          default: organization_service

        - `service: string`

      - `SpendLimitOrganizationScope object`

        - `type: "organization"`

          default: organization

      - `SpendLimitWorkspaceScope object`

        Scope selecting one workspace of a Claude Console organization.

        - `type: "workspace"`

          Scope type. Always `workspace` for this scope.

          default: workspace

        - `workspace_id: string`

          Tagged ID of the workspace the spend limit applies to.

      - `SpendLimitUsageTierScope object`

        Scope of the monthly spend cap Anthropic sets for a Claude Console
        organization from its usage tier, or a higher cap Anthropic granted the
        organization. Read-only; its `created_at` and `updated_at` are the
        organization's creation time, so `amount` can change while `updated_at` stays
        the same.

        - `type: "usage_tier"`

          Scope type. Always `usage_tier` for this scope.

          default: usage_tier

    - `source: SpendLimitUserScope or SpendLimitSeatTierScope or SpendLimitRBACGroupScope or 4 more`

      - `SpendLimitUserScope object`

        Scope selecting a single member of the organization.

      - `SpendLimitSeatTierScope object`

      - `SpendLimitRBACGroupScope object`

      - `SpendLimitOrganizationServiceScope object`

      - `SpendLimitOrganizationScope object`

      - `SpendLimitWorkspaceScope object`

        Scope selecting one workspace of a Claude Console organization.

      - `SpendLimitUsageTierScope object`

        Scope of the monthly spend cap Anthropic sets for a Claude Console
        organization from its usage tier, or a higher cap Anthropic granted the
        organization. Read-only; its `created_at` and `updated_at` are the
        organization's creation time, so `amount` can change while `updated_at` stays
        the same.

    - `spend_limit_id: string`

  - `status: SpendLimitIncreaseRequestStatus`

    - `"approved"`

    - `"denied"`

    - `"pending"`

### Example

```bash
curl https://api.anthropic.com/v1/organizations/spend_limit_increase_requests/$SPEND_LIMIT_INCREASE_REQUEST_ID \
    -H 'anthropic-version: 2026-10-21' \
    -H "Authorization: Bearer $ANTHROPIC_API_KEY"
```

#### Response (200)

```json
{
  "id": "id",
  "actor": {
    "deleted": true,
    "email_address": "email_address",
    "name": "name",
    "type": "user_actor",
    "user_id": "user_01WxYzAbCdEfGhJkMnPqRsTu"
  },
  "created_at": "2019-12-27T18:11:19.117Z",
  "period": "daily",
  "resolution": {
    "type": "decision"
  },
  "resolved_at": "2019-12-27T18:11:19.117Z",
  "resolved_by": {
    "deleted": true,
    "email_address": "email_address",
    "name": "name",
    "type": "user_actor",
    "user_id": "user_01WxYzAbCdEfGhJkMnPqRsTu"
  },
  "spend_summary": {
    "actor": {
      "deleted": true,
      "email_address": "email_address",
      "name": "name",
      "type": "user_actor",
      "user_id": "user_01WxYzAbCdEfGhJkMnPqRsTu"
    },
    "amount": "50000",
    "auto_raise": {
      "expires_at": "2019-12-27T18:11:19.117Z",
      "reverts_to": {
        "amount": "50000",
        "type": "amount"
      },
      "spend_limit_increase_request_id": "spend_limit_increase_request_id"
    },
    "currency": "USD",
    "period": "daily",
    "period_to_date_spend": "12050.5",
    "scope": {
      "type": "user",
      "user_id": "user_01WxYzAbCdEfGhJkMnPqRsTu"
    },
    "source": {
      "type": "user",
      "user_id": "user_01WxYzAbCdEfGhJkMnPqRsTu"
    },
    "spend_limit_id": "spend_limit_id"
  },
  "status": "approved",
  "type": "spend_limit_increase_request"
}
```

## Approve Spend Limit Increase Request

**POST** `/v1/organizations/spend_limit_increase_requests/{spend_limit_increase_request_id}/approve`

Approve a pending spend limit increase request.

Writes a per-user spend limit at `amount` for the requester and
transitions the request to `approved`. `period` defaults to the period
the member was blocked on. Anthropic emails the requester unless
`suppress_notification` is set.

### Path parameters

- `spend_limit_increase_request_id: string`

  ID of the spend limit increase request.

### Headers

- `"anthropic-version": optional string`

  The version of the Claude API you want to use.

  Read more about versioning and our version history [here](https://platform.claude.com/docs/en/api/versioning?sdk=http).

### Body parameters

- `amount: string`

  New per-user spend limit as a non-negative integer decimal string (minor units).

- `period: optional SpendLimitPeriod or null`

  - `"daily"`

  - `"monthly"`

  - `"weekly"`

- `suppress_notification: optional boolean`

### Returns

- `type: "spend_limit_increase_request"`

  default: spend_limit_increase_request

- `id: string`

- `actor: SpendLimitIncreaseRequestActor`

  Who submitted the increase request.

  - `SpendLimitUserActor object`

    A user within the organization. `name` and `email_address` are
    null when the underlying account is unavailable or has been deleted;
    `deleted` is true only for deleted accounts.

    - `type: "user_actor"`

      Actor type. Always `user_actor`.

      default: user_actor

    - `deleted: boolean`

      True only when the underlying account has been deleted.

      default: false

    - `email_address: string or null`

      The user's email address. Null when the account is unavailable or has been deleted.

    - `name: string or null`

      The user's current display name. Null when the account is unavailable, has been deleted, or has no name set.

    - `user_id: string`

      Tagged ID of the user.

  - `SpendLimitScopedAPIKeyActor object`

    A scoped Admin API key acting on behalf of the organization.

    - `type: "scoped_api_key_actor"`

      default: scoped_api_key_actor

    - `scoped_api_key_id: string`

- `created_at: string`

  format: date-time

- `period: SpendLimitPeriod`

  - `"daily"`

  - `"monthly"`

  - `"weekly"`

- `resolution: SpendLimitIncreaseRequestResolution or null`

  How the request was resolved, or `null` while it is pending.

  - `SpendLimitIncreaseRequestDecisionResolution object`

    The request was resolved in some way other than automatic approval: an
    approve or deny call to this API, an admin's action in claude.ai, or an
    action by Anthropic.

    - `type: "decision"`

      Always `decision` for this variant.

      default: decision

  - `SpendLimitIncreaseRequestAutoApprovalResolution object`

    The request was approved automatically under the organization's
    auto-approval setting. The member's per-user limit for the request's
    `period` was raised by a fixed amount for the rest of that period. While
    the raise is in place, that limit's `auto_raise` field says when it
    expires.

    - `type: "auto_approval"`

      Always `auto_approval` for this variant.

      default: auto_approval

    - `amount: string`

      The per-user limit the approval set, as a non-negative integer decimal string in the minor unit of `currency`.

    - `currency: string`

      ISO 4217 code of the currency of `amount` and `increase_amount`.

    - `increase_amount: string`

      What the approval added to the limit that stopped the member, as a non-negative integer decimal string in the minor unit of `currency`.

- `resolved_at: string or null`

  format: date-time

- `resolved_by: SpendLimitIncreaseRequestResolvedBy or null`

  Who approved or denied the increase request.

  - `SpendLimitUserActor object`

    A user within the organization. `name` and `email_address` are
    null when the underlying account is unavailable or has been deleted;
    `deleted` is true only for deleted accounts.

  - `SpendLimitScopedAPIKeyActor object`

    A scoped Admin API key acting on behalf of the organization.

- `spend_limit: SpendLimit or null`

  A configured spend limit: a cap on metered spend for one scope and period.

  - `type: "spend_limit"`

    Object type. Always `spend_limit`.

    default: spend_limit

  - `id: string`

    Unique tagged ID of the spend limit (`spl_...`).

  - `amount: string or null`

    Limit amount as a non-negative integer decimal string in the minor unit of `currency` (cents for USD): "50000" is $500.00. `null` means no numeric cap is configured at this scope — see the effective report for whether a limit applies.

  - `auto_raise: SpendLimitAutoRaise or null`

    Read-only. The automatic raise on this limit, or `null` if it has none. Only a Claude Enterprise member's per-user limit can have one. The raise is set when the member's spend-limit increase request is approved automatically, and Anthropic reverts the limit some time after the raise's `expires_at`. Setting the limit to a different amount before the revert, through this API or in claude.ai, ends the raise for good: this field becomes `null` and the limit is not reverted, even if a later write sets the raised amount again. Setting the same amount leaves the raise in place, and the limit still reverts. A later period's automatic approval can start a new raise on the same limit.

    - `expires_at: string`

      RFC 3339 datetime at which the raise expires: the start of the limit's next period. The limit keeps the raised amount until Anthropic reverts it some time later, so this can be in the past.

      format: date-time

    - `reverts_to: SpendLimitAutoRaiseRevertsTo`

      What the revert does: restore the member's earlier per-user amount, or remove this limit so an inherited one applies again.

      - `SpendLimitAutoRaiseRevertsToAmount object`

        The member had a per-user limit before the raise. The revert restores
        this amount.

        - `type: "amount"`

          Always `amount` for this variant.

          default: amount

        - `amount: string`

          The per-user limit the member had before the raise, as a non-negative integer decimal string in the minor unit of the limit's `currency`.

      - `SpendLimitAutoRaiseRevertsToInherited object`

        The member had no per-user limit for this period before the raise. The
        revert removes this limit, and any inherited limit applies again.

        - `type: "inherited"`

          Always `inherited` for this variant.

          default: inherited

    - `spend_limit_increase_request_id: string`

      Tagged ID (`slir_...`) of the spend-limit increase request whose automatic approval set this limit.

  - `created_at: string`

    RFC 3339 datetime at which the spend limit was created.

    format: date-time

  - `currency: string`

    ISO 4217 code of the organization's billing currency; the unit for `amount`.

  - `is_enabled: boolean`

    Read-only. `false` when extra usage is switched off for this organization (`organization` limit); `amount` is kept and applies again when it's switched back on. Always `true` for other limits.

  - `period: SpendLimitPeriod`

    Length of the window the limit resets over. `amount` caps spend within each period.

  - `scope: SpendLimitUserScope or SpendLimitSeatTierScope or SpendLimitRBACGroupScope or 4 more`

    What the limit applies to. A tagged union on `type`; each variant carries the identifier for its scope.

    - `SpendLimitUserScope object`

      Scope selecting a single member of the organization.

      - `type: "user"`

        Scope type. Always `user` for this scope.

        default: user

      - `user_id: string`

        Tagged ID of the member the spend limit applies to.

    - `SpendLimitSeatTierScope object`

      - `type: "seat_tier"`

        default: seat_tier

      - `seat_tier: string`

    - `SpendLimitRBACGroupScope object`

      - `type: "rbac_group"`

        default: rbac_group

      - `rbac_group_id: string`

    - `SpendLimitOrganizationServiceScope object`

      - `type: "organization_service"`

        default: organization_service

      - `service: string`

    - `SpendLimitOrganizationScope object`

      - `type: "organization"`

        default: organization

    - `SpendLimitWorkspaceScope object`

      Scope selecting one workspace of a Claude Console organization.

      - `type: "workspace"`

        Scope type. Always `workspace` for this scope.

        default: workspace

      - `workspace_id: string`

        Tagged ID of the workspace the spend limit applies to.

    - `SpendLimitUsageTierScope object`

      Scope of the monthly spend cap Anthropic sets for a Claude Console
      organization from its usage tier, or a higher cap Anthropic granted the
      organization. Read-only; its `created_at` and `updated_at` are the
      organization's creation time, so `amount` can change while `updated_at` stays
      the same.

      - `type: "usage_tier"`

        Scope type. Always `usage_tier` for this scope.

        default: usage_tier

  - `updated_at: string`

    RFC 3339 datetime at which the spend limit was last modified.

    format: date-time

- `spend_summary: SpendSummary or null`

  Per-member effective-limit report row (`GET /spend_limits/effective`).

  - `actor: SpendLimitUserActor or SpendLimitScopedAPIKeyActor`

    - `SpendLimitUserActor object`

      A user within the organization. `name` and `email_address` are
      null when the underlying account is unavailable or has been deleted;
      `deleted` is true only for deleted accounts.

    - `SpendLimitScopedAPIKeyActor object`

      A scoped Admin API key acting on behalf of the organization.

  - `amount: string or null`

    Effective limit amount as a non-negative integer decimal string in the minor unit of `currency` (cents for USD). `null` means no limit applies for this row's `period` — each period resolves independently, so another period may still cap this member.

  - `auto_raise: SpendLimitAutoRaise or null`

    The `auto_raise` of the limit that `spend_limit_id` identifies: `null` unless `source` is the member's own per-user limit (type `user`) and that limit has an automatic raise.

  - `currency: string`

    ISO 4217 code of the organization's billing currency; the unit for `amount` and `period_to_date_spend`.

  - `period: SpendLimitPeriod`

    Period this row's effective limit and spend are reported for.

  - `period_to_date_spend: string`

    The member's spend so far in the current period, as a non-negative decimal string in the minor unit of `currency` (cents for USD). May carry fractional minor units up to three decimal places (e.g. `"12050.5"`) — metered usage is not rounded to whole cents. Reads as `"0"` when the spend reading is temporarily unavailable.

  - `scope: SpendLimitUserScope or SpendLimitSeatTierScope or SpendLimitRBACGroupScope or 4 more`

    - `SpendLimitUserScope object`

      Scope selecting a single member of the organization.

    - `SpendLimitSeatTierScope object`

    - `SpendLimitRBACGroupScope object`

    - `SpendLimitOrganizationServiceScope object`

    - `SpendLimitOrganizationScope object`

    - `SpendLimitWorkspaceScope object`

      Scope selecting one workspace of a Claude Console organization.

    - `SpendLimitUsageTierScope object`

      Scope of the monthly spend cap Anthropic sets for a Claude Console
      organization from its usage tier, or a higher cap Anthropic granted the
      organization. Read-only; its `created_at` and `updated_at` are the
      organization's creation time, so `amount` can change while `updated_at` stays
      the same.

  - `source: SpendLimitUserScope or SpendLimitSeatTierScope or SpendLimitRBACGroupScope or 4 more`

    - `SpendLimitUserScope object`

      Scope selecting a single member of the organization.

    - `SpendLimitSeatTierScope object`

    - `SpendLimitRBACGroupScope object`

    - `SpendLimitOrganizationServiceScope object`

    - `SpendLimitOrganizationScope object`

    - `SpendLimitWorkspaceScope object`

      Scope selecting one workspace of a Claude Console organization.

    - `SpendLimitUsageTierScope object`

      Scope of the monthly spend cap Anthropic sets for a Claude Console
      organization from its usage tier, or a higher cap Anthropic granted the
      organization. Read-only; its `created_at` and `updated_at` are the
      organization's creation time, so `amount` can change while `updated_at` stays
      the same.

  - `spend_limit_id: string`

- `status: SpendLimitIncreaseRequestStatus`

  - `"approved"`

  - `"denied"`

  - `"pending"`

### Errors

Any method can also return the general [HTTP errors](https://platform.claude.com/docs/en/api/errors?sdk=http).

Each code below is the value of `error.details.error_code` in the response body.

- `sandbox_egress_restricted` (HTTP status 403)

  The request came from a Claude sandbox with restricted network access, which is not allowed to make this request. Send it from outside the sandbox, or from a sandbox with unrestricted network access.

### Example

```bash
curl https://api.anthropic.com/v1/organizations/spend_limit_increase_requests/$SPEND_LIMIT_INCREASE_REQUEST_ID/approve \
    -H 'Content-Type: application/json' \
    -H 'anthropic-version: 2026-10-21' \
    -H "Authorization: Bearer $ANTHROPIC_API_KEY" \
    -d '{
          "amount": "50000",
          "period": "monthly"
        }'
```

#### Response (200)

```json
{
  "id": "id",
  "actor": {
    "deleted": true,
    "email_address": "email_address",
    "name": "name",
    "type": "user_actor",
    "user_id": "user_01WxYzAbCdEfGhJkMnPqRsTu"
  },
  "created_at": "2019-12-27T18:11:19.117Z",
  "period": "daily",
  "resolution": {
    "type": "decision"
  },
  "resolved_at": "2019-12-27T18:11:19.117Z",
  "resolved_by": {
    "deleted": true,
    "email_address": "email_address",
    "name": "name",
    "type": "user_actor",
    "user_id": "user_01WxYzAbCdEfGhJkMnPqRsTu"
  },
  "spend_limit": {
    "id": "id",
    "amount": "50000",
    "auto_raise": {
      "expires_at": "2019-12-27T18:11:19.117Z",
      "reverts_to": {
        "amount": "50000",
        "type": "amount"
      },
      "spend_limit_increase_request_id": "spend_limit_increase_request_id"
    },
    "created_at": "2019-12-27T18:11:19.117Z",
    "currency": "USD",
    "is_enabled": true,
    "period": "daily",
    "scope": {
      "type": "user",
      "user_id": "user_01WxYzAbCdEfGhJkMnPqRsTu"
    },
    "type": "spend_limit",
    "updated_at": "2019-12-27T18:11:19.117Z"
  },
  "spend_summary": {
    "actor": {
      "deleted": true,
      "email_address": "email_address",
      "name": "name",
      "type": "user_actor",
      "user_id": "user_01WxYzAbCdEfGhJkMnPqRsTu"
    },
    "amount": "50000",
    "auto_raise": {
      "expires_at": "2019-12-27T18:11:19.117Z",
      "reverts_to": {
        "amount": "50000",
        "type": "amount"
      },
      "spend_limit_increase_request_id": "spend_limit_increase_request_id"
    },
    "currency": "USD",
    "period": "daily",
    "period_to_date_spend": "12050.5",
    "scope": {
      "type": "user",
      "user_id": "user_01WxYzAbCdEfGhJkMnPqRsTu"
    },
    "source": {
      "type": "user",
      "user_id": "user_01WxYzAbCdEfGhJkMnPqRsTu"
    },
    "spend_limit_id": "spend_limit_id"
  },
  "status": "approved",
  "type": "spend_limit_increase_request"
}
```

## Deny Spend Limit Increase Request

**POST** `/v1/organizations/spend_limit_increase_requests/{spend_limit_increase_request_id}/deny`

Deny a pending spend limit increase request.

Idempotent on `denied`; denying an already-`approved` request returns
400. Anthropic emails the requester unless `suppress_notification` is set.

### Path parameters

- `spend_limit_increase_request_id: string`

  ID of the spend limit increase request.

### Headers

- `"anthropic-version": optional string`

  The version of the Claude API you want to use.

  Read more about versioning and our version history [here](https://platform.claude.com/docs/en/api/versioning?sdk=http).

### Body parameters

- `suppress_notification: optional boolean`

### Returns

- `SpendLimitIncreaseRequest object`

  - `type: "spend_limit_increase_request"`

    default: spend_limit_increase_request

  - `id: string`

  - `actor: SpendLimitIncreaseRequestActor`

    Who submitted the increase request.

    - `SpendLimitUserActor object`

      A user within the organization. `name` and `email_address` are
      null when the underlying account is unavailable or has been deleted;
      `deleted` is true only for deleted accounts.

      - `type: "user_actor"`

        Actor type. Always `user_actor`.

        default: user_actor

      - `deleted: boolean`

        True only when the underlying account has been deleted.

        default: false

      - `email_address: string or null`

        The user's email address. Null when the account is unavailable or has been deleted.

      - `name: string or null`

        The user's current display name. Null when the account is unavailable, has been deleted, or has no name set.

      - `user_id: string`

        Tagged ID of the user.

    - `SpendLimitScopedAPIKeyActor object`

      A scoped Admin API key acting on behalf of the organization.

      - `type: "scoped_api_key_actor"`

        default: scoped_api_key_actor

      - `scoped_api_key_id: string`

  - `created_at: string`

    format: date-time

  - `period: SpendLimitPeriod`

    - `"daily"`

    - `"monthly"`

    - `"weekly"`

  - `resolution: SpendLimitIncreaseRequestResolution or null`

    How the request was resolved, or `null` while it is pending.

    - `SpendLimitIncreaseRequestDecisionResolution object`

      The request was resolved in some way other than automatic approval: an
      approve or deny call to this API, an admin's action in claude.ai, or an
      action by Anthropic.

      - `type: "decision"`

        Always `decision` for this variant.

        default: decision

    - `SpendLimitIncreaseRequestAutoApprovalResolution object`

      The request was approved automatically under the organization's
      auto-approval setting. The member's per-user limit for the request's
      `period` was raised by a fixed amount for the rest of that period. While
      the raise is in place, that limit's `auto_raise` field says when it
      expires.

      - `type: "auto_approval"`

        Always `auto_approval` for this variant.

        default: auto_approval

      - `amount: string`

        The per-user limit the approval set, as a non-negative integer decimal string in the minor unit of `currency`.

      - `currency: string`

        ISO 4217 code of the currency of `amount` and `increase_amount`.

      - `increase_amount: string`

        What the approval added to the limit that stopped the member, as a non-negative integer decimal string in the minor unit of `currency`.

  - `resolved_at: string or null`

    format: date-time

  - `resolved_by: SpendLimitIncreaseRequestResolvedBy or null`

    Who approved or denied the increase request.

    - `SpendLimitUserActor object`

      A user within the organization. `name` and `email_address` are
      null when the underlying account is unavailable or has been deleted;
      `deleted` is true only for deleted accounts.

    - `SpendLimitScopedAPIKeyActor object`

      A scoped Admin API key acting on behalf of the organization.

  - `spend_summary: SpendSummary or null`

    Per-member effective-limit report row (`GET /spend_limits/effective`).

    - `actor: SpendLimitUserActor or SpendLimitScopedAPIKeyActor`

      - `SpendLimitUserActor object`

        A user within the organization. `name` and `email_address` are
        null when the underlying account is unavailable or has been deleted;
        `deleted` is true only for deleted accounts.

      - `SpendLimitScopedAPIKeyActor object`

        A scoped Admin API key acting on behalf of the organization.

    - `amount: string or null`

      Effective limit amount as a non-negative integer decimal string in the minor unit of `currency` (cents for USD). `null` means no limit applies for this row's `period` — each period resolves independently, so another period may still cap this member.

    - `auto_raise: SpendLimitAutoRaise or null`

      The `auto_raise` of the limit that `spend_limit_id` identifies: `null` unless `source` is the member's own per-user limit (type `user`) and that limit has an automatic raise.

      - `expires_at: string`

        RFC 3339 datetime at which the raise expires: the start of the limit's next period. The limit keeps the raised amount until Anthropic reverts it some time later, so this can be in the past.

        format: date-time

      - `reverts_to: SpendLimitAutoRaiseRevertsTo`

        What the revert does: restore the member's earlier per-user amount, or remove this limit so an inherited one applies again.

        - `SpendLimitAutoRaiseRevertsToAmount object`

          The member had a per-user limit before the raise. The revert restores
          this amount.

          - `type: "amount"`

            Always `amount` for this variant.

            default: amount

          - `amount: string`

            The per-user limit the member had before the raise, as a non-negative integer decimal string in the minor unit of the limit's `currency`.

        - `SpendLimitAutoRaiseRevertsToInherited object`

          The member had no per-user limit for this period before the raise. The
          revert removes this limit, and any inherited limit applies again.

          - `type: "inherited"`

            Always `inherited` for this variant.

            default: inherited

      - `spend_limit_increase_request_id: string`

        Tagged ID (`slir_...`) of the spend-limit increase request whose automatic approval set this limit.

    - `currency: string`

      ISO 4217 code of the organization's billing currency; the unit for `amount` and `period_to_date_spend`.

    - `period: SpendLimitPeriod`

      Period this row's effective limit and spend are reported for.

    - `period_to_date_spend: string`

      The member's spend so far in the current period, as a non-negative decimal string in the minor unit of `currency` (cents for USD). May carry fractional minor units up to three decimal places (e.g. `"12050.5"`) — metered usage is not rounded to whole cents. Reads as `"0"` when the spend reading is temporarily unavailable.

    - `scope: SpendLimitUserScope or SpendLimitSeatTierScope or SpendLimitRBACGroupScope or 4 more`

      - `SpendLimitUserScope object`

        Scope selecting a single member of the organization.

        - `type: "user"`

          Scope type. Always `user` for this scope.

          default: user

        - `user_id: string`

          Tagged ID of the member the spend limit applies to.

      - `SpendLimitSeatTierScope object`

        - `type: "seat_tier"`

          default: seat_tier

        - `seat_tier: string`

      - `SpendLimitRBACGroupScope object`

        - `type: "rbac_group"`

          default: rbac_group

        - `rbac_group_id: string`

      - `SpendLimitOrganizationServiceScope object`

        - `type: "organization_service"`

          default: organization_service

        - `service: string`

      - `SpendLimitOrganizationScope object`

        - `type: "organization"`

          default: organization

      - `SpendLimitWorkspaceScope object`

        Scope selecting one workspace of a Claude Console organization.

        - `type: "workspace"`

          Scope type. Always `workspace` for this scope.

          default: workspace

        - `workspace_id: string`

          Tagged ID of the workspace the spend limit applies to.

      - `SpendLimitUsageTierScope object`

        Scope of the monthly spend cap Anthropic sets for a Claude Console
        organization from its usage tier, or a higher cap Anthropic granted the
        organization. Read-only; its `created_at` and `updated_at` are the
        organization's creation time, so `amount` can change while `updated_at` stays
        the same.

        - `type: "usage_tier"`

          Scope type. Always `usage_tier` for this scope.

          default: usage_tier

    - `source: SpendLimitUserScope or SpendLimitSeatTierScope or SpendLimitRBACGroupScope or 4 more`

      - `SpendLimitUserScope object`

        Scope selecting a single member of the organization.

      - `SpendLimitSeatTierScope object`

      - `SpendLimitRBACGroupScope object`

      - `SpendLimitOrganizationServiceScope object`

      - `SpendLimitOrganizationScope object`

      - `SpendLimitWorkspaceScope object`

        Scope selecting one workspace of a Claude Console organization.

      - `SpendLimitUsageTierScope object`

        Scope of the monthly spend cap Anthropic sets for a Claude Console
        organization from its usage tier, or a higher cap Anthropic granted the
        organization. Read-only; its `created_at` and `updated_at` are the
        organization's creation time, so `amount` can change while `updated_at` stays
        the same.

    - `spend_limit_id: string`

  - `status: SpendLimitIncreaseRequestStatus`

    - `"approved"`

    - `"denied"`

    - `"pending"`

### Errors

Any method can also return the general [HTTP errors](https://platform.claude.com/docs/en/api/errors?sdk=http).

Each code below is the value of `error.details.error_code` in the response body.

- `sandbox_egress_restricted` (HTTP status 403)

  The request came from a Claude sandbox with restricted network access, which is not allowed to make this request. Send it from outside the sandbox, or from a sandbox with unrestricted network access.

### Example

```bash
curl https://api.anthropic.com/v1/organizations/spend_limit_increase_requests/$SPEND_LIMIT_INCREASE_REQUEST_ID/deny \
    -H 'Content-Type: application/json' \
    -H 'anthropic-version: 2026-10-21' \
    -H "Authorization: Bearer $ANTHROPIC_API_KEY" \
    -d '{}'
```

#### Response (200)

```json
{
  "id": "id",
  "actor": {
    "deleted": true,
    "email_address": "email_address",
    "name": "name",
    "type": "user_actor",
    "user_id": "user_01WxYzAbCdEfGhJkMnPqRsTu"
  },
  "created_at": "2019-12-27T18:11:19.117Z",
  "period": "daily",
  "resolution": {
    "type": "decision"
  },
  "resolved_at": "2019-12-27T18:11:19.117Z",
  "resolved_by": {
    "deleted": true,
    "email_address": "email_address",
    "name": "name",
    "type": "user_actor",
    "user_id": "user_01WxYzAbCdEfGhJkMnPqRsTu"
  },
  "spend_summary": {
    "actor": {
      "deleted": true,
      "email_address": "email_address",
      "name": "name",
      "type": "user_actor",
      "user_id": "user_01WxYzAbCdEfGhJkMnPqRsTu"
    },
    "amount": "50000",
    "auto_raise": {
      "expires_at": "2019-12-27T18:11:19.117Z",
      "reverts_to": {
        "amount": "50000",
        "type": "amount"
      },
      "spend_limit_increase_request_id": "spend_limit_increase_request_id"
    },
    "currency": "USD",
    "period": "daily",
    "period_to_date_spend": "12050.5",
    "scope": {
      "type": "user",
      "user_id": "user_01WxYzAbCdEfGhJkMnPqRsTu"
    },
    "source": {
      "type": "user",
      "user_id": "user_01WxYzAbCdEfGhJkMnPqRsTu"
    },
    "spend_limit_id": "spend_limit_id"
  },
  "status": "approved",
  "type": "spend_limit_increase_request"
}
```

## Domain types

### Spend Limit Increase Request

- `SpendLimitIncreaseRequest object`

  - `type: "spend_limit_increase_request"`

    default: spend_limit_increase_request

  - `id: string`

  - `actor: SpendLimitIncreaseRequestActor`

    Who submitted the increase request.

    - `SpendLimitUserActor object`

      A user within the organization. `name` and `email_address` are
      null when the underlying account is unavailable or has been deleted;
      `deleted` is true only for deleted accounts.

      - `type: "user_actor"`

        Actor type. Always `user_actor`.

        default: user_actor

      - `deleted: boolean`

        True only when the underlying account has been deleted.

        default: false

      - `email_address: string or null`

        The user's email address. Null when the account is unavailable or has been deleted.

      - `name: string or null`

        The user's current display name. Null when the account is unavailable, has been deleted, or has no name set.

      - `user_id: string`

        Tagged ID of the user.

    - `SpendLimitScopedAPIKeyActor object`

      A scoped Admin API key acting on behalf of the organization.

      - `type: "scoped_api_key_actor"`

        default: scoped_api_key_actor

      - `scoped_api_key_id: string`

  - `created_at: string`

    format: date-time

  - `period: SpendLimitPeriod`

    - `"daily"`

    - `"monthly"`

    - `"weekly"`

  - `resolution: SpendLimitIncreaseRequestResolution or null`

    How the request was resolved, or `null` while it is pending.

    - `SpendLimitIncreaseRequestDecisionResolution object`

      The request was resolved in some way other than automatic approval: an
      approve or deny call to this API, an admin's action in claude.ai, or an
      action by Anthropic.

      - `type: "decision"`

        Always `decision` for this variant.

        default: decision

    - `SpendLimitIncreaseRequestAutoApprovalResolution object`

      The request was approved automatically under the organization's
      auto-approval setting. The member's per-user limit for the request's
      `period` was raised by a fixed amount for the rest of that period. While
      the raise is in place, that limit's `auto_raise` field says when it
      expires.

      - `type: "auto_approval"`

        Always `auto_approval` for this variant.

        default: auto_approval

      - `amount: string`

        The per-user limit the approval set, as a non-negative integer decimal string in the minor unit of `currency`.

      - `currency: string`

        ISO 4217 code of the currency of `amount` and `increase_amount`.

      - `increase_amount: string`

        What the approval added to the limit that stopped the member, as a non-negative integer decimal string in the minor unit of `currency`.

  - `resolved_at: string or null`

    format: date-time

  - `resolved_by: SpendLimitIncreaseRequestResolvedBy or null`

    Who approved or denied the increase request.

    - `SpendLimitUserActor object`

      A user within the organization. `name` and `email_address` are
      null when the underlying account is unavailable or has been deleted;
      `deleted` is true only for deleted accounts.

    - `SpendLimitScopedAPIKeyActor object`

      A scoped Admin API key acting on behalf of the organization.

  - `spend_summary: SpendSummary or null`

    Per-member effective-limit report row (`GET /spend_limits/effective`).

    - `actor: SpendLimitUserActor or SpendLimitScopedAPIKeyActor`

      - `SpendLimitUserActor object`

        A user within the organization. `name` and `email_address` are
        null when the underlying account is unavailable or has been deleted;
        `deleted` is true only for deleted accounts.

      - `SpendLimitScopedAPIKeyActor object`

        A scoped Admin API key acting on behalf of the organization.

    - `amount: string or null`

      Effective limit amount as a non-negative integer decimal string in the minor unit of `currency` (cents for USD). `null` means no limit applies for this row's `period` — each period resolves independently, so another period may still cap this member.

    - `auto_raise: SpendLimitAutoRaise or null`

      The `auto_raise` of the limit that `spend_limit_id` identifies: `null` unless `source` is the member's own per-user limit (type `user`) and that limit has an automatic raise.

      - `expires_at: string`

        RFC 3339 datetime at which the raise expires: the start of the limit's next period. The limit keeps the raised amount until Anthropic reverts it some time later, so this can be in the past.

        format: date-time

      - `reverts_to: SpendLimitAutoRaiseRevertsTo`

        What the revert does: restore the member's earlier per-user amount, or remove this limit so an inherited one applies again.

        - `SpendLimitAutoRaiseRevertsToAmount object`

          The member had a per-user limit before the raise. The revert restores
          this amount.

          - `type: "amount"`

            Always `amount` for this variant.

            default: amount

          - `amount: string`

            The per-user limit the member had before the raise, as a non-negative integer decimal string in the minor unit of the limit's `currency`.

        - `SpendLimitAutoRaiseRevertsToInherited object`

          The member had no per-user limit for this period before the raise. The
          revert removes this limit, and any inherited limit applies again.

          - `type: "inherited"`

            Always `inherited` for this variant.

            default: inherited

      - `spend_limit_increase_request_id: string`

        Tagged ID (`slir_...`) of the spend-limit increase request whose automatic approval set this limit.

    - `currency: string`

      ISO 4217 code of the organization's billing currency; the unit for `amount` and `period_to_date_spend`.

    - `period: SpendLimitPeriod`

      Period this row's effective limit and spend are reported for.

    - `period_to_date_spend: string`

      The member's spend so far in the current period, as a non-negative decimal string in the minor unit of `currency` (cents for USD). May carry fractional minor units up to three decimal places (e.g. `"12050.5"`) — metered usage is not rounded to whole cents. Reads as `"0"` when the spend reading is temporarily unavailable.

    - `scope: SpendLimitUserScope or SpendLimitSeatTierScope or SpendLimitRBACGroupScope or 4 more`

      - `SpendLimitUserScope object`

        Scope selecting a single member of the organization.

        - `type: "user"`

          Scope type. Always `user` for this scope.

          default: user

        - `user_id: string`

          Tagged ID of the member the spend limit applies to.

      - `SpendLimitSeatTierScope object`

        - `type: "seat_tier"`

          default: seat_tier

        - `seat_tier: string`

      - `SpendLimitRBACGroupScope object`

        - `type: "rbac_group"`

          default: rbac_group

        - `rbac_group_id: string`

      - `SpendLimitOrganizationServiceScope object`

        - `type: "organization_service"`

          default: organization_service

        - `service: string`

      - `SpendLimitOrganizationScope object`

        - `type: "organization"`

          default: organization

      - `SpendLimitWorkspaceScope object`

        Scope selecting one workspace of a Claude Console organization.

        - `type: "workspace"`

          Scope type. Always `workspace` for this scope.

          default: workspace

        - `workspace_id: string`

          Tagged ID of the workspace the spend limit applies to.

      - `SpendLimitUsageTierScope object`

        Scope of the monthly spend cap Anthropic sets for a Claude Console
        organization from its usage tier, or a higher cap Anthropic granted the
        organization. Read-only; its `created_at` and `updated_at` are the
        organization's creation time, so `amount` can change while `updated_at` stays
        the same.

        - `type: "usage_tier"`

          Scope type. Always `usage_tier` for this scope.

          default: usage_tier

    - `source: SpendLimitUserScope or SpendLimitSeatTierScope or SpendLimitRBACGroupScope or 4 more`

      - `SpendLimitUserScope object`

        Scope selecting a single member of the organization.

      - `SpendLimitSeatTierScope object`

      - `SpendLimitRBACGroupScope object`

      - `SpendLimitOrganizationServiceScope object`

      - `SpendLimitOrganizationScope object`

      - `SpendLimitWorkspaceScope object`

        Scope selecting one workspace of a Claude Console organization.

      - `SpendLimitUsageTierScope object`

        Scope of the monthly spend cap Anthropic sets for a Claude Console
        organization from its usage tier, or a higher cap Anthropic granted the
        organization. Read-only; its `created_at` and `updated_at` are the
        organization's creation time, so `amount` can change while `updated_at` stays
        the same.

    - `spend_limit_id: string`

  - `status: SpendLimitIncreaseRequestStatus`

    - `"approved"`

    - `"denied"`

    - `"pending"`

### Spend Limit Increase Request Actor

- `SpendLimitIncreaseRequestActor = SpendLimitUserActor or SpendLimitScopedAPIKeyActor`

  Who submitted the increase request.

  - `SpendLimitUserActor object`

    A user within the organization. `name` and `email_address` are
    null when the underlying account is unavailable or has been deleted;
    `deleted` is true only for deleted accounts.

    - `type: "user_actor"`

      Actor type. Always `user_actor`.

      default: user_actor

    - `deleted: boolean`

      True only when the underlying account has been deleted.

      default: false

    - `email_address: string or null`

      The user's email address. Null when the account is unavailable or has been deleted.

    - `name: string or null`

      The user's current display name. Null when the account is unavailable, has been deleted, or has no name set.

    - `user_id: string`

      Tagged ID of the user.

  - `SpendLimitScopedAPIKeyActor object`

    A scoped Admin API key acting on behalf of the organization.

    - `type: "scoped_api_key_actor"`

      default: scoped_api_key_actor

    - `scoped_api_key_id: string`

### Spend Limit Increase Request Auto Approval Resolution

- `SpendLimitIncreaseRequestAutoApprovalResolution object`

  The request was approved automatically under the organization's
  auto-approval setting. The member's per-user limit for the request's
  `period` was raised by a fixed amount for the rest of that period. While
  the raise is in place, that limit's `auto_raise` field says when it
  expires.

  - `type: "auto_approval"`

    Always `auto_approval` for this variant.

    default: auto_approval

  - `amount: string`

    The per-user limit the approval set, as a non-negative integer decimal string in the minor unit of `currency`.

  - `currency: string`

    ISO 4217 code of the currency of `amount` and `increase_amount`.

  - `increase_amount: string`

    What the approval added to the limit that stopped the member, as a non-negative integer decimal string in the minor unit of `currency`.

### Spend Limit Increase Request Decision Resolution

- `SpendLimitIncreaseRequestDecisionResolution object`

  The request was resolved in some way other than automatic approval: an
  approve or deny call to this API, an admin's action in claude.ai, or an
  action by Anthropic.

  - `type: "decision"`

    Always `decision` for this variant.

    default: decision

### Spend Limit Increase Request Resolution

- `SpendLimitIncreaseRequestResolution = SpendLimitIncreaseRequestDecisionResolution or SpendLimitIncreaseRequestAutoApprovalResolution`

  How the request was resolved: `auto_approval` when it was approved automatically under the organization's auto-approval setting, and `decision` for every other resolution (an approve or deny call to this API, an admin's action in claude.ai, or an action by Anthropic).

  - `SpendLimitIncreaseRequestDecisionResolution object`

    The request was resolved in some way other than automatic approval: an
    approve or deny call to this API, an admin's action in claude.ai, or an
    action by Anthropic.

    - `type: "decision"`

      Always `decision` for this variant.

      default: decision

  - `SpendLimitIncreaseRequestAutoApprovalResolution object`

    The request was approved automatically under the organization's
    auto-approval setting. The member's per-user limit for the request's
    `period` was raised by a fixed amount for the rest of that period. While
    the raise is in place, that limit's `auto_raise` field says when it
    expires.

    - `type: "auto_approval"`

      Always `auto_approval` for this variant.

      default: auto_approval

    - `amount: string`

      The per-user limit the approval set, as a non-negative integer decimal string in the minor unit of `currency`.

    - `currency: string`

      ISO 4217 code of the currency of `amount` and `increase_amount`.

    - `increase_amount: string`

      What the approval added to the limit that stopped the member, as a non-negative integer decimal string in the minor unit of `currency`.

### Spend Limit Increase Request Resolved By

- `SpendLimitIncreaseRequestResolvedBy = SpendLimitUserActor or SpendLimitScopedAPIKeyActor`

  Who approved or denied the increase request.

  - `SpendLimitUserActor object`

    A user within the organization. `name` and `email_address` are
    null when the underlying account is unavailable or has been deleted;
    `deleted` is true only for deleted accounts.

    - `type: "user_actor"`

      Actor type. Always `user_actor`.

      default: user_actor

    - `deleted: boolean`

      True only when the underlying account has been deleted.

      default: false

    - `email_address: string or null`

      The user's email address. Null when the account is unavailable or has been deleted.

    - `name: string or null`

      The user's current display name. Null when the account is unavailable, has been deleted, or has no name set.

    - `user_id: string`

      Tagged ID of the user.

  - `SpendLimitScopedAPIKeyActor object`

    A scoped Admin API key acting on behalf of the organization.

    - `type: "scoped_api_key_actor"`

      default: scoped_api_key_actor

    - `scoped_api_key_id: string`

### Spend Limit Increase Request Status

- `SpendLimitIncreaseRequestStatus = "approved" or "denied" or "pending"`

  - `"approved"`

  - `"denied"`

  - `"pending"`

### Increase Request Approve Response

- `IncreaseRequestApproveResponse object`

  - `type: "spend_limit_increase_request"`

    default: spend_limit_increase_request

  - `id: string`

  - `actor: SpendLimitIncreaseRequestActor`

    Who submitted the increase request.

    - `SpendLimitUserActor object`

      A user within the organization. `name` and `email_address` are
      null when the underlying account is unavailable or has been deleted;
      `deleted` is true only for deleted accounts.

      - `type: "user_actor"`

        Actor type. Always `user_actor`.

        default: user_actor

      - `deleted: boolean`

        True only when the underlying account has been deleted.

        default: false

      - `email_address: string or null`

        The user's email address. Null when the account is unavailable or has been deleted.

      - `name: string or null`

        The user's current display name. Null when the account is unavailable, has been deleted, or has no name set.

      - `user_id: string`

        Tagged ID of the user.

    - `SpendLimitScopedAPIKeyActor object`

      A scoped Admin API key acting on behalf of the organization.

      - `type: "scoped_api_key_actor"`

        default: scoped_api_key_actor

      - `scoped_api_key_id: string`

  - `created_at: string`

    format: date-time

  - `period: SpendLimitPeriod`

    - `"daily"`

    - `"monthly"`

    - `"weekly"`

  - `resolution: SpendLimitIncreaseRequestResolution or null`

    How the request was resolved, or `null` while it is pending.

    - `SpendLimitIncreaseRequestDecisionResolution object`

      The request was resolved in some way other than automatic approval: an
      approve or deny call to this API, an admin's action in claude.ai, or an
      action by Anthropic.

      - `type: "decision"`

        Always `decision` for this variant.

        default: decision

    - `SpendLimitIncreaseRequestAutoApprovalResolution object`

      The request was approved automatically under the organization's
      auto-approval setting. The member's per-user limit for the request's
      `period` was raised by a fixed amount for the rest of that period. While
      the raise is in place, that limit's `auto_raise` field says when it
      expires.

      - `type: "auto_approval"`

        Always `auto_approval` for this variant.

        default: auto_approval

      - `amount: string`

        The per-user limit the approval set, as a non-negative integer decimal string in the minor unit of `currency`.

      - `currency: string`

        ISO 4217 code of the currency of `amount` and `increase_amount`.

      - `increase_amount: string`

        What the approval added to the limit that stopped the member, as a non-negative integer decimal string in the minor unit of `currency`.

  - `resolved_at: string or null`

    format: date-time

  - `resolved_by: SpendLimitIncreaseRequestResolvedBy or null`

    Who approved or denied the increase request.

    - `SpendLimitUserActor object`

      A user within the organization. `name` and `email_address` are
      null when the underlying account is unavailable or has been deleted;
      `deleted` is true only for deleted accounts.

    - `SpendLimitScopedAPIKeyActor object`

      A scoped Admin API key acting on behalf of the organization.

  - `spend_limit: SpendLimit or null`

    A configured spend limit: a cap on metered spend for one scope and period.

    - `type: "spend_limit"`

      Object type. Always `spend_limit`.

      default: spend_limit

    - `id: string`

      Unique tagged ID of the spend limit (`spl_...`).

    - `amount: string or null`

      Limit amount as a non-negative integer decimal string in the minor unit of `currency` (cents for USD): "50000" is $500.00. `null` means no numeric cap is configured at this scope — see the effective report for whether a limit applies.

    - `auto_raise: SpendLimitAutoRaise or null`

      Read-only. The automatic raise on this limit, or `null` if it has none. Only a Claude Enterprise member's per-user limit can have one. The raise is set when the member's spend-limit increase request is approved automatically, and Anthropic reverts the limit some time after the raise's `expires_at`. Setting the limit to a different amount before the revert, through this API or in claude.ai, ends the raise for good: this field becomes `null` and the limit is not reverted, even if a later write sets the raised amount again. Setting the same amount leaves the raise in place, and the limit still reverts. A later period's automatic approval can start a new raise on the same limit.

      - `expires_at: string`

        RFC 3339 datetime at which the raise expires: the start of the limit's next period. The limit keeps the raised amount until Anthropic reverts it some time later, so this can be in the past.

        format: date-time

      - `reverts_to: SpendLimitAutoRaiseRevertsTo`

        What the revert does: restore the member's earlier per-user amount, or remove this limit so an inherited one applies again.

        - `SpendLimitAutoRaiseRevertsToAmount object`

          The member had a per-user limit before the raise. The revert restores
          this amount.

          - `type: "amount"`

            Always `amount` for this variant.

            default: amount

          - `amount: string`

            The per-user limit the member had before the raise, as a non-negative integer decimal string in the minor unit of the limit's `currency`.

        - `SpendLimitAutoRaiseRevertsToInherited object`

          The member had no per-user limit for this period before the raise. The
          revert removes this limit, and any inherited limit applies again.

          - `type: "inherited"`

            Always `inherited` for this variant.

            default: inherited

      - `spend_limit_increase_request_id: string`

        Tagged ID (`slir_...`) of the spend-limit increase request whose automatic approval set this limit.

    - `created_at: string`

      RFC 3339 datetime at which the spend limit was created.

      format: date-time

    - `currency: string`

      ISO 4217 code of the organization's billing currency; the unit for `amount`.

    - `is_enabled: boolean`

      Read-only. `false` when extra usage is switched off for this organization (`organization` limit); `amount` is kept and applies again when it's switched back on. Always `true` for other limits.

    - `period: SpendLimitPeriod`

      Length of the window the limit resets over. `amount` caps spend within each period.

    - `scope: SpendLimitUserScope or SpendLimitSeatTierScope or SpendLimitRBACGroupScope or 4 more`

      What the limit applies to. A tagged union on `type`; each variant carries the identifier for its scope.

      - `SpendLimitUserScope object`

        Scope selecting a single member of the organization.

        - `type: "user"`

          Scope type. Always `user` for this scope.

          default: user

        - `user_id: string`

          Tagged ID of the member the spend limit applies to.

      - `SpendLimitSeatTierScope object`

        - `type: "seat_tier"`

          default: seat_tier

        - `seat_tier: string`

      - `SpendLimitRBACGroupScope object`

        - `type: "rbac_group"`

          default: rbac_group

        - `rbac_group_id: string`

      - `SpendLimitOrganizationServiceScope object`

        - `type: "organization_service"`

          default: organization_service

        - `service: string`

      - `SpendLimitOrganizationScope object`

        - `type: "organization"`

          default: organization

      - `SpendLimitWorkspaceScope object`

        Scope selecting one workspace of a Claude Console organization.

        - `type: "workspace"`

          Scope type. Always `workspace` for this scope.

          default: workspace

        - `workspace_id: string`

          Tagged ID of the workspace the spend limit applies to.

      - `SpendLimitUsageTierScope object`

        Scope of the monthly spend cap Anthropic sets for a Claude Console
        organization from its usage tier, or a higher cap Anthropic granted the
        organization. Read-only; its `created_at` and `updated_at` are the
        organization's creation time, so `amount` can change while `updated_at` stays
        the same.

        - `type: "usage_tier"`

          Scope type. Always `usage_tier` for this scope.

          default: usage_tier

    - `updated_at: string`

      RFC 3339 datetime at which the spend limit was last modified.

      format: date-time

  - `spend_summary: SpendSummary or null`

    Per-member effective-limit report row (`GET /spend_limits/effective`).

    - `actor: SpendLimitUserActor or SpendLimitScopedAPIKeyActor`

      - `SpendLimitUserActor object`

        A user within the organization. `name` and `email_address` are
        null when the underlying account is unavailable or has been deleted;
        `deleted` is true only for deleted accounts.

      - `SpendLimitScopedAPIKeyActor object`

        A scoped Admin API key acting on behalf of the organization.

    - `amount: string or null`

      Effective limit amount as a non-negative integer decimal string in the minor unit of `currency` (cents for USD). `null` means no limit applies for this row's `period` — each period resolves independently, so another period may still cap this member.

    - `auto_raise: SpendLimitAutoRaise or null`

      The `auto_raise` of the limit that `spend_limit_id` identifies: `null` unless `source` is the member's own per-user limit (type `user`) and that limit has an automatic raise.

    - `currency: string`

      ISO 4217 code of the organization's billing currency; the unit for `amount` and `period_to_date_spend`.

    - `period: SpendLimitPeriod`

      Period this row's effective limit and spend are reported for.

    - `period_to_date_spend: string`

      The member's spend so far in the current period, as a non-negative decimal string in the minor unit of `currency` (cents for USD). May carry fractional minor units up to three decimal places (e.g. `"12050.5"`) — metered usage is not rounded to whole cents. Reads as `"0"` when the spend reading is temporarily unavailable.

    - `scope: SpendLimitUserScope or SpendLimitSeatTierScope or SpendLimitRBACGroupScope or 4 more`

      - `SpendLimitUserScope object`

        Scope selecting a single member of the organization.

      - `SpendLimitSeatTierScope object`

      - `SpendLimitRBACGroupScope object`

      - `SpendLimitOrganizationServiceScope object`

      - `SpendLimitOrganizationScope object`

      - `SpendLimitWorkspaceScope object`

        Scope selecting one workspace of a Claude Console organization.

      - `SpendLimitUsageTierScope object`

        Scope of the monthly spend cap Anthropic sets for a Claude Console
        organization from its usage tier, or a higher cap Anthropic granted the
        organization. Read-only; its `created_at` and `updated_at` are the
        organization's creation time, so `amount` can change while `updated_at` stays
        the same.

    - `source: SpendLimitUserScope or SpendLimitSeatTierScope or SpendLimitRBACGroupScope or 4 more`

      - `SpendLimitUserScope object`

        Scope selecting a single member of the organization.

      - `SpendLimitSeatTierScope object`

      - `SpendLimitRBACGroupScope object`

      - `SpendLimitOrganizationServiceScope object`

      - `SpendLimitOrganizationScope object`

      - `SpendLimitWorkspaceScope object`

        Scope selecting one workspace of a Claude Console organization.

      - `SpendLimitUsageTierScope object`

        Scope of the monthly spend cap Anthropic sets for a Claude Console
        organization from its usage tier, or a higher cap Anthropic granted the
        organization. Read-only; its `created_at` and `updated_at` are the
        organization's creation time, so `amount` can change while `updated_at` stays
        the same.

    - `spend_limit_id: string`

  - `status: SpendLimitIncreaseRequestStatus`

    - `"approved"`

    - `"denied"`

    - `"pending"`