---
title: Installation Settings
url: https://platform.claude.com/docs/en/api/organization/plugins/installation_settings
---

# Installation Settings

## List Plugin Installation Settings

**GET** `/v1/organizations/plugins/{plugin_id}/installation_settings`

List an organization-owned Plugin's installation settings, which say which
members it is for, most recently created first.

The list holds the Plugin's own organization-wide setting (absent while the Plugin
inherits its marketplace's default) and each RBAC Group's own setting. A
member-owned Plugin has shares instead, so this path returns 404 for one.

**Accepted credentials:** an Admin API key with the `read:plugins` or `read:org_audit` scope, or a Compliance Access Key with the `read:compliance_org_data` scope. That scope is accepted only while the Compliance API is enabled.

**Rate limit:** 300 requests per minute for the organization the key was created in (the parent organization, if the key has no organization of its own), shared by all Plugins API `GET` and validation requests.

The `anthropic-beta: ce-plugins-2026-09-01` header is accepted but not required. A request without it must send `anthropic-version`. The Plugins API is available to Claude Enterprise organizations only. It is not available to Claude Platform (Claude Console) organizations, or to organizations with HIPAA readiness enabled.

### Path parameters

- `plugin_id: string`

  ID of the Plugin (prefixed `plugin_`).

### Query parameters

- `limit: optional number`

  Number of items to return per page.

  Defaults to `20`. Ranges from `1` to `100`.

  default: 20, minimum: 1, maximum: 100

- `organization_id: optional string`

  For a `read:org_audit` or `read:compliance_org_data` key created for all of a parent organization's linked organizations: a child organization of that parent to read instead of the organization the key was created in, given as the organization's UUID or its `org_`-prefixed ID. A value that is neither returns a 400; an organization that is not a child of the key's parent, or where the Plugins API is not available, returns a 404. Any other key may pass only its own organization's ID here; another organization returns a 404. A key with no organization of its own must always pass `organization_id`.

- `page: optional string`

  Optionally set to the `next_page` token from the previous response.

  maxLength: 2048

- `target_type: optional "organization" or "rbac_group"`

  Only settings for this kind of target: `organization` (the organization-wide setting) or `rbac_group` (an RBAC Group's).

  - `"organization"`

  - `"rbac_group"`

### Headers

- `"anthropic-version": optional string`

  The version of the Claude API you want to use.

  Read more about versioning and our version history [here](https://platform.claude.com/docs/en/api/versioning?sdk=http).

### Returns

- `data: array of PluginInstallationSetting`

  - `type: "plugin_installation_setting"`

    Always `plugin_installation_setting`.

    default: plugin_installation_setting

  - `created_at: string`

    When the target was first given a setting for this Plugin.

    format: date-time

  - `installation_preference: PluginInstallationPreference`

    The setting the target holds for this Plugin. One of `required`, `auto_install`, `available`, `not_available`; a value this API does not yet name is returned as stored.

    - `"auto_install"`

    - `"available"`

    - `"not_available"`

    - `"required"`

  - `plugin_id: string`

    The Plugin's ID.

  - `target: PluginInstallationTarget`

    Whose setting this is: `organization` (the Plugin's own organization-wide setting) or `rbac_group` (one RBAC Group's own setting).

    - `PluginTargetOrganization object`

      - `type: "organization"`

        Every member of the organization.

        default: organization

    - `PluginTargetRBACGroup object`

      - `type: "rbac_group"`

        An RBAC Group.

        default: rbac_group

      - `rbac_group_id: string`

        The RBAC Group's ID.

  - `updated_at: string`

    When its setting last changed.

    format: date-time

- `next_page: string or null`

  Token to provide in as `page` in the subsequent request to retrieve the next page of data.

### Example

```bash
curl https://api.anthropic.com/v1/organizations/plugins/$PLUGIN_ID/installation_settings \
    -H 'anthropic-version: 2026-10-21' \
    -H "Authorization: Bearer $ANTHROPIC_API_KEY"
```

#### Response (200)

```json
{
  "data": [
    {
      "created_at": "2026-03-14T09:26:53.589793Z",
      "installation_preference": "auto_install",
      "plugin_id": "plugin_01JyHfbRkZvD1gW7oTqXc3Ne",
      "target": {
        "type": "organization"
      },
      "type": "plugin_installation_setting",
      "updated_at": "2026-03-14T09:26:53.589793Z"
    }
  ],
  "next_page": "page_MjAyNi0wOS0xNlQxNDowNTowOVo"
}
```

## Set Plugin Installation Setting

**POST** `/v1/organizations/plugins/{plugin_id}/installation_settings/{target}`

Set or change an organization-owned Plugin's installation setting for the whole
organization or for one RBAC Group.

Writing the value a target already holds of its own changes nothing.

A member-owned Plugin has shares instead of installation settings, so this path
returns 404 for one.

Send a Plugin's installation-setting writes one at a time. If several writes for the
same Plugin arrive at the same time, the server handles them one after another and
can answer some of them with `503` instead of applying them. That `503` carries
`x-should-retry: true`, and the write is safe to repeat: wait a second or two, then
send it again.

**Accepted credentials:** an Admin API key with the `write:plugins` scope.

**Rate limit:** 60 requests per minute per organization, shared by all Plugins API requests that create, change, or delete something.

The `anthropic-beta: ce-plugins-2026-09-01` header is accepted but not required. A request without it must send `anthropic-version`. The Plugins API is available to Claude Enterprise organizations only. It is not available to Claude Platform (Claude Console) organizations, or to organizations with HIPAA readiness enabled.

### Path parameters

- `plugin_id: string`

  ID of the Plugin (prefixed `plugin_`).

- `target: string`

  The target whose setting is written: the literal `organization` for the Plugin's organization-wide setting, or an RBAC Group's ID (prefixed `rbac_group_`) for that group's own setting. Writing the `organization` target stops the Plugin from inheriting its marketplace's default, even when the value written equals that default.

### Headers

- `"anthropic-version": optional string`

  The version of the Claude API you want to use.

  Read more about versioning and our version history [here](https://platform.claude.com/docs/en/api/versioning?sdk=http).

### Body parameters

- `installation_preference: PluginInstallationPreference`

  The installation setting the target is to hold for this Plugin: one of `required`, `auto_install`, `available`, `not_available`.

  - `"auto_install"`

  - `"available"`

  - `"not_available"`

  - `"required"`

### Returns

- `PluginInstallationSetting object`

  The installation setting an organization-owned Plugin holds for one
  target. It has no ID of its own: it is addressed by the Plugin's ID and the
  target.

  - `type: "plugin_installation_setting"`

    Always `plugin_installation_setting`.

    default: plugin_installation_setting

  - `created_at: string`

    When the target was first given a setting for this Plugin.

    format: date-time

  - `installation_preference: PluginInstallationPreference`

    The setting the target holds for this Plugin. One of `required`, `auto_install`, `available`, `not_available`; a value this API does not yet name is returned as stored.

    - `"auto_install"`

    - `"available"`

    - `"not_available"`

    - `"required"`

  - `plugin_id: string`

    The Plugin's ID.

  - `target: PluginInstallationTarget`

    Whose setting this is: `organization` (the Plugin's own organization-wide setting) or `rbac_group` (one RBAC Group's own setting).

    - `PluginTargetOrganization object`

      - `type: "organization"`

        Every member of the organization.

        default: organization

    - `PluginTargetRBACGroup object`

      - `type: "rbac_group"`

        An RBAC Group.

        default: rbac_group

      - `rbac_group_id: string`

        The RBAC Group's ID.

  - `updated_at: string`

    When its setting last changed.

    format: date-time

### Errors

Any method can also return the general [HTTP errors](https://platform.claude.com/docs/en/api/errors?sdk=http).

Each code below is the value of `error.details.error_code` in the response body.

- `sandbox_egress_restricted` (HTTP status 403)

  The request came from a Claude sandbox with restricted network access, which is not allowed to make this request. Send it from outside the sandbox, or from a sandbox with unrestricted network access.

### Example

```bash
curl https://api.anthropic.com/v1/organizations/plugins/$PLUGIN_ID/installation_settings/$TARGET \
    -H 'Content-Type: application/json' \
    -H 'anthropic-version: 2026-10-21' \
    -H "Authorization: Bearer $ANTHROPIC_API_KEY" \
    -d '{
          "installation_preference": "required"
        }'
```

#### Response (200)

```json
{
  "created_at": "2026-03-14T09:26:53.589793Z",
  "installation_preference": "auto_install",
  "plugin_id": "plugin_01JyHfbRkZvD1gW7oTqXc3Ne",
  "target": {
    "type": "organization"
  },
  "type": "plugin_installation_setting",
  "updated_at": "2026-03-14T09:26:53.589793Z"
}
```

## Remove Plugin Installation Setting

**DELETE** `/v1/organizations/plugins/{plugin_id}/installation_settings/{target}`

Remove an organization-owned Plugin's own installation setting for the whole
organization or for one RBAC Group.

Removing the `organization` target returns the Plugin to its marketplace's default
installation setting and leaves the groups' settings in place. Removing a group's
setting makes the group's members fall back to the Plugin's organization-wide setting
or to the settings of their other groups.

A target that holds no setting of its own returns 404 (a Plugin that already inherits
its marketplace's default holds no `organization` setting), and so does a member-owned
Plugin.

A removal counts as one of the Plugin's installation-setting writes: send all of those
writes one at a time. If several arrive for the same Plugin at the same time, the server
handles them one after another and can answer some of them with `503` and
`x-should-retry: true` instead of applying them; wait a second or two and send the
removal again. A `404` on the repeat means the setting is already gone.

**Accepted credentials:** an Admin API key with the `write:plugins` scope.

**Rate limit:** 60 requests per minute per organization, shared by all Plugins API requests that create, change, or delete something.

The `anthropic-beta: ce-plugins-2026-09-01` header is accepted but not required. A request without it must send `anthropic-version`. The Plugins API is available to Claude Enterprise organizations only. It is not available to Claude Platform (Claude Console) organizations, or to organizations with HIPAA readiness enabled.

### Path parameters

- `plugin_id: string`

  ID of the Plugin (prefixed `plugin_`).

- `target: string`

  The target whose own setting is removed: the literal `organization` for the Plugin's organization-wide setting, or an RBAC Group's ID (prefixed `rbac_group_`) for that group's own setting. Removing the `organization` setting returns the Plugin to its marketplace's default.

### Headers

- `"anthropic-version": optional string`

  The version of the Claude API you want to use.

  Read more about versioning and our version history [here](https://platform.claude.com/docs/en/api/versioning?sdk=http).

### Returns

- `DeletedPluginInstallationSetting object`

  Confirmation that one target's installation setting was removed, naming
  the Plugin and the target in place of an ID.

  - `type: "plugin_installation_setting_deleted"`

    Always `plugin_installation_setting_deleted`.

    default: plugin_installation_setting_deleted

  - `plugin_id: string`

    The Plugin's ID.

  - `target: PluginInstallationTarget`

    Whose setting was removed.

    - `PluginTargetOrganization object`

      - `type: "organization"`

        Every member of the organization.

        default: organization

    - `PluginTargetRBACGroup object`

      - `type: "rbac_group"`

        An RBAC Group.

        default: rbac_group

      - `rbac_group_id: string`

        The RBAC Group's ID.

### Errors

Any method can also return the general [HTTP errors](https://platform.claude.com/docs/en/api/errors?sdk=http).

Each code below is the value of `error.details.error_code` in the response body.

- `sandbox_egress_restricted` (HTTP status 403)

  The request came from a Claude sandbox with restricted network access, which is not allowed to make this request. Send it from outside the sandbox, or from a sandbox with unrestricted network access.

### Example

```bash
curl https://api.anthropic.com/v1/organizations/plugins/$PLUGIN_ID/installation_settings/$TARGET \
    -X DELETE \
    -H 'anthropic-version: 2026-10-21' \
    -H "Authorization: Bearer $ANTHROPIC_API_KEY"
```

#### Response (200)

```json
{
  "plugin_id": "plugin_01JyHfbRkZvD1gW7oTqXc3Ne",
  "target": {
    "type": "organization"
  },
  "type": "plugin_installation_setting_deleted"
}
```

## Domain types

### Deleted Plugin Installation Setting

- `DeletedPluginInstallationSetting object`

  Confirmation that one target's installation setting was removed, naming
  the Plugin and the target in place of an ID.

  - `type: "plugin_installation_setting_deleted"`

    Always `plugin_installation_setting_deleted`.

    default: plugin_installation_setting_deleted

  - `plugin_id: string`

    The Plugin's ID.

  - `target: PluginInstallationTarget`

    Whose setting was removed.

    - `PluginTargetOrganization object`

      - `type: "organization"`

        Every member of the organization.

        default: organization

    - `PluginTargetRBACGroup object`

      - `type: "rbac_group"`

        An RBAC Group.

        default: rbac_group

      - `rbac_group_id: string`

        The RBAC Group's ID.

### Plugin Installation Setting

- `PluginInstallationSetting object`

  The installation setting an organization-owned Plugin holds for one
  target. It has no ID of its own: it is addressed by the Plugin's ID and the
  target.

  - `type: "plugin_installation_setting"`

    Always `plugin_installation_setting`.

    default: plugin_installation_setting

  - `created_at: string`

    When the target was first given a setting for this Plugin.

    format: date-time

  - `installation_preference: PluginInstallationPreference`

    The setting the target holds for this Plugin. One of `required`, `auto_install`, `available`, `not_available`; a value this API does not yet name is returned as stored.

    - `"auto_install"`

    - `"available"`

    - `"not_available"`

    - `"required"`

  - `plugin_id: string`

    The Plugin's ID.

  - `target: PluginInstallationTarget`

    Whose setting this is: `organization` (the Plugin's own organization-wide setting) or `rbac_group` (one RBAC Group's own setting).

    - `PluginTargetOrganization object`

      - `type: "organization"`

        Every member of the organization.

        default: organization

    - `PluginTargetRBACGroup object`

      - `type: "rbac_group"`

        An RBAC Group.

        default: rbac_group

      - `rbac_group_id: string`

        The RBAC Group's ID.

  - `updated_at: string`

    When its setting last changed.

    format: date-time