---
title: Invites
url: https://platform.claude.com/docs/en/api/organization/invites
---

# Invites

## Create Invite

**POST** `/v1/organizations/invites`

Invite a user to join the organization by email.

On plans that draw members from a finite pool of purchased seats, the invite automatically consumes a seat from the lowest tier with availability; there is no seat-tier parameter. When no seat is free the request fails with a 400 error rather than purchasing a seat.

### Headers

- `"anthropic-version": optional string`

  The version of the Claude API you want to use.

  Read more about versioning and our version history [here](https://platform.claude.com/docs/en/api/versioning?sdk=http).

### Body parameters

- `email: string`

  Email of the User.

  format: email

- `role: "billing" or "claude_code_user" or "developer" or 2 more`

  Role for the invited User.

  The accepted values depend on the organization type. Console and API organizations accept `user`, `developer`, `billing`, and `claude_code_user`; `admin` cannot be assigned through the API. Claude Enterprise organizations accept `user` and `managed`; inviting with the `managed` role requires the `write:rbac_groups` scope in addition to `write:members`.

  - `"billing"`

  - `"claude_code_user"`

  - `"developer"`

  - `"managed"`

  - `"user"`

- `rbac_group_ids: optional array of string`

  RBAC group IDs to assign to the User when the Invite is accepted. A non-empty array is accepted only for a Claude Enterprise organization with RBAC groups, and requires the key to carry the `write:rbac_groups` scope.

  maxItems: 100

### Returns

- `OrganizationInvite object`

  - `type: "invite"`

    Object type.

    For Invites, this is always `"invite"`.

    default: invite

  - `id: string`

    ID of the Invite.

  - `accepted_at: string or null`

    RFC 3339 datetime string indicating when the Invite was accepted, or null.

    format: date-time

  - `created_by: OrganizationInviteActor or null`

    Who sent the Invite: a User, a service account, an API key or Anthropic. Null if the sender isn't recorded.

    - `OrganizationInviteUserActor object`

      - `type: "user_actor"`

        Actor type. Always `"user_actor"` for a User.

        default: user_actor

      - `user_id: string`

        ID of the User who sent the Invite.

    - `OrganizationInviteServiceAccountActor object`

      - `type: "service_account_actor"`

        Actor type. Always `"service_account_actor"` for a service account.

        default: service_account_actor

      - `service_account_id: string`

        ID of the service account that sent the Invite.

    - `OrganizationInviteAdminAPIKeyActor object`

      - `type: "admin_api_key_actor"`

        Actor type. Always `"admin_api_key_actor"` for an Admin API key.

        default: admin_api_key_actor

      - `admin_api_key_id: string`

        ID of the Admin API key that sent the Invite.

    - `OrganizationInviteAPIActor object`

      - `type: "api_actor"`

        Actor type. Always `"api_actor"` for an API key.

        default: api_actor

      - `api_key_id: string`

        ID of the API key that sent the Invite.

    - `OrganizationInviteAnthropicActor object`

      - `type: "anthropic_actor"`

        Actor type. Always `"anthropic_actor"` for Anthropic staff.

        default: anthropic_actor

      - `email_address: unknown or null`

        Always null. Anthropic staff aren't named.

  - `email: string`

    Email of the User being invited.

  - `expires_at: string`

    RFC 3339 datetime string indicating when the Invite expires.

    format: date-time

  - `invited_at: string`

    RFC 3339 datetime string indicating when the Invite was created.

    format: date-time

  - `rbac_group_ids: array of string`

    RBAC group IDs recorded on the Invite (Claude Enterprise organizations), to be assigned to the User when the Invite is accepted. `[]` when none.

  - `role: OrganizationRole`

    Organization role of the User.

    - `"admin"`

    - `"billing"`

    - `"claude_code_user"`

    - `"developer"`

    - `"managed"`

    - `"membership_admin"`

    - `"owner"`

    - `"primary_owner"`

    - `"user"`

  - `status: "accepted" or "deleted" or "expired" or "pending"`

    Status of the Invite.

    - `"accepted"`

    - `"deleted"`

    - `"expired"`

    - `"pending"`

### Errors

Any method can also return the general [HTTP errors](https://platform.claude.com/docs/en/api/errors?sdk=http).

Each code below is the value of `error.details.error_code` in the response body.

- `already_member` (HTTP status 400)

  The email address already belongs to a user in the organization. The message names the user.

- `cannot_invite_emails_with_unverified_domains` (HTTP status 400)

  The email address's domain is not one of the verified domains of the organization's parent organization.

- `email_domain_not_allowed` (HTTP status 400)

  The organization restricts invites to an allowed list of email domains, and the list is empty or does not include the email address's domain.

- `invite_already_exists` (HTTP status 400)

  A pending invite already exists for the email address. The message names the invite.

- `org_member_limit_exceeded` (HTTP status 400)

  The organization has reached the member limit that Anthropic set for it. Pending invites count toward the limit.

- `rbac_group_grants_owner_access` (HTTP status 400)

  A role attached to an RBAC Group in the request grants owner access, so this API does not add members to that group (directly or through an invite), remove its members, or delete it. Make the change in the organization's admin settings in Claude.

- `rbac_group_owner_access_unconfirmed` (HTTP status 400)

  The API could not finish checking whether an RBAC Group in the request grants owner access, so it made no change. Retrying the same request will not help. Make the change in the organization's admin settings in Claude.

- `sandbox_egress_restricted` (HTTP status 403)

  The request came from a Claude sandbox with restricted network access, which is not allowed to make this request. Send it from outside the sandbox, or from a sandbox with unrestricted network access.

### Example

```bash
curl https://api.anthropic.com/v1/organizations/invites \
    -H 'Content-Type: application/json' \
    -H 'anthropic-version: 2026-10-21' \
    -H "Authorization: Bearer $ANTHROPIC_API_KEY" \
    -d '{
          "email": "user@example.com",
          "role": "user"
        }'
```

#### Response (200)

```json
{
  "id": "invite_015gWxCN9Hfg2QhZwTK7Mdeu",
  "accepted_at": "2019-12-27T18:11:19.117Z",
  "created_by": {
    "type": "user_actor",
    "user_id": "user_01WxYzAbCdEfGhJkMnPqRsTu"
  },
  "email": "user@example.com",
  "expires_at": "2024-11-20T23:58:27.427722Z",
  "invited_at": "2024-10-30T23:58:27.427722Z",
  "rbac_group_ids": [
    "string"
  ],
  "role": "admin",
  "status": "pending",
  "type": "invite"
}
```

## List Invites

**GET** `/v1/organizations/invites`

List the organization's invites.

### Query parameters

- `after_id: optional string`

  ID of the object to use as a cursor for pagination. When provided, returns the page of results immediately after this object.

- `before_id: optional string`

  ID of the object to use as a cursor for pagination. When provided, returns the page of results immediately before this object.

- `email: optional string`

  Filter by the email address the Invite was sent to. Matches the same way as the Users list's `email` filter (normalized, case-insensitive).

  format: email

- `limit: optional number`

  Number of items to return per page.

  Defaults to `20`. Ranges from `1` to `1000`.

  default: 20, minimum: 1, maximum: 1000

- `"roles[]": optional array of string`

  Filter to items whose `role` equals one of the supplied values. Repeatable; values are OR'ed together.

  Accepted values depend on the organization type: Console and API organizations accept `user`, `developer`, `billing`, `admin`, and `claude_code_user`; Claude Enterprise organizations accept `user`, `owner`, `primary_owner`, `membership_admin`, and `managed`.

- `"statuses[]": optional array of "accepted" or "expired" or "pending"`

  Filter by Invite status. Repeatable; values are OR'ed together. Omit to return `pending`, `accepted`, and `expired` Invites alike.

  - `"accepted"`

  - `"expired"`

  - `"pending"`

### Headers

- `"anthropic-version": optional string`

  The version of the Claude API you want to use.

  Read more about versioning and our version history [here](https://platform.claude.com/docs/en/api/versioning?sdk=http).

### Returns

- `data: array of OrganizationInvite`

  - `type: "invite"`

    Object type.

    For Invites, this is always `"invite"`.

    default: invite

  - `id: string`

    ID of the Invite.

  - `accepted_at: string or null`

    RFC 3339 datetime string indicating when the Invite was accepted, or null.

    format: date-time

  - `created_by: OrganizationInviteActor or null`

    Who sent the Invite: a User, a service account, an API key or Anthropic. Null if the sender isn't recorded.

    - `OrganizationInviteUserActor object`

      - `type: "user_actor"`

        Actor type. Always `"user_actor"` for a User.

        default: user_actor

      - `user_id: string`

        ID of the User who sent the Invite.

    - `OrganizationInviteServiceAccountActor object`

      - `type: "service_account_actor"`

        Actor type. Always `"service_account_actor"` for a service account.

        default: service_account_actor

      - `service_account_id: string`

        ID of the service account that sent the Invite.

    - `OrganizationInviteAdminAPIKeyActor object`

      - `type: "admin_api_key_actor"`

        Actor type. Always `"admin_api_key_actor"` for an Admin API key.

        default: admin_api_key_actor

      - `admin_api_key_id: string`

        ID of the Admin API key that sent the Invite.

    - `OrganizationInviteAPIActor object`

      - `type: "api_actor"`

        Actor type. Always `"api_actor"` for an API key.

        default: api_actor

      - `api_key_id: string`

        ID of the API key that sent the Invite.

    - `OrganizationInviteAnthropicActor object`

      - `type: "anthropic_actor"`

        Actor type. Always `"anthropic_actor"` for Anthropic staff.

        default: anthropic_actor

      - `email_address: unknown or null`

        Always null. Anthropic staff aren't named.

  - `email: string`

    Email of the User being invited.

  - `expires_at: string`

    RFC 3339 datetime string indicating when the Invite expires.

    format: date-time

  - `invited_at: string`

    RFC 3339 datetime string indicating when the Invite was created.

    format: date-time

  - `rbac_group_ids: array of string`

    RBAC group IDs recorded on the Invite (Claude Enterprise organizations), to be assigned to the User when the Invite is accepted. `[]` when none.

  - `role: OrganizationRole`

    Organization role of the User.

    - `"admin"`

    - `"billing"`

    - `"claude_code_user"`

    - `"developer"`

    - `"managed"`

    - `"membership_admin"`

    - `"owner"`

    - `"primary_owner"`

    - `"user"`

  - `status: "accepted" or "deleted" or "expired" or "pending"`

    Status of the Invite.

    - `"accepted"`

    - `"deleted"`

    - `"expired"`

    - `"pending"`

- `first_id: string or null`

  First ID in the `data` list. Can be used as the `before_id` for the previous page.

- `has_more: boolean`

  Indicates if there are more results in the requested page direction.

- `last_id: string or null`

  Last ID in the `data` list. Can be used as the `after_id` for the next page.

### Example

```bash
curl https://api.anthropic.com/v1/organizations/invites \
    -H 'anthropic-version: 2026-10-21' \
    -H "Authorization: Bearer $ANTHROPIC_API_KEY"
```

#### Response (200)

```json
{
  "data": [
    {
      "id": "invite_015gWxCN9Hfg2QhZwTK7Mdeu",
      "accepted_at": "2019-12-27T18:11:19.117Z",
      "created_by": {
        "type": "user_actor",
        "user_id": "user_01WxYzAbCdEfGhJkMnPqRsTu"
      },
      "email": "user@example.com",
      "expires_at": "2024-11-20T23:58:27.427722Z",
      "invited_at": "2024-10-30T23:58:27.427722Z",
      "rbac_group_ids": [
        "string"
      ],
      "role": "admin",
      "status": "pending",
      "type": "invite"
    }
  ],
  "first_id": "first_id",
  "has_more": true,
  "last_id": "last_id"
}
```

## Get Invite

**GET** `/v1/organizations/invites/{invite_id}`

Retrieve an invite by ID.

### Path parameters

- `invite_id: string`

  ID of the Invite.

### Headers

- `"anthropic-version": optional string`

  The version of the Claude API you want to use.

  Read more about versioning and our version history [here](https://platform.claude.com/docs/en/api/versioning?sdk=http).

### Returns

- `OrganizationInvite object`

  - `type: "invite"`

    Object type.

    For Invites, this is always `"invite"`.

    default: invite

  - `id: string`

    ID of the Invite.

  - `accepted_at: string or null`

    RFC 3339 datetime string indicating when the Invite was accepted, or null.

    format: date-time

  - `created_by: OrganizationInviteActor or null`

    Who sent the Invite: a User, a service account, an API key or Anthropic. Null if the sender isn't recorded.

    - `OrganizationInviteUserActor object`

      - `type: "user_actor"`

        Actor type. Always `"user_actor"` for a User.

        default: user_actor

      - `user_id: string`

        ID of the User who sent the Invite.

    - `OrganizationInviteServiceAccountActor object`

      - `type: "service_account_actor"`

        Actor type. Always `"service_account_actor"` for a service account.

        default: service_account_actor

      - `service_account_id: string`

        ID of the service account that sent the Invite.

    - `OrganizationInviteAdminAPIKeyActor object`

      - `type: "admin_api_key_actor"`

        Actor type. Always `"admin_api_key_actor"` for an Admin API key.

        default: admin_api_key_actor

      - `admin_api_key_id: string`

        ID of the Admin API key that sent the Invite.

    - `OrganizationInviteAPIActor object`

      - `type: "api_actor"`

        Actor type. Always `"api_actor"` for an API key.

        default: api_actor

      - `api_key_id: string`

        ID of the API key that sent the Invite.

    - `OrganizationInviteAnthropicActor object`

      - `type: "anthropic_actor"`

        Actor type. Always `"anthropic_actor"` for Anthropic staff.

        default: anthropic_actor

      - `email_address: unknown or null`

        Always null. Anthropic staff aren't named.

  - `email: string`

    Email of the User being invited.

  - `expires_at: string`

    RFC 3339 datetime string indicating when the Invite expires.

    format: date-time

  - `invited_at: string`

    RFC 3339 datetime string indicating when the Invite was created.

    format: date-time

  - `rbac_group_ids: array of string`

    RBAC group IDs recorded on the Invite (Claude Enterprise organizations), to be assigned to the User when the Invite is accepted. `[]` when none.

  - `role: OrganizationRole`

    Organization role of the User.

    - `"admin"`

    - `"billing"`

    - `"claude_code_user"`

    - `"developer"`

    - `"managed"`

    - `"membership_admin"`

    - `"owner"`

    - `"primary_owner"`

    - `"user"`

  - `status: "accepted" or "deleted" or "expired" or "pending"`

    Status of the Invite.

    - `"accepted"`

    - `"deleted"`

    - `"expired"`

    - `"pending"`

### Example

```bash
curl https://api.anthropic.com/v1/organizations/invites/$INVITE_ID \
    -H 'anthropic-version: 2026-10-21' \
    -H "Authorization: Bearer $ANTHROPIC_API_KEY"
```

#### Response (200)

```json
{
  "id": "invite_015gWxCN9Hfg2QhZwTK7Mdeu",
  "accepted_at": "2019-12-27T18:11:19.117Z",
  "created_by": {
    "type": "user_actor",
    "user_id": "user_01WxYzAbCdEfGhJkMnPqRsTu"
  },
  "email": "user@example.com",
  "expires_at": "2024-11-20T23:58:27.427722Z",
  "invited_at": "2024-10-30T23:58:27.427722Z",
  "rbac_group_ids": [
    "string"
  ],
  "role": "admin",
  "status": "pending",
  "type": "invite"
}
```

## Delete Invite

**DELETE** `/v1/organizations/invites/{invite_id}`

Delete a pending invite.

### Path parameters

- `invite_id: string`

  ID of the Invite.

### Headers

- `"anthropic-version": optional string`

  The version of the Claude API you want to use.

  Read more about versioning and our version history [here](https://platform.claude.com/docs/en/api/versioning?sdk=http).

### Returns

- `type: "invite_deleted"`

  Deleted object type.

  For Invites, this is always `"invite_deleted"`.

  default: invite_deleted

- `invite_id: string`

  ID of the Invite.

- `id: string`

  **Deprecated**: Use `invite_id` instead; `id` always has the same value.

  ID of the Invite.

### Errors

Any method can also return the general [HTTP errors](https://platform.claude.com/docs/en/api/errors?sdk=http).

Each code below is the value of `error.details.error_code` in the response body.

- `sandbox_egress_restricted` (HTTP status 403)

  The request came from a Claude sandbox with restricted network access, which is not allowed to make this request. Send it from outside the sandbox, or from a sandbox with unrestricted network access.

### Example

```bash
curl https://api.anthropic.com/v1/organizations/invites/$INVITE_ID \
    -X DELETE \
    -H 'anthropic-version: 2026-10-21' \
    -H "Authorization: Bearer $ANTHROPIC_API_KEY"
```

#### Response (200)

```json
{
  "id": "invite_015gWxCN9Hfg2QhZwTK7Mdeu",
  "invite_id": "invite_015gWxCN9Hfg2QhZwTK7Mdeu",
  "type": "invite_deleted"
}
```

## Domain types

### Already Member Error Details

- `AlreadyMemberErrorDetails object`

  - `error_code: "already_member"`

### Cannot Invite Emails With Unverified Domains Error Details

- `CannotInviteEmailsWithUnverifiedDomainsErrorDetails object`

  - `error_code: "cannot_invite_emails_with_unverified_domains"`

### Email Domain Not Allowed Error Details

- `EmailDomainNotAllowedErrorDetails object`

  - `error_code: "email_domain_not_allowed"`

### Invite Already Exists Error Details

- `InviteAlreadyExistsErrorDetails object`

  - `error_code: "invite_already_exists"`

### Organization Invite

- `OrganizationInvite object`

  - `type: "invite"`

    Object type.

    For Invites, this is always `"invite"`.

    default: invite

  - `id: string`

    ID of the Invite.

  - `accepted_at: string or null`

    RFC 3339 datetime string indicating when the Invite was accepted, or null.

    format: date-time

  - `created_by: OrganizationInviteActor or null`

    Who sent the Invite: a User, a service account, an API key or Anthropic. Null if the sender isn't recorded.

    - `OrganizationInviteUserActor object`

      - `type: "user_actor"`

        Actor type. Always `"user_actor"` for a User.

        default: user_actor

      - `user_id: string`

        ID of the User who sent the Invite.

    - `OrganizationInviteServiceAccountActor object`

      - `type: "service_account_actor"`

        Actor type. Always `"service_account_actor"` for a service account.

        default: service_account_actor

      - `service_account_id: string`

        ID of the service account that sent the Invite.

    - `OrganizationInviteAdminAPIKeyActor object`

      - `type: "admin_api_key_actor"`

        Actor type. Always `"admin_api_key_actor"` for an Admin API key.

        default: admin_api_key_actor

      - `admin_api_key_id: string`

        ID of the Admin API key that sent the Invite.

    - `OrganizationInviteAPIActor object`

      - `type: "api_actor"`

        Actor type. Always `"api_actor"` for an API key.

        default: api_actor

      - `api_key_id: string`

        ID of the API key that sent the Invite.

    - `OrganizationInviteAnthropicActor object`

      - `type: "anthropic_actor"`

        Actor type. Always `"anthropic_actor"` for Anthropic staff.

        default: anthropic_actor

      - `email_address: unknown or null`

        Always null. Anthropic staff aren't named.

  - `email: string`

    Email of the User being invited.

  - `expires_at: string`

    RFC 3339 datetime string indicating when the Invite expires.

    format: date-time

  - `invited_at: string`

    RFC 3339 datetime string indicating when the Invite was created.

    format: date-time

  - `rbac_group_ids: array of string`

    RBAC group IDs recorded on the Invite (Claude Enterprise organizations), to be assigned to the User when the Invite is accepted. `[]` when none.

  - `role: OrganizationRole`

    Organization role of the User.

    - `"admin"`

    - `"billing"`

    - `"claude_code_user"`

    - `"developer"`

    - `"managed"`

    - `"membership_admin"`

    - `"owner"`

    - `"primary_owner"`

    - `"user"`

  - `status: "accepted" or "deleted" or "expired" or "pending"`

    Status of the Invite.

    - `"accepted"`

    - `"deleted"`

    - `"expired"`

    - `"pending"`

### Organization Invite Actor

- `OrganizationInviteActor = OrganizationInviteUserActor or OrganizationInviteServiceAccountActor or OrganizationInviteAdminAPIKeyActor or 2 more`

  - `OrganizationInviteUserActor object`

    - `type: "user_actor"`

      Actor type. Always `"user_actor"` for a User.

      default: user_actor

    - `user_id: string`

      ID of the User who sent the Invite.

  - `OrganizationInviteServiceAccountActor object`

    - `type: "service_account_actor"`

      Actor type. Always `"service_account_actor"` for a service account.

      default: service_account_actor

    - `service_account_id: string`

      ID of the service account that sent the Invite.

  - `OrganizationInviteAdminAPIKeyActor object`

    - `type: "admin_api_key_actor"`

      Actor type. Always `"admin_api_key_actor"` for an Admin API key.

      default: admin_api_key_actor

    - `admin_api_key_id: string`

      ID of the Admin API key that sent the Invite.

  - `OrganizationInviteAPIActor object`

    - `type: "api_actor"`

      Actor type. Always `"api_actor"` for an API key.

      default: api_actor

    - `api_key_id: string`

      ID of the API key that sent the Invite.

  - `OrganizationInviteAnthropicActor object`

    - `type: "anthropic_actor"`

      Actor type. Always `"anthropic_actor"` for Anthropic staff.

      default: anthropic_actor

    - `email_address: unknown or null`

      Always null. Anthropic staff aren't named.

### Organization Invite Admin API Key Actor

- `OrganizationInviteAdminAPIKeyActor object`

  - `type: "admin_api_key_actor"`

    Actor type. Always `"admin_api_key_actor"` for an Admin API key.

    default: admin_api_key_actor

  - `admin_api_key_id: string`

    ID of the Admin API key that sent the Invite.

### Organization Invite Anthropic Actor

- `OrganizationInviteAnthropicActor object`

  - `type: "anthropic_actor"`

    Actor type. Always `"anthropic_actor"` for Anthropic staff.

    default: anthropic_actor

  - `email_address: unknown or null`

    Always null. Anthropic staff aren't named.

### Organization Invite API Actor

- `OrganizationInviteAPIActor object`

  - `type: "api_actor"`

    Actor type. Always `"api_actor"` for an API key.

    default: api_actor

  - `api_key_id: string`

    ID of the API key that sent the Invite.

### Organization Invite Service Account Actor

- `OrganizationInviteServiceAccountActor object`

  - `type: "service_account_actor"`

    Actor type. Always `"service_account_actor"` for a service account.

    default: service_account_actor

  - `service_account_id: string`

    ID of the service account that sent the Invite.

### Organization Invite User Actor

- `OrganizationInviteUserActor object`

  - `type: "user_actor"`

    Actor type. Always `"user_actor"` for a User.

    default: user_actor

  - `user_id: string`

    ID of the User who sent the Invite.

### Invite Delete Response

- `InviteDeleteResponse object`

  - `type: "invite_deleted"`

    Deleted object type.

    For Invites, this is always `"invite_deleted"`.

    default: invite_deleted

  - `invite_id: string`

    ID of the Invite.

  - `id: string`

    **Deprecated**: Use `invite_id` instead; `id` always has the same value.

    ID of the Invite.

## Errors

### already_member

HTTP status 400

- `error_code: "already_member"`

  The email address already belongs to a user in the organization. The message names the user.

  - `details: AlreadyMemberErrorDetails`

    - `error_code: "already_member"`

### cannot_invite_emails_with_unverified_domains

HTTP status 400

- `error_code: "cannot_invite_emails_with_unverified_domains"`

  The email address's domain is not one of the verified domains of the organization's parent organization.

  - `details: CannotInviteEmailsWithUnverifiedDomainsErrorDetails`

    - `error_code: "cannot_invite_emails_with_unverified_domains"`

### email_domain_not_allowed

HTTP status 400

- `error_code: "email_domain_not_allowed"`

  The organization restricts invites to an allowed list of email domains, and the list is empty or does not include the email address's domain.

  - `details: EmailDomainNotAllowedErrorDetails`

    - `error_code: "email_domain_not_allowed"`

### invite_already_exists

HTTP status 400

- `error_code: "invite_already_exists"`

  A pending invite already exists for the email address. The message names the invite.

  - `details: InviteAlreadyExistsErrorDetails`

    - `error_code: "invite_already_exists"`