---
title: Issuers
url: https://platform.claude.com/docs/en/api/organization/federation/issuers
---

# Issuers

## Create Federation Issuer

**POST** `/v1/organizations/federation_issuers`

**Requires an OAuth access token with the `org:admin` scope**, from `ant auth login --scope org:admin` or a workload identity federation rule; Admin API keys are not accepted. See [Manage WIF with the Admin API](https://platform.claude.com/docs/en/manage-claude/wif-admin-api?sdk=http).

Register an OIDC issuer that Anthropic will trust for workload identity
federation in your organization.

The `jwks` field controls how the issuer's signing keys are obtained and
takes one of three shapes selected by `type`: `discovery` (resolve keys
through OIDC discovery), `explicit_url` (fetch keys from a fixed JWKS
URL), or `inline` (provide a static key set). When `jwks.type` is
`discovery` and no `discovery_base` is set, the issuer URL must be
publicly reachable over HTTPS so Anthropic can fetch the discovery
document; for `explicit_url` and `inline` modes the issuer URL is only
matched as the JWT's `iss` claim and is not fetched.

### Headers

- `"anthropic-version": optional string`

  The version of the Claude API you want to use.

  Read more about versioning and our version history [here](https://platform.claude.com/docs/en/api/versioning?sdk=http).

### Body parameters

- `issuer_url: string`

  The `iss` claim value to match against.

  minLength: 1

- `name: string`

  Slug identifier (lowercase, digits, hyphens). Unique within the organization; a duplicate name returns 409.

  minLength: 1, maxLength: 255

- `check_jti: optional boolean or null`

  Whether the jwt-bearer exchange enforces JTI single-use (replay protection) for tokens from this issuer. Defaults to true. Applies only to assertions carrying a `jti` claim; tokens without one are accepted without single-use enforcement.

- `jwks: optional JWKSDiscovery or JWKSExplicitURL or JWKSInline`

  How signing keys are obtained. Defaults to OIDC discovery.

  - `JWKSDiscovery object`

    JWKS via the issuer's OIDC discovery document.

    - `type: "discovery"`

    - `ca_cert_pem: optional string or null`

      Optional custom CA (PEM) for TLS verification of the JWKS fetch.

      maxLength: 8192

    - `discovery_base: optional string or null`

      Set when the discovery URL differs from `issuer_url`.

  - `JWKSExplicitURL object`

    JWKS fetched from a fixed endpoint.

    - `type: "explicit_url"`

    - `url: string`

      JWKS endpoint.

      minLength: 1

    - `ca_cert_pem: optional string or null`

      Optional custom CA (PEM) for TLS verification of the JWKS fetch.

      maxLength: 8192

  - `JWKSInline object`

    JWKS supplied directly; no network fetch.

    - `type: "inline"`

    - `keys: array of map[unknown]`

      Inline JWK objects.

      minItems: 1

- `max_jwt_lifetime_seconds: optional number or null`

  Maximum allowed iat→exp spread for assertions from this issuer (1-176400 seconds, i.e. up to 49h). Defaults to 3600 (1h). Assertions must carry both `iat` and `exp`; a missing `iat` is rejected.

  minimum: 1, maximum: 176400

### Returns

- `FederationIssuer object`

  Registered external OIDC identity provider.

  Records an external IdP the organization trusts for the RFC 7523
  jwt-bearer grant. The `issuer_url` must match the JWT `iss` claim exactly.

  - `type: "federation_issuer"`

    default: federation_issuer

  - `id: string`

    Tagged ID of the federation issuer.

  - `archived_at: string or null`

    If set, all rules referencing this issuer reject token exchange.

    format: date-time

  - `archived_by_actor_id: string or null`

    Tagged ID (`user_`/`svac_`) of the actor that archived this issuer.

  - `check_jti: boolean`

    Whether the jwt-bearer exchange enforces JTI single-use (replay protection) for tokens from this issuer. Applies only to assertions carrying a `jti` claim; tokens without one are accepted without single-use enforcement.

  - `created_at: string`

    When this issuer was created.

    format: date-time

  - `created_by_actor_id: string or null`

    Tagged ID (`user_`/`svac_`) of the actor that created this issuer.

  - `issuer_url: string`

    The `iss` claim value. Incoming JWTs must match exactly.

  - `jwks: JWKSDiscovery or JWKSExplicitURL or JWKSInline`

    How signing keys are obtained for signature verification.

    - `JWKSDiscovery object`

      JWKS via the issuer's OIDC discovery document.

      - `type: "discovery"`

      - `ca_cert_pem: optional string or null`

        Optional custom CA (PEM) for TLS verification of the JWKS fetch.

        maxLength: 8192

      - `discovery_base: optional string or null`

        Set when the discovery URL differs from `issuer_url`.

    - `JWKSExplicitURL object`

      JWKS fetched from a fixed endpoint.

      - `type: "explicit_url"`

      - `url: string`

        JWKS endpoint.

        minLength: 1

      - `ca_cert_pem: optional string or null`

        Optional custom CA (PEM) for TLS verification of the JWKS fetch.

        maxLength: 8192

    - `JWKSInline object`

      JWKS supplied directly; no network fetch.

      - `type: "inline"`

      - `keys: array of map[unknown]`

        Inline JWK objects.

        minItems: 1

  - `jwks_polling_disabled_at: string or null`

    If set, Anthropic's JWKS poller has paused polling for this issuer after repeated fetch failures. Re-enable by sending `jwks_polling_disabled: false` via the issuer update endpoint (POST) once the upstream JWKS endpoint is fixed. You may need a Console session for this if the issuer backs a rule with any scope other than `workspace:developer` or `workspace:inference`. See [Permissions and constraints](https://platform.claude.com/docs/en/manage-claude/wif-admin-api?sdk=http#permissions-and-constraints).

    format: date-time

  - `max_jwt_lifetime_seconds: number`

    Maximum allowed iat→exp spread for assertions from this issuer (1-176400 seconds, i.e. up to 49h). Assertions must carry both `iat` and `exp`; a missing `iat` is rejected.

  - `name: string`

    Admin-chosen slug identifier.

  - `poll_status: FederationIssuerPollStatus or null`

    Live state of Anthropic's JWKS polling for this issuer. Populated on both single-issuer retrieval and list responses, including archived issuers. Typically null for inline-key issuers (no polling), or when poll status is temporarily unavailable or polling has not started yet.

    - `consecutive_failures: number`

      Consecutive fetch failures since the last success.

    - `last_fetched_at: string or null`

      When the last successful fetch completed.

      format: date-time

    - `next_poll_at: string or null`

      When the next fetch is scheduled. Null if paused.

      format: date-time

  - `updated_at: string`

    When this issuer was last updated.

    format: date-time

  - `updated_by_actor_id: string or null`

    Tagged ID (`user_`/`svac_`) of the actor that last updated this issuer.

### Errors

Any method can also return the general [HTTP errors](https://platform.claude.com/docs/en/api/errors?sdk=http).

Each code below is the value of `error.details.error_code` in the response body.

- `sandbox_egress_restricted` (HTTP status 403)

  The request came from a Claude sandbox with restricted network access, which is not allowed to make this request. Send it from outside the sandbox, or from a sandbox with unrestricted network access.

### Example

```bash
curl https://api.anthropic.com/v1/organizations/federation_issuers \
    -H 'Content-Type: application/json' \
    -H 'anthropic-version: 2026-10-21' \
    -H "Authorization: Bearer $ANTHROPIC_API_KEY" \
    -d '{
          "issuer_url": "https://token.actions.githubusercontent.com",
          "name": "github-actions"
        }'
```

#### Response (200)

```json
{
  "id": "fdis_01SDCCSbTxrXDpWc1phhtcfK",
  "archived_at": "2019-12-27T18:11:19.117Z",
  "archived_by_actor_id": "archived_by_actor_id",
  "check_jti": true,
  "created_at": "2024-10-30T23:58:27.427722Z",
  "created_by_actor_id": "created_by_actor_id",
  "issuer_url": "https://token.actions.githubusercontent.com",
  "jwks": {
    "type": "discovery",
    "ca_cert_pem": "ca_cert_pem",
    "discovery_base": "discovery_base"
  },
  "jwks_polling_disabled_at": "2019-12-27T18:11:19.117Z",
  "max_jwt_lifetime_seconds": 0,
  "name": "github-actions",
  "poll_status": {
    "consecutive_failures": 0,
    "last_fetched_at": "2019-12-27T18:11:19.117Z",
    "next_poll_at": "2019-12-27T18:11:19.117Z"
  },
  "type": "federation_issuer",
  "updated_at": "2024-10-30T23:58:27.427722Z",
  "updated_by_actor_id": "updated_by_actor_id"
}
```

## List Federation Issuers

**GET** `/v1/organizations/federation_issuers`

**Requires an OAuth access token with the `org:admin` scope**, from `ant auth login --scope org:admin` or a workload identity federation rule; Admin API keys are not accepted. See [Manage WIF with the Admin API](https://platform.claude.com/docs/en/manage-claude/wif-admin-api?sdk=http).

List federation issuers in your organization.

Archived issuers are excluded unless `include_archived=true`.

### Query parameters

- `include_archived: optional boolean`

  Include archived resources. Defaults to false.

  default: false

- `limit: optional number`

  Number of results per page.

  default: 20, minimum: 1, maximum: 100

- `page: optional string`

  Opaque cursor from a previous response's `next_page`.

### Headers

- `"anthropic-version": optional string`

  The version of the Claude API you want to use.

  Read more about versioning and our version history [here](https://platform.claude.com/docs/en/api/versioning?sdk=http).

### Returns

- `data: array of FederationIssuer`

  - `type: "federation_issuer"`

    default: federation_issuer

  - `id: string`

    Tagged ID of the federation issuer.

  - `archived_at: string or null`

    If set, all rules referencing this issuer reject token exchange.

    format: date-time

  - `archived_by_actor_id: string or null`

    Tagged ID (`user_`/`svac_`) of the actor that archived this issuer.

  - `check_jti: boolean`

    Whether the jwt-bearer exchange enforces JTI single-use (replay protection) for tokens from this issuer. Applies only to assertions carrying a `jti` claim; tokens without one are accepted without single-use enforcement.

  - `created_at: string`

    When this issuer was created.

    format: date-time

  - `created_by_actor_id: string or null`

    Tagged ID (`user_`/`svac_`) of the actor that created this issuer.

  - `issuer_url: string`

    The `iss` claim value. Incoming JWTs must match exactly.

  - `jwks: JWKSDiscovery or JWKSExplicitURL or JWKSInline`

    How signing keys are obtained for signature verification.

    - `JWKSDiscovery object`

      JWKS via the issuer's OIDC discovery document.

      - `type: "discovery"`

      - `ca_cert_pem: optional string or null`

        Optional custom CA (PEM) for TLS verification of the JWKS fetch.

        maxLength: 8192

      - `discovery_base: optional string or null`

        Set when the discovery URL differs from `issuer_url`.

    - `JWKSExplicitURL object`

      JWKS fetched from a fixed endpoint.

      - `type: "explicit_url"`

      - `url: string`

        JWKS endpoint.

        minLength: 1

      - `ca_cert_pem: optional string or null`

        Optional custom CA (PEM) for TLS verification of the JWKS fetch.

        maxLength: 8192

    - `JWKSInline object`

      JWKS supplied directly; no network fetch.

      - `type: "inline"`

      - `keys: array of map[unknown]`

        Inline JWK objects.

        minItems: 1

  - `jwks_polling_disabled_at: string or null`

    If set, Anthropic's JWKS poller has paused polling for this issuer after repeated fetch failures. Re-enable by sending `jwks_polling_disabled: false` via the issuer update endpoint (POST) once the upstream JWKS endpoint is fixed. You may need a Console session for this if the issuer backs a rule with any scope other than `workspace:developer` or `workspace:inference`. See [Permissions and constraints](https://platform.claude.com/docs/en/manage-claude/wif-admin-api?sdk=http#permissions-and-constraints).

    format: date-time

  - `max_jwt_lifetime_seconds: number`

    Maximum allowed iat→exp spread for assertions from this issuer (1-176400 seconds, i.e. up to 49h). Assertions must carry both `iat` and `exp`; a missing `iat` is rejected.

  - `name: string`

    Admin-chosen slug identifier.

  - `poll_status: FederationIssuerPollStatus or null`

    Live state of Anthropic's JWKS polling for this issuer. Populated on both single-issuer retrieval and list responses, including archived issuers. Typically null for inline-key issuers (no polling), or when poll status is temporarily unavailable or polling has not started yet.

    - `consecutive_failures: number`

      Consecutive fetch failures since the last success.

    - `last_fetched_at: string or null`

      When the last successful fetch completed.

      format: date-time

    - `next_poll_at: string or null`

      When the next fetch is scheduled. Null if paused.

      format: date-time

  - `updated_at: string`

    When this issuer was last updated.

    format: date-time

  - `updated_by_actor_id: string or null`

    Tagged ID (`user_`/`svac_`) of the actor that last updated this issuer.

- `next_page: string or null`

  Opaque cursor for the next page, or null if no more results.

### Example

```bash
curl https://api.anthropic.com/v1/organizations/federation_issuers \
    -H 'anthropic-version: 2026-10-21' \
    -H "Authorization: Bearer $ANTHROPIC_API_KEY"
```

#### Response (200)

```json
{
  "data": [
    {
      "id": "fdis_01SDCCSbTxrXDpWc1phhtcfK",
      "archived_at": "2019-12-27T18:11:19.117Z",
      "archived_by_actor_id": "archived_by_actor_id",
      "check_jti": true,
      "created_at": "2024-10-30T23:58:27.427722Z",
      "created_by_actor_id": "created_by_actor_id",
      "issuer_url": "https://token.actions.githubusercontent.com",
      "jwks": {
        "type": "discovery",
        "ca_cert_pem": "ca_cert_pem",
        "discovery_base": "discovery_base"
      },
      "jwks_polling_disabled_at": "2019-12-27T18:11:19.117Z",
      "max_jwt_lifetime_seconds": 0,
      "name": "github-actions",
      "poll_status": {
        "consecutive_failures": 0,
        "last_fetched_at": "2019-12-27T18:11:19.117Z",
        "next_poll_at": "2019-12-27T18:11:19.117Z"
      },
      "type": "federation_issuer",
      "updated_at": "2024-10-30T23:58:27.427722Z",
      "updated_by_actor_id": "updated_by_actor_id"
    }
  ],
  "next_page": "next_page"
}
```

## Get Federation Issuer

**GET** `/v1/organizations/federation_issuers/{federation_issuer_id}`

**Requires an OAuth access token with the `org:admin` scope**, from `ant auth login --scope org:admin` or a workload identity federation rule; Admin API keys are not accepted. See [Manage WIF with the Admin API](https://platform.claude.com/docs/en/manage-claude/wif-admin-api?sdk=http).

Retrieve a federation issuer by its ID (`fdis_...`).

### Path parameters

- `federation_issuer_id: string`

  ID of the federation issuer.

### Headers

- `"anthropic-version": optional string`

  The version of the Claude API you want to use.

  Read more about versioning and our version history [here](https://platform.claude.com/docs/en/api/versioning?sdk=http).

### Returns

- `FederationIssuer object`

  Registered external OIDC identity provider.

  Records an external IdP the organization trusts for the RFC 7523
  jwt-bearer grant. The `issuer_url` must match the JWT `iss` claim exactly.

  - `type: "federation_issuer"`

    default: federation_issuer

  - `id: string`

    Tagged ID of the federation issuer.

  - `archived_at: string or null`

    If set, all rules referencing this issuer reject token exchange.

    format: date-time

  - `archived_by_actor_id: string or null`

    Tagged ID (`user_`/`svac_`) of the actor that archived this issuer.

  - `check_jti: boolean`

    Whether the jwt-bearer exchange enforces JTI single-use (replay protection) for tokens from this issuer. Applies only to assertions carrying a `jti` claim; tokens without one are accepted without single-use enforcement.

  - `created_at: string`

    When this issuer was created.

    format: date-time

  - `created_by_actor_id: string or null`

    Tagged ID (`user_`/`svac_`) of the actor that created this issuer.

  - `issuer_url: string`

    The `iss` claim value. Incoming JWTs must match exactly.

  - `jwks: JWKSDiscovery or JWKSExplicitURL or JWKSInline`

    How signing keys are obtained for signature verification.

    - `JWKSDiscovery object`

      JWKS via the issuer's OIDC discovery document.

      - `type: "discovery"`

      - `ca_cert_pem: optional string or null`

        Optional custom CA (PEM) for TLS verification of the JWKS fetch.

        maxLength: 8192

      - `discovery_base: optional string or null`

        Set when the discovery URL differs from `issuer_url`.

    - `JWKSExplicitURL object`

      JWKS fetched from a fixed endpoint.

      - `type: "explicit_url"`

      - `url: string`

        JWKS endpoint.

        minLength: 1

      - `ca_cert_pem: optional string or null`

        Optional custom CA (PEM) for TLS verification of the JWKS fetch.

        maxLength: 8192

    - `JWKSInline object`

      JWKS supplied directly; no network fetch.

      - `type: "inline"`

      - `keys: array of map[unknown]`

        Inline JWK objects.

        minItems: 1

  - `jwks_polling_disabled_at: string or null`

    If set, Anthropic's JWKS poller has paused polling for this issuer after repeated fetch failures. Re-enable by sending `jwks_polling_disabled: false` via the issuer update endpoint (POST) once the upstream JWKS endpoint is fixed. You may need a Console session for this if the issuer backs a rule with any scope other than `workspace:developer` or `workspace:inference`. See [Permissions and constraints](https://platform.claude.com/docs/en/manage-claude/wif-admin-api?sdk=http#permissions-and-constraints).

    format: date-time

  - `max_jwt_lifetime_seconds: number`

    Maximum allowed iat→exp spread for assertions from this issuer (1-176400 seconds, i.e. up to 49h). Assertions must carry both `iat` and `exp`; a missing `iat` is rejected.

  - `name: string`

    Admin-chosen slug identifier.

  - `poll_status: FederationIssuerPollStatus or null`

    Live state of Anthropic's JWKS polling for this issuer. Populated on both single-issuer retrieval and list responses, including archived issuers. Typically null for inline-key issuers (no polling), or when poll status is temporarily unavailable or polling has not started yet.

    - `consecutive_failures: number`

      Consecutive fetch failures since the last success.

    - `last_fetched_at: string or null`

      When the last successful fetch completed.

      format: date-time

    - `next_poll_at: string or null`

      When the next fetch is scheduled. Null if paused.

      format: date-time

  - `updated_at: string`

    When this issuer was last updated.

    format: date-time

  - `updated_by_actor_id: string or null`

    Tagged ID (`user_`/`svac_`) of the actor that last updated this issuer.

### Example

```bash
curl https://api.anthropic.com/v1/organizations/federation_issuers/$FEDERATION_ISSUER_ID \
    -H 'anthropic-version: 2026-10-21' \
    -H "Authorization: Bearer $ANTHROPIC_API_KEY"
```

#### Response (200)

```json
{
  "id": "fdis_01SDCCSbTxrXDpWc1phhtcfK",
  "archived_at": "2019-12-27T18:11:19.117Z",
  "archived_by_actor_id": "archived_by_actor_id",
  "check_jti": true,
  "created_at": "2024-10-30T23:58:27.427722Z",
  "created_by_actor_id": "created_by_actor_id",
  "issuer_url": "https://token.actions.githubusercontent.com",
  "jwks": {
    "type": "discovery",
    "ca_cert_pem": "ca_cert_pem",
    "discovery_base": "discovery_base"
  },
  "jwks_polling_disabled_at": "2019-12-27T18:11:19.117Z",
  "max_jwt_lifetime_seconds": 0,
  "name": "github-actions",
  "poll_status": {
    "consecutive_failures": 0,
    "last_fetched_at": "2019-12-27T18:11:19.117Z",
    "next_poll_at": "2019-12-27T18:11:19.117Z"
  },
  "type": "federation_issuer",
  "updated_at": "2024-10-30T23:58:27.427722Z",
  "updated_by_actor_id": "updated_by_actor_id"
}
```

## Update Federation Issuer

**POST** `/v1/organizations/federation_issuers/{federation_issuer_id}`

**Requires an OAuth access token with the `org:admin` scope**, from `ant auth login --scope org:admin` or a workload identity federation rule; Admin API keys are not accepted. See [Manage WIF with the Admin API](https://platform.claude.com/docs/en/manage-claude/wif-admin-api?sdk=http).

Partially update a federation issuer.

Setting `jwks` replaces the full JWKS shape at once. Archived issuers
cannot be updated; this returns 400. Create a new issuer instead.

To update an issuer that backs a rule with a scope other than
`workspace:developer` or `workspace:inference`, you may need a Console
session. See [Permissions and
constraints](https://platform.claude.com/docs/en/manage-claude/wif-admin-api?sdk=http#permissions-and-constraints).

### Path parameters

- `federation_issuer_id: string`

  ID of the federation issuer to update.

### Headers

- `"anthropic-version": optional string`

  The version of the Claude API you want to use.

  Read more about versioning and our version history [here](https://platform.claude.com/docs/en/api/versioning?sdk=http).

### Body parameters

- `check_jti: optional boolean or null`

  Whether the jwt-bearer exchange enforces JTI single-use (replay protection) for tokens from this issuer. Applies only to assertions carrying a `jti` claim; tokens without one are accepted without single-use enforcement.

- `issuer_url: optional string or null`

  Replaces the `iss` claim value to match against. For discovery-mode issuers without a `discovery_base`, this is also the URL Anthropic fetches the OIDC discovery document and signing keys from, so changing it repoints the JWKS source. Changing the issuer URL to a well-known shared platform is rejected while any live rule under this issuer would not constrain tenant identity.

  minLength: 1

- `jwks: optional JWKSDiscovery or JWKSExplicitURL or JWKSInline or null`

  Replaces the entire JWKS configuration.

  - `JWKSDiscovery object`

    JWKS via the issuer's OIDC discovery document.

    - `type: "discovery"`

    - `ca_cert_pem: optional string or null`

      Optional custom CA (PEM) for TLS verification of the JWKS fetch.

      maxLength: 8192

    - `discovery_base: optional string or null`

      Set when the discovery URL differs from `issuer_url`.

  - `JWKSExplicitURL object`

    JWKS fetched from a fixed endpoint.

    - `type: "explicit_url"`

    - `url: string`

      JWKS endpoint.

      minLength: 1

    - `ca_cert_pem: optional string or null`

      Optional custom CA (PEM) for TLS verification of the JWKS fetch.

      maxLength: 8192

  - `JWKSInline object`

    JWKS supplied directly; no network fetch.

    - `type: "inline"`

    - `keys: array of map[unknown]`

      Inline JWK objects.

      minItems: 1

- `jwks_polling_disabled: optional boolean or null`

  Only `false` is accepted, to re-enable polling after the system pauses it. Polling is paused automatically; sending `true` is rejected.

- `max_jwt_lifetime_seconds: optional number or null`

  Maximum allowed iat→exp spread for assertions from this issuer (1-176400 seconds, i.e. up to 49h). Assertions must carry both `iat` and `exp`; a missing `iat` is rejected.

  minimum: 1, maximum: 176400

- `name: optional string or null`

  Replaces the slug identifier (lowercase, digits, hyphens). Unique within the organization; a duplicate name returns 409.

  minLength: 1, maxLength: 255

### Returns

- `FederationIssuer object`

  Registered external OIDC identity provider.

  Records an external IdP the organization trusts for the RFC 7523
  jwt-bearer grant. The `issuer_url` must match the JWT `iss` claim exactly.

  - `type: "federation_issuer"`

    default: federation_issuer

  - `id: string`

    Tagged ID of the federation issuer.

  - `archived_at: string or null`

    If set, all rules referencing this issuer reject token exchange.

    format: date-time

  - `archived_by_actor_id: string or null`

    Tagged ID (`user_`/`svac_`) of the actor that archived this issuer.

  - `check_jti: boolean`

    Whether the jwt-bearer exchange enforces JTI single-use (replay protection) for tokens from this issuer. Applies only to assertions carrying a `jti` claim; tokens without one are accepted without single-use enforcement.

  - `created_at: string`

    When this issuer was created.

    format: date-time

  - `created_by_actor_id: string or null`

    Tagged ID (`user_`/`svac_`) of the actor that created this issuer.

  - `issuer_url: string`

    The `iss` claim value. Incoming JWTs must match exactly.

  - `jwks: JWKSDiscovery or JWKSExplicitURL or JWKSInline`

    How signing keys are obtained for signature verification.

    - `JWKSDiscovery object`

      JWKS via the issuer's OIDC discovery document.

      - `type: "discovery"`

      - `ca_cert_pem: optional string or null`

        Optional custom CA (PEM) for TLS verification of the JWKS fetch.

        maxLength: 8192

      - `discovery_base: optional string or null`

        Set when the discovery URL differs from `issuer_url`.

    - `JWKSExplicitURL object`

      JWKS fetched from a fixed endpoint.

      - `type: "explicit_url"`

      - `url: string`

        JWKS endpoint.

        minLength: 1

      - `ca_cert_pem: optional string or null`

        Optional custom CA (PEM) for TLS verification of the JWKS fetch.

        maxLength: 8192

    - `JWKSInline object`

      JWKS supplied directly; no network fetch.

      - `type: "inline"`

      - `keys: array of map[unknown]`

        Inline JWK objects.

        minItems: 1

  - `jwks_polling_disabled_at: string or null`

    If set, Anthropic's JWKS poller has paused polling for this issuer after repeated fetch failures. Re-enable by sending `jwks_polling_disabled: false` via the issuer update endpoint (POST) once the upstream JWKS endpoint is fixed. You may need a Console session for this if the issuer backs a rule with any scope other than `workspace:developer` or `workspace:inference`. See [Permissions and constraints](https://platform.claude.com/docs/en/manage-claude/wif-admin-api?sdk=http#permissions-and-constraints).

    format: date-time

  - `max_jwt_lifetime_seconds: number`

    Maximum allowed iat→exp spread for assertions from this issuer (1-176400 seconds, i.e. up to 49h). Assertions must carry both `iat` and `exp`; a missing `iat` is rejected.

  - `name: string`

    Admin-chosen slug identifier.

  - `poll_status: FederationIssuerPollStatus or null`

    Live state of Anthropic's JWKS polling for this issuer. Populated on both single-issuer retrieval and list responses, including archived issuers. Typically null for inline-key issuers (no polling), or when poll status is temporarily unavailable or polling has not started yet.

    - `consecutive_failures: number`

      Consecutive fetch failures since the last success.

    - `last_fetched_at: string or null`

      When the last successful fetch completed.

      format: date-time

    - `next_poll_at: string or null`

      When the next fetch is scheduled. Null if paused.

      format: date-time

  - `updated_at: string`

    When this issuer was last updated.

    format: date-time

  - `updated_by_actor_id: string or null`

    Tagged ID (`user_`/`svac_`) of the actor that last updated this issuer.

### Errors

Any method can also return the general [HTTP errors](https://platform.claude.com/docs/en/api/errors?sdk=http).

Each code below is the value of `error.details.error_code` in the response body.

- `sandbox_egress_restricted` (HTTP status 403)

  The request came from a Claude sandbox with restricted network access, which is not allowed to make this request. Send it from outside the sandbox, or from a sandbox with unrestricted network access.

### Example

```bash
curl https://api.anthropic.com/v1/organizations/federation_issuers/$FEDERATION_ISSUER_ID \
    -H 'Content-Type: application/json' \
    -H 'anthropic-version: 2026-10-21' \
    -H "Authorization: Bearer $ANTHROPIC_API_KEY" \
    -d '{}'
```

#### Response (200)

```json
{
  "id": "fdis_01SDCCSbTxrXDpWc1phhtcfK",
  "archived_at": "2019-12-27T18:11:19.117Z",
  "archived_by_actor_id": "archived_by_actor_id",
  "check_jti": true,
  "created_at": "2024-10-30T23:58:27.427722Z",
  "created_by_actor_id": "created_by_actor_id",
  "issuer_url": "https://token.actions.githubusercontent.com",
  "jwks": {
    "type": "discovery",
    "ca_cert_pem": "ca_cert_pem",
    "discovery_base": "discovery_base"
  },
  "jwks_polling_disabled_at": "2019-12-27T18:11:19.117Z",
  "max_jwt_lifetime_seconds": 0,
  "name": "github-actions",
  "poll_status": {
    "consecutive_failures": 0,
    "last_fetched_at": "2019-12-27T18:11:19.117Z",
    "next_poll_at": "2019-12-27T18:11:19.117Z"
  },
  "type": "federation_issuer",
  "updated_at": "2024-10-30T23:58:27.427722Z",
  "updated_by_actor_id": "updated_by_actor_id"
}
```

## Archive Federation Issuer

**POST** `/v1/organizations/federation_issuers/{federation_issuer_id}/archive`

**Requires an OAuth access token with the `org:admin` scope**, from `ant auth login --scope org:admin` or a workload identity federation rule; Admin API keys are not accepted. See [Manage WIF with the Admin API](https://platform.claude.com/docs/en/manage-claude/wif-admin-api?sdk=http).

Archive a federation issuer.

Idempotent; re-archiving returns the issuer with its original
`archived_at`. Rejected with 400 if any live (non-archived) federation
rule still references the issuer; archive those rules first (a rule's
issuer cannot be changed), or recreate them against another issuer.

### Path parameters

- `federation_issuer_id: string`

  ID of the federation issuer to archive.

### Headers

- `"anthropic-version": optional string`

  The version of the Claude API you want to use.

  Read more about versioning and our version history [here](https://platform.claude.com/docs/en/api/versioning?sdk=http).

### Returns

- `FederationIssuer object`

  Registered external OIDC identity provider.

  Records an external IdP the organization trusts for the RFC 7523
  jwt-bearer grant. The `issuer_url` must match the JWT `iss` claim exactly.

  - `type: "federation_issuer"`

    default: federation_issuer

  - `id: string`

    Tagged ID of the federation issuer.

  - `archived_at: string or null`

    If set, all rules referencing this issuer reject token exchange.

    format: date-time

  - `archived_by_actor_id: string or null`

    Tagged ID (`user_`/`svac_`) of the actor that archived this issuer.

  - `check_jti: boolean`

    Whether the jwt-bearer exchange enforces JTI single-use (replay protection) for tokens from this issuer. Applies only to assertions carrying a `jti` claim; tokens without one are accepted without single-use enforcement.

  - `created_at: string`

    When this issuer was created.

    format: date-time

  - `created_by_actor_id: string or null`

    Tagged ID (`user_`/`svac_`) of the actor that created this issuer.

  - `issuer_url: string`

    The `iss` claim value. Incoming JWTs must match exactly.

  - `jwks: JWKSDiscovery or JWKSExplicitURL or JWKSInline`

    How signing keys are obtained for signature verification.

    - `JWKSDiscovery object`

      JWKS via the issuer's OIDC discovery document.

      - `type: "discovery"`

      - `ca_cert_pem: optional string or null`

        Optional custom CA (PEM) for TLS verification of the JWKS fetch.

        maxLength: 8192

      - `discovery_base: optional string or null`

        Set when the discovery URL differs from `issuer_url`.

    - `JWKSExplicitURL object`

      JWKS fetched from a fixed endpoint.

      - `type: "explicit_url"`

      - `url: string`

        JWKS endpoint.

        minLength: 1

      - `ca_cert_pem: optional string or null`

        Optional custom CA (PEM) for TLS verification of the JWKS fetch.

        maxLength: 8192

    - `JWKSInline object`

      JWKS supplied directly; no network fetch.

      - `type: "inline"`

      - `keys: array of map[unknown]`

        Inline JWK objects.

        minItems: 1

  - `jwks_polling_disabled_at: string or null`

    If set, Anthropic's JWKS poller has paused polling for this issuer after repeated fetch failures. Re-enable by sending `jwks_polling_disabled: false` via the issuer update endpoint (POST) once the upstream JWKS endpoint is fixed. You may need a Console session for this if the issuer backs a rule with any scope other than `workspace:developer` or `workspace:inference`. See [Permissions and constraints](https://platform.claude.com/docs/en/manage-claude/wif-admin-api?sdk=http#permissions-and-constraints).

    format: date-time

  - `max_jwt_lifetime_seconds: number`

    Maximum allowed iat→exp spread for assertions from this issuer (1-176400 seconds, i.e. up to 49h). Assertions must carry both `iat` and `exp`; a missing `iat` is rejected.

  - `name: string`

    Admin-chosen slug identifier.

  - `poll_status: FederationIssuerPollStatus or null`

    Live state of Anthropic's JWKS polling for this issuer. Populated on both single-issuer retrieval and list responses, including archived issuers. Typically null for inline-key issuers (no polling), or when poll status is temporarily unavailable or polling has not started yet.

    - `consecutive_failures: number`

      Consecutive fetch failures since the last success.

    - `last_fetched_at: string or null`

      When the last successful fetch completed.

      format: date-time

    - `next_poll_at: string or null`

      When the next fetch is scheduled. Null if paused.

      format: date-time

  - `updated_at: string`

    When this issuer was last updated.

    format: date-time

  - `updated_by_actor_id: string or null`

    Tagged ID (`user_`/`svac_`) of the actor that last updated this issuer.

### Errors

Any method can also return the general [HTTP errors](https://platform.claude.com/docs/en/api/errors?sdk=http).

Each code below is the value of `error.details.error_code` in the response body.

- `sandbox_egress_restricted` (HTTP status 403)

  The request came from a Claude sandbox with restricted network access, which is not allowed to make this request. Send it from outside the sandbox, or from a sandbox with unrestricted network access.

### Example

```bash
curl https://api.anthropic.com/v1/organizations/federation_issuers/$FEDERATION_ISSUER_ID/archive \
    -X POST \
    -H 'Content-Length: 0' \
    -H 'anthropic-version: 2026-10-21' \
    -H "Authorization: Bearer $ANTHROPIC_API_KEY"
```

#### Response (200)

```json
{
  "id": "fdis_01SDCCSbTxrXDpWc1phhtcfK",
  "archived_at": "2019-12-27T18:11:19.117Z",
  "archived_by_actor_id": "archived_by_actor_id",
  "check_jti": true,
  "created_at": "2024-10-30T23:58:27.427722Z",
  "created_by_actor_id": "created_by_actor_id",
  "issuer_url": "https://token.actions.githubusercontent.com",
  "jwks": {
    "type": "discovery",
    "ca_cert_pem": "ca_cert_pem",
    "discovery_base": "discovery_base"
  },
  "jwks_polling_disabled_at": "2019-12-27T18:11:19.117Z",
  "max_jwt_lifetime_seconds": 0,
  "name": "github-actions",
  "poll_status": {
    "consecutive_failures": 0,
    "last_fetched_at": "2019-12-27T18:11:19.117Z",
    "next_poll_at": "2019-12-27T18:11:19.117Z"
  },
  "type": "federation_issuer",
  "updated_at": "2024-10-30T23:58:27.427722Z",
  "updated_by_actor_id": "updated_by_actor_id"
}
```

## Domain types

### Federation Issuer

- `FederationIssuer object`

  Registered external OIDC identity provider.

  Records an external IdP the organization trusts for the RFC 7523
  jwt-bearer grant. The `issuer_url` must match the JWT `iss` claim exactly.

  - `type: "federation_issuer"`

    default: federation_issuer

  - `id: string`

    Tagged ID of the federation issuer.

  - `archived_at: string or null`

    If set, all rules referencing this issuer reject token exchange.

    format: date-time

  - `archived_by_actor_id: string or null`

    Tagged ID (`user_`/`svac_`) of the actor that archived this issuer.

  - `check_jti: boolean`

    Whether the jwt-bearer exchange enforces JTI single-use (replay protection) for tokens from this issuer. Applies only to assertions carrying a `jti` claim; tokens without one are accepted without single-use enforcement.

  - `created_at: string`

    When this issuer was created.

    format: date-time

  - `created_by_actor_id: string or null`

    Tagged ID (`user_`/`svac_`) of the actor that created this issuer.

  - `issuer_url: string`

    The `iss` claim value. Incoming JWTs must match exactly.

  - `jwks: JWKSDiscovery or JWKSExplicitURL or JWKSInline`

    How signing keys are obtained for signature verification.

    - `JWKSDiscovery object`

      JWKS via the issuer's OIDC discovery document.

      - `type: "discovery"`

      - `ca_cert_pem: optional string or null`

        Optional custom CA (PEM) for TLS verification of the JWKS fetch.

        maxLength: 8192

      - `discovery_base: optional string or null`

        Set when the discovery URL differs from `issuer_url`.

    - `JWKSExplicitURL object`

      JWKS fetched from a fixed endpoint.

      - `type: "explicit_url"`

      - `url: string`

        JWKS endpoint.

        minLength: 1

      - `ca_cert_pem: optional string or null`

        Optional custom CA (PEM) for TLS verification of the JWKS fetch.

        maxLength: 8192

    - `JWKSInline object`

      JWKS supplied directly; no network fetch.

      - `type: "inline"`

      - `keys: array of map[unknown]`

        Inline JWK objects.

        minItems: 1

  - `jwks_polling_disabled_at: string or null`

    If set, Anthropic's JWKS poller has paused polling for this issuer after repeated fetch failures. Re-enable by sending `jwks_polling_disabled: false` via the issuer update endpoint (POST) once the upstream JWKS endpoint is fixed. You may need a Console session for this if the issuer backs a rule with any scope other than `workspace:developer` or `workspace:inference`. See [Permissions and constraints](https://platform.claude.com/docs/en/manage-claude/wif-admin-api?sdk=http#permissions-and-constraints).

    format: date-time

  - `max_jwt_lifetime_seconds: number`

    Maximum allowed iat→exp spread for assertions from this issuer (1-176400 seconds, i.e. up to 49h). Assertions must carry both `iat` and `exp`; a missing `iat` is rejected.

  - `name: string`

    Admin-chosen slug identifier.

  - `poll_status: FederationIssuerPollStatus or null`

    Live state of Anthropic's JWKS polling for this issuer. Populated on both single-issuer retrieval and list responses, including archived issuers. Typically null for inline-key issuers (no polling), or when poll status is temporarily unavailable or polling has not started yet.

    - `consecutive_failures: number`

      Consecutive fetch failures since the last success.

    - `last_fetched_at: string or null`

      When the last successful fetch completed.

      format: date-time

    - `next_poll_at: string or null`

      When the next fetch is scheduled. Null if paused.

      format: date-time

  - `updated_at: string`

    When this issuer was last updated.

    format: date-time

  - `updated_by_actor_id: string or null`

    Tagged ID (`user_`/`svac_`) of the actor that last updated this issuer.

### Federation Issuer Poll Status

- `FederationIssuerPollStatus object`

  Status of automatic JWKS polling for a federation issuer.

  Anthropic periodically fetches the issuer's signing keys in the
  background. These fields summarize the most recent fetches so the
  health of the JWKS endpoint can be monitored.

  - `consecutive_failures: number`

    Consecutive fetch failures since the last success.

  - `last_fetched_at: string or null`

    When the last successful fetch completed.

    format: date-time

  - `next_poll_at: string or null`

    When the next fetch is scheduled. Null if paused.

    format: date-time

### JWKS Discovery

- `JWKSDiscovery object`

  JWKS via the issuer's OIDC discovery document.

  - `type: "discovery"`

  - `ca_cert_pem: optional string or null`

    Optional custom CA (PEM) for TLS verification of the JWKS fetch.

    maxLength: 8192

  - `discovery_base: optional string or null`

    Set when the discovery URL differs from `issuer_url`.

### JWKS Explicit URL

- `JWKSExplicitURL object`

  JWKS fetched from a fixed endpoint.

  - `type: "explicit_url"`

  - `url: string`

    JWKS endpoint.

    minLength: 1

  - `ca_cert_pem: optional string or null`

    Optional custom CA (PEM) for TLS verification of the JWKS fetch.

    maxLength: 8192

### JWKS Inline

- `JWKSInline object`

  JWKS supplied directly; no network fetch.

  - `type: "inline"`

  - `keys: array of map[unknown]`

    Inline JWK objects.

    minItems: 1