---
title: List Academy Enrollments
url: https://platform.claude.com/docs/en/api/organization/academy/enrollments/list
---

# List Academy Enrollments

**GET** `/v1/organizations/academy/enrollments`

List the Academy Enrollments of the organization's members. Each one shows a member's progress in one Claude Academy course.

The list includes only current members' enrollments that count toward the organization. An enrollment usually counts toward the organization that the member was signed in to when they enrolled. An enrollment can leave the list without notice, such as when a member leaves the organization or deletes their Claude Academy data.

**Accepted credentials:** an Admin API key with the `read:academy` scope.

This endpoint is available to Claude Enterprise organizations only. It is not available to Claude Platform (Claude Console) organizations, or to organizations with HIPAA readiness enabled.

## Query parameters

- `limit: optional number`

  Number of items to return per page.

  Defaults to `20`. Ranges from `1` to `1000`.

  default: 20, minimum: 1, maximum: 1000

- `order: optional "asc" or "desc"`

  Sort direction. Defaults to `desc`, newest first.

  default: desc

  - `"asc"`

  - `"desc"`

- `order_by: optional "created_at" or "updated_at"`

  Timestamp field to sort by. Defaults to `created_at`. Enrollments with the same timestamp are sorted by `id`.

  default: created_at

  - `"created_at"`

  - `"updated_at"`

- `page: optional string`

  Optionally set to the `next_page` token from the previous response.

  minLength: 1, maxLength: 1024

- `"updated_at[gt]": optional string`

  Filter by `updated_at`, as an RFC 3339 timestamp. Set `order_by=updated_at` too. You can combine [gte], [gt], [lte] and [lt]. [gte] and [gt] also return enrollments updated slightly before the timestamp.

  format: date-time

- `"updated_at[gte]": optional string`

  Filter by `updated_at`, as an RFC 3339 timestamp. Set `order_by=updated_at` too. You can combine [gte], [gt], [lte] and [lt]. [gte] and [gt] also return enrollments updated slightly before the timestamp.

  format: date-time

- `"updated_at[lt]": optional string`

  Filter by `updated_at`, as an RFC 3339 timestamp. Set `order_by=updated_at` too. You can combine [gte], [gt], [lte] and [lt]. [gte] and [gt] also return enrollments updated slightly before the timestamp.

  format: date-time

- `"updated_at[lte]": optional string`

  Filter by `updated_at`, as an RFC 3339 timestamp. Set `order_by=updated_at` too. You can combine [gte], [gt], [lte] and [lt]. [gte] and [gt] also return enrollments updated slightly before the timestamp.

  format: date-time

## Headers

- `"anthropic-version": optional string`

  The version of the Claude API you want to use.

  Read more about versioning and our version history [here](https://platform.claude.com/docs/en/api/versioning?sdk=http).

## Returns

- `data: array of AcademyEnrollment`

  - `type: "academy_enrollment"`

    default: academy_enrollment

  - `id: string`

    Tagged ID of the enrollment (`acen_` prefix).

  - `actor: AcademyEnrollmentActor`

    The member whose enrollment this is. Check `type` before reading the other fields, because other types can be added.

    - `AcademyEnrollmentUserActor object`

      The member whose enrollment this is.

      - `type: "user_actor"`

        default: user_actor

      - `email_address: string or null`

        The member's email address; null if they have no verified one.

      - `user_id: string`

        Tagged ID of the user (`user_` prefix).

  - `badge_issued_at: string or null`

    RFC 3339 timestamp of when the member's badge for the course was issued; null while the member has no badge.

    format: date-time

  - `course_id: string`

    ID of the course (`acco_` prefix).

  - `course_title: string or null`

    The course's current title, in English; null when the course is no longer offered to the organization.

  - `created_at: string`

    RFC 3339 timestamp of when the member first enrolled.

    format: date-time

  - `status: AcademyEnrollmentStatus`

    How far the member got. Treat a `type` that you do not recognize as not completed.

    - `AcademyEnrollmentEnrolledStatus object`

      The member has enrolled.

      - `type: "enrolled"`

        default: enrolled

    - `AcademyEnrollmentInProgressStatus object`

      The member has started a lesson.

      - `type: "in_progress"`

        default: in_progress

    - `AcademyEnrollmentCompletedStatus object`

      The member has completed the course.

      - `type: "completed"`

        default: completed

      - `completed_at: string or null`

        RFC 3339 timestamp of when the member completed the course; null when the date is not known.

        format: date-time

    - `AcademyEnrollmentWithdrawnStatus object`

      The member has withdrawn from the course.

      - `type: "withdrawn"`

        default: withdrawn

  - `updated_at: string`

    RFC 3339 timestamp of the latest of: when Claude Academy recorded the enrollment, the last change to `status` or `badge_issued_at`, and when the member moved the enrollment to this organization.

    format: date-time

- `next_page: string or null`

  Token to provide in as `page` in the subsequent request to retrieve the next page of data.

## Example

```bash
curl https://api.anthropic.com/v1/organizations/academy/enrollments \
    -H 'anthropic-version: 2026-10-21' \
    -H "Authorization: Bearer $ANTHROPIC_API_KEY"
```

### Response (200)

```json
{
  "data": [
    {
      "id": "acen_01HXYZABCDEFGH",
      "actor": {
        "email_address": "user@example.com",
        "type": "user_actor",
        "user_id": "user_01WxYzAbCdEfGhJkMnPqRsTu"
      },
      "badge_issued_at": "2026-12-08T18:04:10Z",
      "course_id": "acco_tk9do23ky8ac",
      "course_title": "Claude Code 101",
      "created_at": "2026-12-03T16:20:00Z",
      "status": {
        "type": "enrolled"
      },
      "type": "academy_enrollment",
      "updated_at": "2026-12-08T18:04:10Z"
    }
  ],
  "next_page": "next_page"
}
```