---
title: List API Keys
url: https://platform.claude.com/docs/en/api/organization/api_keys/list
---

# List API Keys

**GET** `/v1/organizations/api_keys`

List API Keys

## Query parameters

- `after_id: optional string`

  ID of the object to use as a cursor for pagination. When provided, returns the page of results immediately after this object.

- `before_id: optional string`

  ID of the object to use as a cursor for pagination. When provided, returns the page of results immediately before this object.

- `created_by_user_id: optional string`

  Filter by the ID of the User who created the object.

- `"key_types[]": optional array of APIKeyType`

  Filter by type of API key. Admin API keys are listed only if you ask for them.

  - `"legacy_admin"`

  - `"legacy_workspace"`

  - `"service_account"`

  - `"user"`

- `limit: optional number`

  Number of items to return per page.

  Defaults to `20`. Ranges from `1` to `1000`.

  default: 20, minimum: 1, maximum: 1000

- `"principal_ids[]": optional array of string`

  Filter by the ID of the user or service account that the API key acts as.
  An empty value matches the API keys that act as neither.

- `status: optional "active" or "archived" or "expired" or "inactive"`

  Filter by API key status.

  - `"active"`

  - `"archived"`

  - `"expired"`

  - `"inactive"`

- `workspace_id: optional string`

  Filter by Workspace ID.

## Headers

- `"anthropic-version": optional string`

  The version of the Claude API you want to use.

  Read more about versioning and our version history [here](https://platform.claude.com/docs/en/api/versioning?sdk=http).

## Returns

- `data: array of APIKey`

  - `type: "api_key"`

    Object type.

    For API Keys, this is always `"api_key"`.

    default: api_key

  - `id: string`

    ID of the API key.

  - `created_at: string`

    RFC 3339 datetime string indicating when the API Key was created.

    format: date-time

  - `created_by: APIKeyCreatedBy or null`

    The ID and type of the actor that created the API key, or `null` when the
    creator is not recorded (legacy, workload-identity-federated, or
    system-created keys).

    - `type: "service_account" or "user"`

      Type of the actor that created the object.

      - `"service_account"`

      - `"user"`

    - `id: string`

      ID of the actor that created the object.

  - `expires_at: string or null`

    RFC 3339 datetime string indicating when the API Key expires, or `null` if it never expires.

    format: date-time

  - `key_type: APIKeyType`

    Type of the API key.

    - `"user"` or `"service_account"`: acts as the user or service account in `principal`.
    - `"legacy_workspace"`: has a Workspace and no `principal`.
    - `"legacy_admin"`: an Admin API key, which has no Workspace and no `principal`.

    No type will ever need more data, because `principal` and `scope` hold it.

    - `"legacy_admin"`

    - `"legacy_workspace"`

    - `"service_account"`

    - `"user"`

  - `name: string`

    Name of the API key.

  - `partial_key_hint: string or null`

    Partially redacted hint for the API key.

  - `principal: APIKeyUserActor or APIKeyServiceAccountActor or null`

    The principal the API key acts as (a User or a Service Account), or `null` if the API key is not bound to a principal.

    - `APIKeyUserActor object`

      - `type: "user_actor"`

        Principal type. Always `"user_actor"` for a User.

        default: user_actor

      - `user_id: string`

        ID of the User the API key acts as.

    - `APIKeyServiceAccountActor object`

      - `type: "service_account_actor"`

        Principal type. Always `"service_account_actor"` for a Service Account.

        default: service_account_actor

      - `service_account_id: string`

        ID of the Service Account the API key acts as.

  - `scope: APIKeyOrganizationScope or APIKeyWorkspaceScope`

    Where the API key belongs: its Workspace (`{"type": "workspace", "workspace_id": "wrkspc_..."}`, with the Workspace's real ID even when it is the organization's default Workspace), or the organization (`{"type": "organization"}`) for an Admin API key or a principal-bound API key that has no Workspace.

    - `APIKeyOrganizationScope object`

      - `type: "organization"`

        Scope type. Always `"organization"`: the API key has no Workspace. Only a principal-bound API key or an Admin API key can have this scope.

        default: organization

    - `APIKeyWorkspaceScope object`

      - `type: "workspace"`

        Scope type. Always `"workspace"`: the API key belongs to one Workspace.

        default: workspace

      - `workspace_id: string`

        ID of the Workspace the API key belongs to, including when it is the organization's default Workspace.

  - `status: "active" or "archived" or "expired" or "inactive"`

    Status of the API key.

    - `"active"`

    - `"archived"`

    - `"expired"`

    - `"inactive"`

- `first_id: string or null`

  First ID in the `data` list. Can be used as the `before_id` for the previous page.

- `has_more: boolean`

  Indicates if there are more results in the requested page direction.

- `last_id: string or null`

  Last ID in the `data` list. Can be used as the `after_id` for the next page.

## Example

```bash
curl https://api.anthropic.com/v1/organizations/api_keys \
    -H 'anthropic-version: 2026-10-21' \
    -H "Authorization: Bearer $ANTHROPIC_API_KEY"
```

### Response (200)

```json
{
  "data": [
    {
      "id": "apikey_01BcDeFgHjKmNpQrStUvWxYz",
      "created_at": "2024-10-30T23:58:27.427722Z",
      "created_by": {
        "id": "user_01WxYzAbCdEfGhJkMnPqRsTu",
        "type": "user"
      },
      "expires_at": "2024-10-30T23:58:27.427722Z",
      "key_type": "user",
      "name": "Developer Key",
      "partial_key_hint": "sk-ant-api03-R2D...igAA",
      "principal": {
        "type": "user_actor",
        "user_id": "user_01WxYzAbCdEfGhJkMnPqRsTu"
      },
      "scope": {
        "type": "workspace",
        "workspace_id": "wrkspc_01AbCdEfGhJkLmNpQrStUvWx"
      },
      "status": "active",
      "type": "api_key"
    }
  ],
  "first_id": "first_id",
  "has_more": true,
  "last_id": "last_id"
}
```