---
title: List Effective Spend Limits
url: https://platform.claude.com/docs/en/api/organization/spend_limits/effective/list
---

# List Effective Spend Limits

**GET** `/v1/organizations/spend_limits/effective`

List each member's effective spend limit and period-to-date spend.

Returns one row per (member, period) the member resolves a spend limit
for, with the `source` scope the spend limit was inherited from.
Paginates by member, so a member's periods never split across pages.
Supported for Claude Enterprise organizations only, not for Claude Console
organizations.

## Query parameters

- `limit: optional number`

  Maximum number of members per page. A member's period rows never split across pages, so a page may carry more rows than this. Defaults to `20`.

  default: 20, minimum: 1, maximum: 1000

- `page: optional string`

  Opaque cursor from a previous response's `next_page` field.

- `"period[]": optional array of SpendLimitPeriod`

  Restrict the report to these limit periods. Omit to return one row per period each member resolves a spend limit for.

  maxItems: 3

  - `"daily"`

  - `"monthly"`

  - `"weekly"`

- `"user_ids[]": optional array of string`

  Restrict the report to these members, by tagged user ID (`user_...`). At most 100 entries.

  maxItems: 100

## Headers

- `"anthropic-version": optional string`

  The version of the Claude API you want to use.

  Read more about versioning and our version history [here](https://platform.claude.com/docs/en/api/versioning?sdk=http).

## Returns

- `data: array of SpendSummary`

  - `actor: SpendLimitUserActor or SpendLimitScopedAPIKeyActor`

    - `SpendLimitUserActor object`

      A user within the organization. `name` and `email_address` are
      null when the underlying account is unavailable or has been deleted;
      `deleted` is true only for deleted accounts.

      - `type: "user_actor"`

        Actor type. Always `user_actor`.

        default: user_actor

      - `deleted: boolean`

        True only when the underlying account has been deleted.

        default: false

      - `email_address: string or null`

        The user's email address. Null when the account is unavailable or has been deleted.

      - `name: string or null`

        The user's current display name. Null when the account is unavailable, has been deleted, or has no name set.

      - `user_id: string`

        Tagged ID of the user.

    - `SpendLimitScopedAPIKeyActor object`

      A scoped Admin API key acting on behalf of the organization.

      - `type: "scoped_api_key_actor"`

        default: scoped_api_key_actor

      - `scoped_api_key_id: string`

  - `amount: string or null`

    Effective limit amount as a non-negative integer decimal string in the minor unit of `currency` (cents for USD). `null` means no limit applies for this row's `period` — each period resolves independently, so another period may still cap this member.

  - `auto_raise: SpendLimitAutoRaise or null`

    The `auto_raise` of the limit that `spend_limit_id` identifies: `null` unless `source` is the member's own per-user limit (type `user`) and that limit has an automatic raise.

    - `expires_at: string`

      RFC 3339 datetime at which the raise expires: the start of the limit's next period. The limit keeps the raised amount until Anthropic reverts it some time later, so this can be in the past.

      format: date-time

    - `reverts_to: SpendLimitAutoRaiseRevertsTo`

      What the revert does: restore the member's earlier per-user amount, or remove this limit so an inherited one applies again.

      - `SpendLimitAutoRaiseRevertsToAmount object`

        The member had a per-user limit before the raise. The revert restores
        this amount.

        - `type: "amount"`

          Always `amount` for this variant.

          default: amount

        - `amount: string`

          The per-user limit the member had before the raise, as a non-negative integer decimal string in the minor unit of the limit's `currency`.

      - `SpendLimitAutoRaiseRevertsToInherited object`

        The member had no per-user limit for this period before the raise. The
        revert removes this limit, and any inherited limit applies again.

        - `type: "inherited"`

          Always `inherited` for this variant.

          default: inherited

    - `spend_limit_increase_request_id: string`

      Tagged ID (`slir_...`) of the spend-limit increase request whose automatic approval set this limit.

  - `currency: string`

    ISO 4217 code of the organization's billing currency; the unit for `amount` and `period_to_date_spend`.

  - `period: SpendLimitPeriod`

    Period this row's effective limit and spend are reported for.

    - `"daily"`

    - `"monthly"`

    - `"weekly"`

  - `period_to_date_spend: string`

    The member's spend so far in the current period, as a non-negative decimal string in the minor unit of `currency` (cents for USD). May carry fractional minor units up to three decimal places (e.g. `"12050.5"`) — metered usage is not rounded to whole cents. Reads as `"0"` when the spend reading is temporarily unavailable.

  - `scope: SpendLimitUserScope or SpendLimitSeatTierScope or SpendLimitRBACGroupScope or 4 more`

    - `SpendLimitUserScope object`

      Scope selecting a single member of the organization.

      - `type: "user"`

        Scope type. Always `user` for this scope.

        default: user

      - `user_id: string`

        Tagged ID of the member the spend limit applies to.

    - `SpendLimitSeatTierScope object`

      - `type: "seat_tier"`

        default: seat_tier

      - `seat_tier: string`

    - `SpendLimitRBACGroupScope object`

      - `type: "rbac_group"`

        default: rbac_group

      - `rbac_group_id: string`

    - `SpendLimitOrganizationServiceScope object`

      - `type: "organization_service"`

        default: organization_service

      - `service: string`

    - `SpendLimitOrganizationScope object`

      - `type: "organization"`

        default: organization

    - `SpendLimitWorkspaceScope object`

      Scope selecting one workspace of a Claude Console organization.

      - `type: "workspace"`

        Scope type. Always `workspace` for this scope.

        default: workspace

      - `workspace_id: string`

        Tagged ID of the workspace the spend limit applies to.

    - `SpendLimitUsageTierScope object`

      Scope of the monthly spend cap Anthropic sets for a Claude Console
      organization from its usage tier, or a higher cap Anthropic granted the
      organization. Read-only; its `created_at` and `updated_at` are the
      organization's creation time, so `amount` can change while `updated_at` stays
      the same.

      - `type: "usage_tier"`

        Scope type. Always `usage_tier` for this scope.

        default: usage_tier

  - `source: SpendLimitUserScope or SpendLimitSeatTierScope or SpendLimitRBACGroupScope or 4 more`

    - `SpendLimitUserScope object`

      Scope selecting a single member of the organization.

    - `SpendLimitSeatTierScope object`

    - `SpendLimitRBACGroupScope object`

    - `SpendLimitOrganizationServiceScope object`

    - `SpendLimitOrganizationScope object`

    - `SpendLimitWorkspaceScope object`

      Scope selecting one workspace of a Claude Console organization.

    - `SpendLimitUsageTierScope object`

      Scope of the monthly spend cap Anthropic sets for a Claude Console
      organization from its usage tier, or a higher cap Anthropic granted the
      organization. Read-only; its `created_at` and `updated_at` are the
      organization's creation time, so `amount` can change while `updated_at` stays
      the same.

  - `spend_limit_id: string`

- `next_page: string or null`

## Errors

Any method can also return the general [HTTP errors](https://platform.claude.com/docs/en/api/errors?sdk=http).

Each code below is the value of `error.details.error_code` in the response body.

- `organization_type_not_supported` (HTTP status 400)

  The endpoint does not support the organization's type. Each endpoint's description says which organization types it supports.

## Example

```bash
curl https://api.anthropic.com/v1/organizations/spend_limits/effective \
    -H 'anthropic-version: 2026-10-21' \
    -H "Authorization: Bearer $ANTHROPIC_API_KEY"
```

### Response (200)

```json
{
  "data": [
    {
      "actor": {
        "deleted": true,
        "email_address": "email_address",
        "name": "name",
        "type": "user_actor",
        "user_id": "user_01WxYzAbCdEfGhJkMnPqRsTu"
      },
      "amount": "50000",
      "auto_raise": {
        "expires_at": "2019-12-27T18:11:19.117Z",
        "reverts_to": {
          "amount": "50000",
          "type": "amount"
        },
        "spend_limit_increase_request_id": "spend_limit_increase_request_id"
      },
      "currency": "USD",
      "period": "daily",
      "period_to_date_spend": "12050.5",
      "scope": {
        "type": "user",
        "user_id": "user_01WxYzAbCdEfGhJkMnPqRsTu"
      },
      "source": {
        "type": "user",
        "user_id": "user_01WxYzAbCdEfGhJkMnPqRsTu"
      },
      "spend_limit_id": "spend_limit_id"
    }
  ],
  "next_page": "next_page"
}
```