---
title: List External Keys
url: https://platform.claude.com/docs/en/api/organization/external_keys/list
---

# List External Keys

**GET** `/v1/organizations/external_keys`

List external key configs in the caller's organization.

Results are ordered by creation time (newest first). Use the
`next_page` cursor from the response to fetch subsequent pages.

## Query parameters

- `limit: optional number`

  Number of results per page.

  default: 20, minimum: 1, maximum: 100

- `page: optional string`

  Opaque cursor from a previous response's `next_page`.

## Headers

- `"anthropic-version": optional string`

  The version of the Claude API you want to use.

  Read more about versioning and our version history [here](https://platform.claude.com/docs/en/api/versioning?sdk=http).

## Returns

- `data: array of ExternalKey`

  - `type: "external_key"`

    default: external_key

  - `id: string`

    Identifier of the external key config: a tagged ID prefixed `ekey_`, or, on Claude Platform on AWS, an AWS KMS key's ARN.

  - `attachment: ExternalKeyAttachedAttachment or ExternalKeyUnattachedAttachment`

    Whether any workspace uses this config to encrypt its data — counting live and archived workspaces (an archived workspace's data remains encrypted under the config), excluding deleted ones. Only an attached config is used by the encryption path; an `unattached` config is inert and can be deleted.

    - `ExternalKeyAttachedAttachment object`

      - `type: "attached"`

        default: attached

    - `ExternalKeyUnattachedAttachment object`

      - `type: "unattached"`

        default: unattached

  - `created_at: string`

    format: date-time

  - `display_name: string or null`

    Human-friendly display name. Null if none was set.

  - `geo: string`

    Data residency geo. Selects the region this key is used in.

  - `provider_config: AWSExternalKeyConfig or GCPExternalKeyConfig or AzureExternalKeyConfig`

    KMS provider identity and auth coordinates.

    - `AWSExternalKeyConfig object`

      - `type: "aws"`

      - `kms_arn: string`

        Full ARN of the AWS KMS key. On Claude Platform on AWS, alias ARNs are rejected, and your organization's own key must be a single-Region key.

        maxLength: 2048

      - `region: optional string or null`

        AWS region. Derived from `kms_arn` if omitted.

      - `role_arn: optional string or null`

        **Deprecated**: Leave this field out.

        IAM role ARN. This field is ignored.

    - `GCPExternalKeyConfig object`

      - `type: "gcp"`

      - `key_name: string`

        Full resource name of the Cloud KMS key.

    - `AzureExternalKeyConfig object`

      - `type: "azure"`

      - `key_name: string`

        Name of the key within the vault.

      - `tenant_id: string`

        Azure AD tenant ID.

      - `vault_uri: string`

        Key Vault data-plane URI — `https://{vault-name}.vault.azure.net` or `https://{hsm-name}.managedhsm.azure.net`.

      - `client_id: optional string or null`

        Azure AD application (client) ID. Omit to use Anthropic's multitenant app. Provide only if using a single-tenant app registration in the customer's directory.

  - `updated_at: string`

    format: date-time

  - `user_profile_id: string or null`

    ID of the user profile the key is bound to, or null if the key is not bound to one. A key bound to a user profile can only be attached to a Workspace that has the same user profile. A key that isn't bound can only be attached to a Workspace that has no user profile.

- `next_page: string or null`

  Opaque cursor for the next page, or null if no more results. Pass as `?page=` to fetch the next page.

## Example

```bash
curl https://api.anthropic.com/v1/organizations/external_keys \
    -H 'anthropic-version: 2026-10-21' \
    -H "Authorization: Bearer $ANTHROPIC_API_KEY"
```

### Response (200)

```json
{
  "data": [
    {
      "id": "ekey_01SDCCSbTxrXDpWc1phhtcfK",
      "attachment": {
        "type": "attached"
      },
      "created_at": "2024-10-30T23:58:27.427722Z",
      "display_name": "prod-us-key",
      "geo": "us",
      "provider_config": {
        "kms_arn": "arn:aws:kms:us-east-1:111122223333:key/abcd1234-5678-90ab-cdef-000011112222",
        "type": "aws",
        "region": "us-east-1",
        "role_arn": "arn:aws:iam::111122223333:role/anthropic-cmek"
      },
      "type": "external_key",
      "updated_at": "2024-10-30T23:58:27.427722Z",
      "user_profile_id": "uprof_01SDCCSbTxrXDpWc1phhtcfK"
    }
  ],
  "next_page": "next_page"
}
```

## Example (Claude Platform on AWS)

```bash
curl https://aws-external-anthropic.$AWS_REGION.api.aws/v1/organizations/external_keys \
    -H 'anthropic-version: 2026-10-21' \
    --aws-sigv4 "aws:amz:$AWS_REGION:aws-external-anthropic" \
    --user "$AWS_ACCESS_KEY_ID:$AWS_SECRET_ACCESS_KEY" \
    -H "x-amz-security-token: $AWS_SESSION_TOKEN" \
    -H "anthropic-workspace-id: $ANTHROPIC_AWS_WORKSPACE_ID"
```

## Example (Google Cloud, Anthropic managed)

```bash
curl https://claude.googleapis.com/v1/projects/$ANTHROPIC_GOOGLE_CLOUD_PROJECT/locations/global/claudeOrganization/invoke/v1/organizations/external_keys \
    -H 'anthropic-version: 2026-10-21' \
    -H "Authorization: Bearer $(gcloud auth application-default print-access-token)"
```