---
title: List Federation Issuers
url: https://platform.claude.com/docs/en/api/organization/federation/issuers/list
---

# List Federation Issuers

**GET** `/v1/organizations/federation_issuers`

**Requires an OAuth access token with the `org:admin` scope**, from `ant auth login --scope org:admin` or a workload identity federation rule; Admin API keys are not accepted. See [Manage WIF with the Admin API](https://platform.claude.com/docs/en/manage-claude/wif-admin-api?sdk=http).

List federation issuers in your organization.

Archived issuers are excluded unless `include_archived=true`.

## Query parameters

- `include_archived: optional boolean`

  Include archived resources. Defaults to false.

  default: false

- `limit: optional number`

  Number of results per page.

  default: 20, minimum: 1, maximum: 100

- `page: optional string`

  Opaque cursor from a previous response's `next_page`.

## Headers

- `"anthropic-version": optional string`

  The version of the Claude API you want to use.

  Read more about versioning and our version history [here](https://platform.claude.com/docs/en/api/versioning?sdk=http).

## Returns

- `data: array of FederationIssuer`

  - `type: "federation_issuer"`

    default: federation_issuer

  - `id: string`

    Tagged ID of the federation issuer.

  - `archived_at: string or null`

    If set, all rules referencing this issuer reject token exchange.

    format: date-time

  - `archived_by_actor_id: string or null`

    Tagged ID (`user_`/`svac_`) of the actor that archived this issuer.

  - `check_jti: boolean`

    Whether the jwt-bearer exchange enforces JTI single-use (replay protection) for tokens from this issuer. Applies only to assertions carrying a `jti` claim; tokens without one are accepted without single-use enforcement.

  - `created_at: string`

    When this issuer was created.

    format: date-time

  - `created_by_actor_id: string or null`

    Tagged ID (`user_`/`svac_`) of the actor that created this issuer.

  - `issuer_url: string`

    The `iss` claim value. Incoming JWTs must match exactly.

  - `jwks: JWKSDiscovery or JWKSExplicitURL or JWKSInline`

    How signing keys are obtained for signature verification.

    - `JWKSDiscovery object`

      JWKS via the issuer's OIDC discovery document.

      - `type: "discovery"`

      - `ca_cert_pem: optional string or null`

        Optional custom CA (PEM) for TLS verification of the JWKS fetch.

        maxLength: 8192

      - `discovery_base: optional string or null`

        Set when the discovery URL differs from `issuer_url`.

    - `JWKSExplicitURL object`

      JWKS fetched from a fixed endpoint.

      - `type: "explicit_url"`

      - `url: string`

        JWKS endpoint.

        minLength: 1

      - `ca_cert_pem: optional string or null`

        Optional custom CA (PEM) for TLS verification of the JWKS fetch.

        maxLength: 8192

    - `JWKSInline object`

      JWKS supplied directly; no network fetch.

      - `type: "inline"`

      - `keys: array of map[unknown]`

        Inline JWK objects.

        minItems: 1

  - `jwks_polling_disabled_at: string or null`

    If set, Anthropic's JWKS poller has paused polling for this issuer after repeated fetch failures. Re-enable by sending `jwks_polling_disabled: false` via the issuer update endpoint (POST) once the upstream JWKS endpoint is fixed. You may need a Console session for this if the issuer backs a rule with any scope other than `workspace:developer` or `workspace:inference`. See [Permissions and constraints](https://platform.claude.com/docs/en/manage-claude/wif-admin-api?sdk=http#permissions-and-constraints).

    format: date-time

  - `max_jwt_lifetime_seconds: number`

    Maximum allowed iat→exp spread for assertions from this issuer (1-176400 seconds, i.e. up to 49h). Assertions must carry both `iat` and `exp`; a missing `iat` is rejected.

  - `name: string`

    Admin-chosen slug identifier.

  - `poll_status: FederationIssuerPollStatus or null`

    Live state of Anthropic's JWKS polling for this issuer. Populated on both single-issuer retrieval and list responses, including archived issuers. Typically null for inline-key issuers (no polling), or when poll status is temporarily unavailable or polling has not started yet.

    - `consecutive_failures: number`

      Consecutive fetch failures since the last success.

    - `last_fetched_at: string or null`

      When the last successful fetch completed.

      format: date-time

    - `next_poll_at: string or null`

      When the next fetch is scheduled. Null if paused.

      format: date-time

  - `updated_at: string`

    When this issuer was last updated.

    format: date-time

  - `updated_by_actor_id: string or null`

    Tagged ID (`user_`/`svac_`) of the actor that last updated this issuer.

- `next_page: string or null`

  Opaque cursor for the next page, or null if no more results.

## Example

```bash
curl https://api.anthropic.com/v1/organizations/federation_issuers \
    -H 'anthropic-version: 2026-10-21' \
    -H "Authorization: Bearer $ANTHROPIC_API_KEY"
```

### Response (200)

```json
{
  "data": [
    {
      "id": "fdis_01SDCCSbTxrXDpWc1phhtcfK",
      "archived_at": "2019-12-27T18:11:19.117Z",
      "archived_by_actor_id": "archived_by_actor_id",
      "check_jti": true,
      "created_at": "2024-10-30T23:58:27.427722Z",
      "created_by_actor_id": "created_by_actor_id",
      "issuer_url": "https://token.actions.githubusercontent.com",
      "jwks": {
        "type": "discovery",
        "ca_cert_pem": "ca_cert_pem",
        "discovery_base": "discovery_base"
      },
      "jwks_polling_disabled_at": "2019-12-27T18:11:19.117Z",
      "max_jwt_lifetime_seconds": 0,
      "name": "github-actions",
      "poll_status": {
        "consecutive_failures": 0,
        "last_fetched_at": "2019-12-27T18:11:19.117Z",
        "next_poll_at": "2019-12-27T18:11:19.117Z"
      },
      "type": "federation_issuer",
      "updated_at": "2024-10-30T23:58:27.427722Z",
      "updated_by_actor_id": "updated_by_actor_id"
    }
  ],
  "next_page": "next_page"
}
```