---
title: List Federation Rule Workspaces
url: https://platform.claude.com/docs/en/api/organization/federation/rules/workspaces/list
---

# List Federation Rule Workspaces

**GET** `/v1/organizations/federation_rules/{federation_rule_id}/workspaces`

**Requires an OAuth access token with the `org:admin` scope**, from `ant auth login --scope org:admin` or a workload identity federation rule; Admin API keys are not accepted. See [Manage WIF with the Admin API](https://platform.claude.com/docs/en/manage-claude/wif-admin-api?sdk=http).

List workspaces where this federation rule is enabled.

Returns all workspace enablements in a single response; the `limit` and
`page` parameters are accepted but have no effect, and `next_page` is
always `null`. Returns explicit per-workspace enablements only; for
rules with `applies_to_all_workspaces` or a legacy single
`workspace_id`, check those fields on the rule itself.

## Path parameters

- `federation_rule_id: string`

  ID of the federation rule.

## Query parameters

- `limit: optional number`

  Number of results per page.

  default: 20, minimum: 1, maximum: 100

- `page: optional string`

  Opaque cursor from a previous response's `next_page`.

## Headers

- `"anthropic-version": optional string`

  The version of the Claude API you want to use.

  Read more about versioning and our version history [here](https://platform.claude.com/docs/en/api/versioning?sdk=http).

## Returns

- `data: array of FederationRuleWorkspace`

  - `type: "federation_rule_workspace"`

    default: federation_rule_workspace

  - `created_at: string`

    When this workspace was enabled for the rule.

    format: date-time

  - `created_by_actor_id: string or null`

    Tagged ID (`user_...` or `svac_...`) of the actor that enabled this workspace for the rule, if known.

  - `federation_rule_id: string`

    Tagged ID of the federation rule.

  - `workspace_id: string`

    Tagged ID of the workspace this rule is enabled for.

  - `workspace_name: string or null`

    Workspace display name. Populated when listing; null in the enable response.

- `next_page: string or null`

  Opaque cursor for the next page; null when there are no more results.

## Example

```bash
curl https://api.anthropic.com/v1/organizations/federation_rules/$FEDERATION_RULE_ID/workspaces \
    -H 'anthropic-version: 2026-10-21' \
    -H "Authorization: Bearer $ANTHROPIC_API_KEY"
```

### Response (200)

```json
{
  "data": [
    {
      "created_at": "2024-10-30T23:58:27.427722Z",
      "created_by_actor_id": "created_by_actor_id",
      "federation_rule_id": "federation_rule_id",
      "type": "federation_rule_workspace",
      "workspace_id": "workspace_id",
      "workspace_name": "workspace_name"
    }
  ],
  "next_page": "next_page"
}
```