---
title: List Federation Rules
url: https://platform.claude.com/docs/en/api/organization/federation/rules/list
---

# List Federation Rules

**GET** `/v1/organizations/federation_rules`

**Requires an OAuth access token with the `org:admin` scope**, from `ant auth login --scope org:admin` or a workload identity federation rule; Admin API keys are not accepted. See [Manage WIF with the Admin API](https://platform.claude.com/docs/en/manage-claude/wif-admin-api?sdk=http).

List federation rules in your organization.

Optionally filter by issuer with `issuer_id`. Archived rules are excluded
unless `include_archived=true`.

## Query parameters

- `include_archived: optional boolean`

  Include archived resources. Defaults to false.

  default: false

- `issuer_id: optional string`

  Filter to rules referencing this federation issuer.

- `limit: optional number`

  Number of results per page.

  default: 20, minimum: 1, maximum: 100

- `page: optional string`

  Opaque cursor from a previous response's `next_page`.

## Headers

- `"anthropic-version": optional string`

  The version of the Claude API you want to use.

  Read more about versioning and our version history [here](https://platform.claude.com/docs/en/api/versioning?sdk=http).

## Returns

- `data: array of FederationRule`

  - `type: "federation_rule"`

    default: federation_rule

  - `id: string`

    Tagged ID of the federation rule.

  - `applies_to_all_workspaces: boolean`

    When true, this rule is enabled for every workspace in the org (including ones created after the rule). `workspace_ids` is ignored at exchange time.

  - `archived_at: string or null`

    If set, this rule is archived and rejects token exchange.

    format: date-time

  - `archived_by_actor_id: string or null`

    Tagged ID (`user_`/`svac_`) of the actor that archived this rule.

  - `attributes: map[string] or null`

    CEL expressions extracting named values from claims. Not yet supported; always null.

  - `created_at: string`

    When this rule was created.

    format: date-time

  - `created_by_actor_id: string or null`

    Tagged ID (`user_`/`svac_`) of the actor that created this rule.

  - `description: string or null`

    Optional free-text description.

  - `issuer_id: string`

    Tagged ID of the issuer whose tokens this rule accepts.

  - `issuer_name: string or null`

    Issuer's display name at read time.

  - `match: FederationRuleMatch`

    Conditions the verified JWT must satisfy for this rule to apply. All populated matcher fields must pass.

    - `audience: optional string or null`

      Exact match against the `aud` claim (any element if array). When omitted, the JWT's `aud` must still equal Anthropic's expected audience for the issuer; setting this field overrides that default.

      maxLength: 1024

    - `claims: optional map[string] or null`

      Exact-match `{claim: value}` pairs against top-level claims. Only string-valued claims can be matched; use `condition` for non-string claims.

    - `condition: optional string or null`

      CEL expression over claims for logic the structural fields can't express. Must evaluate to a boolean and may reference only the `claims` variable; a constant-true expression (such as `true`) is rejected with 400.

      maxLength: 4096

    - `subject_prefix: optional string or null`

      Match the verified JWT `sub` claim. Exact match unless the value ends with `*`, in which case it is a prefix match. Example: `repo:my-org/my-repo:ref:refs/heads/main`.

      maxLength: 1024

  - `name: string`

    Admin-chosen slug identifier.

  - `oauth_scope: string`

    Space-separated OAuth scopes granted on the minted token.

  - `target: ServiceAccountTarget`

    What this rule targets. Check `type` before reading the other fields. Tokens minted via a rule whose target `type` is `service_account` act as that service account.

    - `type: "service_account"`

    - `service_account_id: string`

      Tagged ID of the service account to mint tokens for.

    - `service_account_name: optional string or null`

      Service account's display name at read time. Ignored on writes.

  - `token_lifetime_seconds: number`

    Lifetime in seconds of access tokens minted via this rule. Minted tokens are capped at `max(60, min(this value, 2 × remaining assertion validity))` seconds.

  - `updated_at: string`

    When this rule was last updated.

    format: date-time

  - `updated_by_actor_id: string or null`

    Tagged ID (`user_`/`svac_`) of the actor that last updated this rule.

  - `workspace_id: string or null`

    Legacy single-workspace binding. Prefer `workspace_ids` and the `/federation_rules/{federation_rule_id}/workspaces` sub-resource for managing workspace enablement.

  - `workspace_ids: array of string`

    Tagged IDs of the workspaces this rule is enabled for. May be empty for older rules that only carry the legacy `workspace_id` binding. Ignored at exchange time when `applies_to_all_workspaces` is true (the list may still be non-empty).

- `next_page: string or null`

  Opaque cursor for the next page, or null if no more results.

## Example

```bash
curl https://api.anthropic.com/v1/organizations/federation_rules \
    -H 'anthropic-version: 2026-10-21' \
    -H "Authorization: Bearer $ANTHROPIC_API_KEY"
```

### Response (200)

```json
{
  "data": [
    {
      "id": "fdrl_01SDCCSbTxrXDpWc1phhtcfK",
      "applies_to_all_workspaces": true,
      "archived_at": "2019-12-27T18:11:19.117Z",
      "archived_by_actor_id": "archived_by_actor_id",
      "attributes": {
        "foo": "string"
      },
      "created_at": "2024-10-30T23:58:27.427722Z",
      "created_by_actor_id": "created_by_actor_id",
      "description": "description",
      "issuer_id": "issuer_id",
      "issuer_name": "issuer_name",
      "match": {
        "audience": "audience",
        "claims": {
          "foo": "string"
        },
        "condition": "condition",
        "subject_prefix": "subject_prefix"
      },
      "name": "prod-deploy-pipeline",
      "oauth_scope": "oauth_scope",
      "target": {
        "service_account_id": "svac_01SDCCSbTxrXDpWc1phhtcfK",
        "type": "service_account",
        "service_account_name": "service_account_name"
      },
      "token_lifetime_seconds": 0,
      "type": "federation_rule",
      "updated_at": "2024-10-30T23:58:27.427722Z",
      "updated_by_actor_id": "updated_by_actor_id",
      "workspace_id": "workspace_id",
      "workspace_ids": [
        "string"
      ]
    }
  ],
  "next_page": "next_page"
}
```