---
title: List Invites
url: https://platform.claude.com/docs/en/api/organization/invites/list
---

# List Invites

**GET** `/v1/organizations/invites`

List the organization's invites.

## Query parameters

- `after_id: optional string`

  ID of the object to use as a cursor for pagination. When provided, returns the page of results immediately after this object.

- `before_id: optional string`

  ID of the object to use as a cursor for pagination. When provided, returns the page of results immediately before this object.

- `email: optional string`

  Filter by the email address the Invite was sent to. Matches the same way as the Users list's `email` filter (normalized, case-insensitive).

  format: email

- `limit: optional number`

  Number of items to return per page.

  Defaults to `20`. Ranges from `1` to `1000`.

  default: 20, minimum: 1, maximum: 1000

- `"roles[]": optional array of string`

  Filter to items whose `role` equals one of the supplied values. Repeatable; values are OR'ed together.

  Accepted values depend on the organization type: Console and API organizations accept `user`, `developer`, `billing`, `admin`, and `claude_code_user`; Claude Enterprise organizations accept `user`, `owner`, `primary_owner`, `membership_admin`, and `managed`.

- `"statuses[]": optional array of "accepted" or "expired" or "pending"`

  Filter by Invite status. Repeatable; values are OR'ed together. Omit to return `pending`, `accepted`, and `expired` Invites alike.

  - `"accepted"`

  - `"expired"`

  - `"pending"`

## Headers

- `"anthropic-version": optional string`

  The version of the Claude API you want to use.

  Read more about versioning and our version history [here](https://platform.claude.com/docs/en/api/versioning?sdk=http).

## Returns

- `data: array of OrganizationInvite`

  - `type: "invite"`

    Object type.

    For Invites, this is always `"invite"`.

    default: invite

  - `id: string`

    ID of the Invite.

  - `accepted_at: string or null`

    RFC 3339 datetime string indicating when the Invite was accepted, or null.

    format: date-time

  - `created_by: OrganizationInviteActor or null`

    Who sent the Invite: a User, a service account, an API key or Anthropic. Null if the sender isn't recorded.

    - `OrganizationInviteUserActor object`

      - `type: "user_actor"`

        Actor type. Always `"user_actor"` for a User.

        default: user_actor

      - `user_id: string`

        ID of the User who sent the Invite.

    - `OrganizationInviteServiceAccountActor object`

      - `type: "service_account_actor"`

        Actor type. Always `"service_account_actor"` for a service account.

        default: service_account_actor

      - `service_account_id: string`

        ID of the service account that sent the Invite.

    - `OrganizationInviteAdminAPIKeyActor object`

      - `type: "admin_api_key_actor"`

        Actor type. Always `"admin_api_key_actor"` for an Admin API key.

        default: admin_api_key_actor

      - `admin_api_key_id: string`

        ID of the Admin API key that sent the Invite.

    - `OrganizationInviteAPIActor object`

      - `type: "api_actor"`

        Actor type. Always `"api_actor"` for an API key.

        default: api_actor

      - `api_key_id: string`

        ID of the API key that sent the Invite.

    - `OrganizationInviteAnthropicActor object`

      - `type: "anthropic_actor"`

        Actor type. Always `"anthropic_actor"` for Anthropic staff.

        default: anthropic_actor

      - `email_address: unknown or null`

        Always null. Anthropic staff aren't named.

  - `email: string`

    Email of the User being invited.

  - `expires_at: string`

    RFC 3339 datetime string indicating when the Invite expires.

    format: date-time

  - `invited_at: string`

    RFC 3339 datetime string indicating when the Invite was created.

    format: date-time

  - `rbac_group_ids: array of string`

    RBAC group IDs recorded on the Invite (Claude Enterprise organizations), to be assigned to the User when the Invite is accepted. `[]` when none.

  - `role: OrganizationRole`

    Organization role of the User.

    - `"admin"`

    - `"billing"`

    - `"claude_code_user"`

    - `"developer"`

    - `"managed"`

    - `"membership_admin"`

    - `"owner"`

    - `"primary_owner"`

    - `"user"`

  - `status: "accepted" or "deleted" or "expired" or "pending"`

    Status of the Invite.

    - `"accepted"`

    - `"deleted"`

    - `"expired"`

    - `"pending"`

- `first_id: string or null`

  First ID in the `data` list. Can be used as the `before_id` for the previous page.

- `has_more: boolean`

  Indicates if there are more results in the requested page direction.

- `last_id: string or null`

  Last ID in the `data` list. Can be used as the `after_id` for the next page.

## Example

```bash
curl https://api.anthropic.com/v1/organizations/invites \
    -H 'anthropic-version: 2026-10-21' \
    -H "Authorization: Bearer $ANTHROPIC_API_KEY"
```

### Response (200)

```json
{
  "data": [
    {
      "id": "invite_015gWxCN9Hfg2QhZwTK7Mdeu",
      "accepted_at": "2019-12-27T18:11:19.117Z",
      "created_by": {
        "type": "user_actor",
        "user_id": "user_01WxYzAbCdEfGhJkMnPqRsTu"
      },
      "email": "user@example.com",
      "expires_at": "2024-11-20T23:58:27.427722Z",
      "invited_at": "2024-10-30T23:58:27.427722Z",
      "rbac_group_ids": [
        "string"
      ],
      "role": "admin",
      "status": "pending",
      "type": "invite"
    }
  ],
  "first_id": "first_id",
  "has_more": true,
  "last_id": "last_id"
}
```