---
title: List Organization Rate Limits
url: https://platform.claude.com/docs/en/api/organization/rate_limits/list
---

# List Organization Rate Limits

**GET** `/v1/organizations/rate_limits`

List Messages API rate limits for your organization.

Each entry corresponds to one rate-limit group (either a model family
or an API-surface category such as the Message Batches API or the web
search tool) and contains the set of limiter values that apply to it.

When `limit` is omitted, every matching entry is returned in a single
page; when `limit` truncates the result, follow `next_page` to fetch
the remaining entries.

## Query parameters

- `group_type: optional "batch" or "files" or "model_group" or 3 more`

  Filter by group type.

  - `"batch"`

  - `"files"`

  - `"model_group"`

  - `"skills"`

  - `"token_count"`

  - `"web_search"`

- `limit: optional number`

  Maximum number of items to return per page. Ranges from `1` to `1000`.

  When omitted, every remaining entry is returned in a single page and `next_page` is `null`.

  minimum: 1, maximum: 1000

- `model: optional string`

  Filter to the single entry containing this model. Accepts full model names and aliases. Returns 404 if the model is not found or has no rate limits for this organization.

- `page: optional string`

  Opaque cursor from a previous response's `next_page`.

## Headers

- `"anthropic-version": optional string`

  The version of the Claude API you want to use.

  Read more about versioning and our version history [here](https://platform.claude.com/docs/en/api/versioning?sdk=http).

## Returns

- `data: array of OrganizationRateLimit`

  Rate-limit entries for the organization, one per group.

  - `type: "rate_limit"`

    Object type. Always `rate_limit` for organization rate-limit entries.

    default: rate_limit

  - `id: string`

    Identifier of this rate-limit entry. It is stable within the organization and differs between organizations; the group's own identifier is `group.id`. Pass it as `rate_limit_id` to set a workspace's overrides for this group.

  - `group: OrganizationRateLimitModelGroup or OrganizationRateLimitBatchGroup or OrganizationRateLimitTokenCountGroup or 3 more`

    The rate-limit group this entry's limits apply to.

    - `OrganizationRateLimitModelGroup object`

      - `type: "model_group"`

        Always `model_group`: a family of models.

        default: model_group

      - `id: string`

        Opaque identifier of the rate-limit group (for example, `rlg_01VPTCmyiu5ZLsWkcxYG2pY8`). It is the same in every organization and never changes, unlike the entry's own identifier, which differs per organization.

      - `display_name: string`

        Human-readable name of the model group (for example, `Claude Sonnet 4.x`). For display only; it may change.

    - `OrganizationRateLimitBatchGroup object`

      - `type: "batch"`

        Always `batch`: the Message Batches API.

        default: batch

      - `id: string`

        Opaque identifier of the rate-limit group (for example, `rlg_01VPTCmyiu5ZLsWkcxYG2pY8`). It is the same in every organization and never changes, unlike the entry's own identifier, which differs per organization.

    - `OrganizationRateLimitTokenCountGroup object`

      - `type: "token_count"`

        Always `token_count`: the Token Count API.

        default: token_count

      - `id: string`

        Opaque identifier of the rate-limit group (for example, `rlg_01VPTCmyiu5ZLsWkcxYG2pY8`). It is the same in every organization and never changes, unlike the entry's own identifier, which differs per organization.

    - `OrganizationRateLimitFilesGroup object`

      - `type: "files"`

        Always `files`: the Files API.

        default: files

      - `id: string`

        Opaque identifier of the rate-limit group (for example, `rlg_01VPTCmyiu5ZLsWkcxYG2pY8`). It is the same in every organization and never changes, unlike the entry's own identifier, which differs per organization.

    - `OrganizationRateLimitSkillsGroup object`

      - `type: "skills"`

        Always `skills`: the Skills API.

        default: skills

      - `id: string`

        Opaque identifier of the rate-limit group (for example, `rlg_01VPTCmyiu5ZLsWkcxYG2pY8`). It is the same in every organization and never changes, unlike the entry's own identifier, which differs per organization.

    - `OrganizationRateLimitWebSearchGroup object`

      - `type: "web_search"`

        Always `web_search`: the Messages API web search tool.

        default: web_search

      - `id: string`

        Opaque identifier of the rate-limit group (for example, `rlg_01VPTCmyiu5ZLsWkcxYG2pY8`). It is the same in every organization and never changes, unlike the entry's own identifier, which differs per organization.

  - `limits: array of OrganizationRateLimitValue`

    The limiter values that apply to this group.

    - `type: string`

      The limiter type (for example, `requests_per_minute` or `input_tokens_per_minute_cache_aware`).

    - `value: number`

      The configured limit value for this limiter type.

  - `models: array of string or null`

    Model names this entry's limits apply to, including aliases. `null` when `group.type` is not `"model_group"`. The list covers the models your organization has access to, so it can differ between organizations.

- `next_page: string or null`

  Opaque cursor for the next page of results, or `null` when no entries remain beyond this response.

## Example

```bash
curl https://api.anthropic.com/v1/organizations/rate_limits \
    -H 'anthropic-version: 2026-10-21' \
    -H "Authorization: Bearer $ANTHROPIC_API_KEY"
```

### Response (200)

```json
{
  "data": [
    {
      "id": "id",
      "group": {
        "id": "id",
        "display_name": "display_name",
        "type": "model_group"
      },
      "limits": [
        {
          "type": "type",
          "value": 0
        }
      ],
      "models": [
        "string"
      ],
      "type": "rate_limit"
    }
  ],
  "next_page": "next_page"
}
```

## Example (Claude Platform on AWS)

```bash
curl https://aws-external-anthropic.$AWS_REGION.api.aws/v1/organizations/rate_limits \
    -H 'anthropic-version: 2026-10-21' \
    --aws-sigv4 "aws:amz:$AWS_REGION:aws-external-anthropic" \
    --user "$AWS_ACCESS_KEY_ID:$AWS_SECRET_ACCESS_KEY" \
    -H "x-amz-security-token: $AWS_SESSION_TOKEN" \
    -H "anthropic-workspace-id: $ANTHROPIC_AWS_WORKSPACE_ID"
```

## Example (Google Cloud, Anthropic managed)

```bash
curl https://claude.googleapis.com/v1/projects/$ANTHROPIC_GOOGLE_CLOUD_PROJECT/locations/global/claudeOrganization/invoke/v1/organizations/rate_limits \
    -H 'anthropic-version: 2026-10-21' \
    -H "Authorization: Bearer $(gcloud auth application-default print-access-token)"
```