---
title: List Plugin Installation Settings
url: https://platform.claude.com/docs/en/api/organization/plugins/installation_settings/list
---

# List Plugin Installation Settings

**GET** `/v1/organizations/plugins/{plugin_id}/installation_settings`

List an organization-owned Plugin's installation settings, which say which
members it is for, most recently created first.

The list holds the Plugin's own organization-wide setting (absent while the Plugin
inherits its marketplace's default) and each RBAC Group's own setting. A
member-owned Plugin has shares instead, so this path returns 404 for one.

**Accepted credentials:** an Admin API key with the `read:plugins` or `read:org_audit` scope, or a Compliance Access Key with the `read:compliance_org_data` scope. That scope is accepted only while the Compliance API is enabled.

**Rate limit:** 300 requests per minute for the organization the key was created in (the parent organization, if the key has no organization of its own), shared by all Plugins API `GET` and validation requests.

The `anthropic-beta: ce-plugins-2026-09-01` header is accepted but not required. A request without it must send `anthropic-version`. The Plugins API is available to Claude Enterprise organizations only. It is not available to Claude Platform (Claude Console) organizations, or to organizations with HIPAA readiness enabled.

## Path parameters

- `plugin_id: string`

  ID of the Plugin (prefixed `plugin_`).

## Query parameters

- `limit: optional number`

  Number of items to return per page.

  Defaults to `20`. Ranges from `1` to `100`.

  default: 20, minimum: 1, maximum: 100

- `organization_id: optional string`

  For a `read:org_audit` or `read:compliance_org_data` key created for all of a parent organization's linked organizations: a child organization of that parent to read instead of the organization the key was created in, given as the organization's UUID or its `org_`-prefixed ID. A value that is neither returns a 400; an organization that is not a child of the key's parent, or where the Plugins API is not available, returns a 404. Any other key may pass only its own organization's ID here; another organization returns a 404. A key with no organization of its own must always pass `organization_id`.

- `page: optional string`

  Optionally set to the `next_page` token from the previous response.

  maxLength: 2048

- `target_type: optional "organization" or "rbac_group"`

  Only settings for this kind of target: `organization` (the organization-wide setting) or `rbac_group` (an RBAC Group's).

  - `"organization"`

  - `"rbac_group"`

## Headers

- `"anthropic-version": optional string`

  The version of the Claude API you want to use.

  Read more about versioning and our version history [here](https://platform.claude.com/docs/en/api/versioning?sdk=http).

## Returns

- `data: array of PluginInstallationSetting`

  - `type: "plugin_installation_setting"`

    Always `plugin_installation_setting`.

    default: plugin_installation_setting

  - `created_at: string`

    When the target was first given a setting for this Plugin.

    format: date-time

  - `installation_preference: PluginInstallationPreference`

    The setting the target holds for this Plugin. One of `required`, `auto_install`, `available`, `not_available`; a value this API does not yet name is returned as stored.

    - `"auto_install"`

    - `"available"`

    - `"not_available"`

    - `"required"`

  - `plugin_id: string`

    The Plugin's ID.

  - `target: PluginInstallationTarget`

    Whose setting this is: `organization` (the Plugin's own organization-wide setting) or `rbac_group` (one RBAC Group's own setting).

    - `PluginTargetOrganization object`

      - `type: "organization"`

        Every member of the organization.

        default: organization

    - `PluginTargetRBACGroup object`

      - `type: "rbac_group"`

        An RBAC Group.

        default: rbac_group

      - `rbac_group_id: string`

        The RBAC Group's ID.

  - `updated_at: string`

    When its setting last changed.

    format: date-time

- `next_page: string or null`

  Token to provide in as `page` in the subsequent request to retrieve the next page of data.

## Example

```bash
curl https://api.anthropic.com/v1/organizations/plugins/$PLUGIN_ID/installation_settings \
    -H 'anthropic-version: 2026-10-21' \
    -H "Authorization: Bearer $ANTHROPIC_API_KEY"
```

### Response (200)

```json
{
  "data": [
    {
      "created_at": "2026-03-14T09:26:53.589793Z",
      "installation_preference": "auto_install",
      "plugin_id": "plugin_01JyHfbRkZvD1gW7oTqXc3Ne",
      "target": {
        "type": "organization"
      },
      "type": "plugin_installation_setting",
      "updated_at": "2026-03-14T09:26:53.589793Z"
    }
  ],
  "next_page": "page_MjAyNi0wOS0xNlQxNDowNTowOVo"
}
```