---
title: List Plugin Marketplaces
url: https://platform.claude.com/docs/en/api/organization/plugin_marketplaces/list
---

# List Plugin Marketplaces

**GET** `/v1/organizations/plugin_marketplaces`

List the plugin marketplaces Plugins live in, newest first: the organization's own
and its members' personal ones.

Plugin marketplaces are created, connected to a repository and deleted in
claude.ai, not through this API. The organization's library marketplace, the
organization-owned `manual` marketplace that uploads go to when no marketplace is
named, is created the first time something is put in it and is listed from then on.

**Accepted credentials:** an Admin API key with the `read:plugins` or `read:org_audit` scope, or a Compliance Access Key with the `read:compliance_org_data` scope. That scope is accepted only while the Compliance API is enabled.

**Rate limit:** 300 requests per minute for the organization the key was created in (the parent organization, if the key has no organization of its own), shared by all Plugins API `GET` and validation requests.

The `anthropic-beta: ce-plugins-2026-09-01` header is accepted but not required. A request without it must send `anthropic-version`. The Plugins API is available to Claude Enterprise organizations only. It is not available to Claude Platform (Claude Console) organizations, or to organizations with HIPAA readiness enabled.

## Query parameters

- `limit: optional number`

  Number of items to return per page.

  Defaults to `20`. Ranges from `1` to `1000`.

  default: 20, minimum: 1, maximum: 1000

- `organization_id: optional string`

  For a `read:org_audit` or `read:compliance_org_data` key created for all of a parent organization's linked organizations: a child organization of that parent to read instead of the organization the key was created in, given as the organization's UUID or its `org_`-prefixed ID. A value that is neither returns a 400; an organization that is not a child of the key's parent, or where the Plugins API is not available, returns a 404. Any other key may pass only its own organization's ID here; another organization returns a 404. A key with no organization of its own must always pass `organization_id`.

- `owner_type: optional PluginOwnerType`

  `organization` for the organization's plugin marketplaces, `user` for members' personal plugin marketplaces.

  - `"organization"`

  - `"user"`

- `page: optional string`

  Optionally set to the `next_page` token from the previous response.

  maxLength: 2048

- `source: optional PluginMarketplaceSource`

  Only plugin marketplaces with this `source`: `manual` for those whose Plugins are uploaded; `github`, `gitlab` or `public_git` for those synchronized from a Git repository. `directory` (Anthropic's catalog) is never listed here.

  - `"directory"`

  - `"github"`

  - `"gitlab"`

  - `"manual"`

  - `"public_git"`

## Headers

- `"anthropic-version": optional string`

  The version of the Claude API you want to use.

  Read more about versioning and our version history [here](https://platform.claude.com/docs/en/api/versioning?sdk=http).

## Returns

- `data: array of PluginMarketplace`

  - `type: "plugin_marketplace"`

    Always `plugin_marketplace`.

    default: plugin_marketplace

  - `id: string`

    The plugin marketplace's ID, prefixed `marketplace_`.

  - `created_at: string`

    RFC 3339.

    format: date-time

  - `default_installation_preference: PluginInstallationPreference or null`

    Organization plugin marketplace: the organization-wide setting every Plugin in it with no setting of its own gets. Null for a member's personal plugin marketplace. One of `required`, `auto_install`, `available`, `not_available`; a value this API does not yet name is returned as stored.

    - `"auto_install"`

    - `"available"`

    - `"not_available"`

    - `"required"`

  - `last_sync_ended_at: string or null`

    RFC 3339. When the most recent synchronization attempt to finish did so, whatever its outcome; for a repository plugin marketplace no synchronization has run on yet, when it was created. Null for a plugin marketplace that is not synchronized from a repository.

    format: date-time

  - `last_sync_read_sha: string or null`

    The commit the last synchronization attempt that reached the repository read, whether or not its content was then accepted (see `sync_status`); an attempt that ends `failed_auth` or `failed_transient` leaves it unchanged. Null until an attempt has first read the repository, and for a plugin marketplace that is not synchronized from a repository.

  - `name: string`

    Fixed for the plugin marketplace's lifetime.

  - `owner: PluginOwner`

    The organization, or the member whose personal plugin marketplace it is.

    - `PluginOwnerOrganization object`

      - `type: "organization"`

        The Plugin lives in a plugin marketplace the organization owns.

        default: organization

    - `PluginOwnerUser object`

      - `type: "user"`

        The Plugin lives in one member's personal plugin marketplace.

        default: user

      - `user_id: string`

        The member's User ID.

  - `source: PluginMarketplaceSource`

    Where the plugin marketplace's Plugins come from: `manual` when they are uploaded; `github`, `gitlab` or `public_git` when they are synchronized from the Git repository the owner connected, into which nothing can be uploaded; `directory` is Anthropic's own catalog, which this API does not list. A value this API does not yet name is returned as stored.

    - `"directory"`

    - `"github"`

    - `"gitlab"`

    - `"manual"`

    - `"public_git"`

  - `sync_status: "failed_auth" or "failed_content" or "failed_limits" or 3 more or null`

    Outcome of the plugin marketplace's most recent synchronization: one of `success`, `in_progress`, `failed_content`, `failed_transient`, `failed_auth`, `failed_limits`; a value this API does not yet name is returned as stored. Null until a synchronization is first attempted — so always for a `manual` plugin marketplace.

    - `"failed_auth"`

    - `"failed_content"`

    - `"failed_limits"`

    - `"failed_transient"`

    - `"in_progress"`

    - `"success"`

- `next_page: string or null`

  Token to provide in as `page` in the subsequent request to retrieve the next page of data.

## Example

```bash
curl https://api.anthropic.com/v1/organizations/plugin_marketplaces \
    -H 'anthropic-version: 2026-10-21' \
    -H "Authorization: Bearer $ANTHROPIC_API_KEY"
```

### Response (200)

```json
{
  "data": [
    {
      "id": "marketplace_01HxQ3v9KpZ2mTn8RwLc4Ys7",
      "created_at": "2026-03-14T09:26:53.589793Z",
      "default_installation_preference": "auto_install",
      "last_sync_ended_at": "2026-03-14T09:26:53.589793Z",
      "last_sync_read_sha": "9fceb02d0ae598e95dc970b74767f19372d61af8",
      "name": "engineering-tools",
      "owner": {
        "type": "organization"
      },
      "source": "directory",
      "sync_status": "success",
      "type": "plugin_marketplace"
    }
  ],
  "next_page": "page_MjAyNi0wOS0xNlQxNDowNTowOVo"
}
```