---
title: List Plugin Shares
url: https://platform.claude.com/docs/en/api/organization/plugins/shares/list
---

# List Plugin Shares

**GET** `/v1/organizations/plugins/{plugin_id}/shares`

List the shares the owner of a member-owned Plugin has given — to every member of
the organization, to an RBAC Group, or to one member — most recently granted first.

Shares are read-only in this API: members give and withdraw them in claude.ai. The
Plugin's `owner` gave each share listed. An organization-owned Plugin has installation
settings instead of shares, so this path returns 404 for one.

**Accepted credentials:** an Admin API key with the `read:plugins` or `read:org_audit` scope, or a Compliance Access Key with the `read:compliance_org_data` scope. That scope is accepted only while the Compliance API is enabled.

**Rate limit:** 300 requests per minute for the organization the key was created in (the parent organization, if the key has no organization of its own), shared by all Plugins API `GET` and validation requests.

The `anthropic-beta: ce-plugins-2026-09-01` header is accepted but not required. A request without it must send `anthropic-version`. The Plugins API is available to Claude Enterprise organizations only. It is not available to Claude Platform (Claude Console) organizations, or to organizations with HIPAA readiness enabled.

## Path parameters

- `plugin_id: string`

  ID of the Plugin (prefixed `plugin_`).

## Query parameters

- `limit: optional number`

  Number of items to return per page.

  Defaults to `20`. Ranges from `1` to `100`.

  default: 20, minimum: 1, maximum: 100

- `organization_id: optional string`

  For a `read:org_audit` or `read:compliance_org_data` key created for all of a parent organization's linked organizations: a child organization of that parent to read instead of the organization the key was created in, given as the organization's UUID or its `org_`-prefixed ID. A value that is neither returns a 400; an organization that is not a child of the key's parent, or where the Plugins API is not available, returns a 404. Any other key may pass only its own organization's ID here; another organization returns a 404. A key with no organization of its own must always pass `organization_id`.

- `page: optional string`

  Optionally set to the `next_page` token from the previous response.

  maxLength: 2048

- `target_type: optional "organization" or "organization_member" or "rbac_group"`

  Only shares with this kind of target: `organization` (every member), `rbac_group` (one RBAC Group), or `organization_member` (one member).

  - `"organization"`

  - `"organization_member"`

  - `"rbac_group"`

## Headers

- `"anthropic-version": optional string`

  The version of the Claude API you want to use.

  Read more about versioning and our version history [here](https://platform.claude.com/docs/en/api/versioning?sdk=http).

## Returns

- `data: array of PluginShare`

  - `type: "plugin_share"`

    Always `plugin_share`.

    default: plugin_share

  - `granted_at: string`

    When the share was given; a share whose role is later changed in claude.ai is re-granted and carries the time of that change.

    format: date-time

  - `plugin_id: string`

    The Plugin's ID.

  - `target: PluginShareTarget`

    Who the Plugin is shared with: `organization` (every member), `rbac_group` (one RBAC Group), or `organization_member` (one member).

    - `PluginTargetOrganization object`

      - `type: "organization"`

        Every member of the organization.

        default: organization

    - `PluginTargetRBACGroup object`

      - `type: "rbac_group"`

        An RBAC Group.

        default: rbac_group

      - `rbac_group_id: string`

        The RBAC Group's ID.

    - `PluginTargetOrganizationMember object`

      - `type: "organization_member"`

        One member of the organization.

        default: organization_member

      - `user_id: string`

        The member's User ID.

- `next_page: string or null`

  Token to provide in as `page` in the subsequent request to retrieve the next page of data.

## Example

```bash
curl https://api.anthropic.com/v1/organizations/plugins/$PLUGIN_ID/shares \
    -H 'anthropic-version: 2026-10-21' \
    -H "Authorization: Bearer $ANTHROPIC_API_KEY"
```

### Response (200)

```json
{
  "data": [
    {
      "granted_at": "2026-03-14T09:26:53.589793Z",
      "plugin_id": "plugin_01JyHfbRkZvD1gW7oTqXc3Ne",
      "target": {
        "type": "organization"
      },
      "type": "plugin_share"
    }
  ],
  "next_page": "page_MjAyNi0wOS0xNlQxNDowNTowOVo"
}
```