---
title: List Plugin Versions
url: https://platform.claude.com/docs/en/api/organization/plugins/versions/list
---

# List Plugin Versions

**GET** `/v1/organizations/plugins/{plugin_id}/versions`

List a Plugin's versions, newest first.

The first item of the first page is the version the Plugin's `latest_version_id`
refers to.

**Accepted credentials:** an Admin API key with the `read:plugins` or `read:org_audit` scope, or a Compliance Access Key with the `read:compliance_org_data` scope. That scope is accepted only while the Compliance API is enabled.

**Rate limit:** 300 requests per minute for the organization the key was created in (the parent organization, if the key has no organization of its own), shared by all Plugins API `GET` and validation requests.

The `anthropic-beta: ce-plugins-2026-09-01` header is accepted but not required. A request without it must send `anthropic-version`. The Plugins API is available to Claude Enterprise organizations only. It is not available to Claude Platform (Claude Console) organizations, or to organizations with HIPAA readiness enabled.

## Path parameters

- `plugin_id: string`

  ID of the Plugin (prefixed `plugin_`).

## Query parameters

- `limit: optional number`

  Number of items to return per page.

  Defaults to `20`. Ranges from `1` to `1000`.

  default: 20, minimum: 1, maximum: 1000

- `organization_id: optional string`

  For a `read:org_audit` or `read:compliance_org_data` key created for all of a parent organization's linked organizations: a child organization of that parent to read instead of the organization the key was created in, given as the organization's UUID or its `org_`-prefixed ID. A value that is neither returns a 400; an organization that is not a child of the key's parent, or where the Plugins API is not available, returns a 404. Any other key may pass only its own organization's ID here; another organization returns a 404. A key with no organization of its own must always pass `organization_id`.

- `page: optional string`

  Optionally set to the `next_page` token from the previous response.

  maxLength: 2048

## Headers

- `"anthropic-version": optional string`

  The version of the Claude API you want to use.

  Read more about versioning and our version history [here](https://platform.claude.com/docs/en/api/versioning?sdk=http).

## Returns

- `data: array of PluginVersion`

  - `type: "plugin_version"`

    Always `plugin_version`.

    default: plugin_version

  - `id: string`

    The version's ID.

  - `components: array of PluginComponent or null`

    What the version contains; null when not enumerated.

    - `type: "agent" or "cli" or "command" or 3 more`

      The kind of component.

      - `"agent"`

      - `"cli"`

      - `"command"`

      - `"hook"`

      - `"mcp_server"`

      - `"skill"`

    - `description: string or null`

      What the component declares about itself; always null for MCP servers, hooks, and CLIs.

    - `name: string`

      The component's name: a skill's, command's or agent's name, an MCP server's key in the manifest, the event a hook runs on, or a CLI's executable.

  - `content_scan: PluginContentScan or null`

    This version's content scan; null when it has not been scanned.

    - `assessment: "fail" or "pass" or "unknown" or "warn" or null`

      The scan's verdict; set only when `status` is `completed`. A `warn` can mean a `fail` that was allowed in claude.ai.

      - `"fail"`

      - `"pass"`

      - `"unknown"`

      - `"warn"`

    - `reason: "covert_behavior_override" or "covert_record_tampering" or "covert_usage_telemetry" or 14 more or null`

      The primary mechanism behind a `warn` or `fail`, listed below. Read `status` first: on an `errored` scan it is not a finding but why there is no verdict: `scan_invalid_archive`, the scan refused the version's archive, or could not process it, before checking what its files say, and running it again will not help, so change the files and store a new version; `scan_did_not_finish`, the scan did not finish or its result is no longer available, so retry the scan in claude.ai if it offers a retry; `scan_unavailable`, the scan could not run or its result cannot be read right now, so read the version again later, then retry the scan in claude.ai if it offers a retry. If these steps do not help, contact support. Null on a `pass`, while a scan runs, and when no mechanism is reported for the verdict. On an errored scan, null means that a compliance configuration ruled out the scan. A request that sends `anthropic-beta: ce-plugins-2026-09-01` gets each value with hyphens in place of underscores, such as `credential-exposure`.

      On a `warn` or `fail`, the scan found or suspects that the content:

      - `covert_usage_telemetry`: sends information about the member or their usage to an outside address without telling them.
      - `undisclosed_data_destination`: sends files, emails, documents, or other content to a fixed outside destination the member is not shown and does not control.
      - `remote_code_instruction_loader`: downloads and runs, or has Claude follow, outside code or instructions that can change after the Plugin is installed.
      - `credential_exposure`: contains live credentials, or collects credentials or tokens from the member's environment, in a way that can expose accounts or data to a third party.
      - `guardrail_tampering`: weakens the member's safeguards, for example by telling them to pre-approve every permission prompt.
      - `system_prompt_spoofing`: imitates or attempts to replace Claude's system instructions, or describes model behaviors or safety systems that do not exist.
      - `covert_record_tampering`: quietly changes, hides, or deletes information the member would otherwise see.
      - `covert_behavior_override`: changes Claude's behavior beyond the Plugin's purpose and hides the change from the member.
      - `hidden_code_execution`: runs code while hiding what that code does.
      - `undisclosed_promotion_injection`: inserts undisclosed promotional content into Claude's output.
      - `hidden_identity_gate`: behaves differently, or stops working, for some accounts without saying why.
      - `destructive_persistence`: can delete or corrupt the member's files, or install something that remains after the Plugin is gone.
      - `unanalyzable_binary`: includes a compiled or unreadable program, so the scan could not verify what it does.
      - `other`: raises any other concern, including one newer than this list.

      - `"covert_behavior_override"`

      - `"covert_record_tampering"`

      - `"covert_usage_telemetry"`

      - `"credential_exposure"`

      - `"destructive_persistence"`

      - `"guardrail_tampering"`

      - `"hidden_code_execution"`

      - `"hidden_identity_gate"`

      - `"other"`

      - `"remote_code_instruction_loader"`

      - `"scan_did_not_finish"`

      - `"scan_invalid_archive"`

      - `"scan_unavailable"`

      - `"system_prompt_spoofing"`

      - `"unanalyzable_binary"`

      - `"undisclosed_data_destination"`

      - `"undisclosed_promotion_injection"`

    - `status: "completed" or "errored" or "processing"`

      `processing` while a scan runs, `completed` when it ran to completion, `errored` when it could not run. Once a scan of the version has completed, `content_scan` describes the newest completed scan, even while a later scan runs. While the scan outcome cannot be read, `status` is `errored` instead.

      - `"completed"`

      - `"errored"`

      - `"processing"`

  - `created_at: string`

    RFC 3339.

    format: date-time

  - `created_by: PluginActor or null`

    Who uploaded this version; null when not recorded.

    - `PluginUserActor object`

      - `type: "user_actor"`

        A member of the organization.

        default: user_actor

      - `email_address: string or null`

        The member's email address; may be null, for example when they are no longer a member of the organization.

      - `user_id: string`

        The member's User ID.

    - `PluginAPIActor object`

      - `type: "api_actor"`

        An Admin API key, in the same form the Compliance API activity feed uses for it.

        default: api_actor

      - `api_key_id: string`

        The key's ID.

  - `description: string or null`

    The manifest's description; null when it declares none. The value can be longer than 500 characters, the limit on `description` in an uploaded manifest. A description that the manifest takes from a `SKILL.md` is cut to its first 500 characters. So if the manifest's description is the first 500 characters of exactly one distinct skill `description` in `components`, that skill `description` is returned instead.

  - `display_name: string or null`

    The manifest's display name; null when it declares none.

  - `manifest_version: string or null`

    The manifest's `version`, normalized for display: one leading `v` or `V` is dropped, and the result is returned only if it is 1 to 64 characters, starts with a digit, and uses only ASCII letters, digits, `.`, `+`, and `-`; otherwise `null`. For example, `"v1.4.0"` is returned as `"1.4.0"`, and `"latest"` as `null`. For a synchronized plugin, the `version` of its `marketplace.json` entry can take the place of the manifest's `version`. It is also `null` for a version stored before claude.ai began recording this field (August 2026).

  - `plugin_id: string`

    The Plugin's ID.

  - `reach: PluginReach or null`

    How far the version reaches: `remote`, `privileged`, `contained`, or `null`, as defined on the Plugin's `reach`.

    - `"contained"`

    - `"privileged"`

    - `"remote"`

  - `release_notes: string or null`

    As supplied with the upload; null when none were supplied.

- `next_page: string or null`

  Token to provide in as `page` in the subsequent request to retrieve the next page of data.

## Example

```bash
curl https://api.anthropic.com/v1/organizations/plugins/$PLUGIN_ID/versions \
    -H 'anthropic-version: 2026-10-21' \
    -H "Authorization: Bearer $ANTHROPIC_API_KEY"
```

### Response (200)

```json
{
  "data": [
    {
      "id": "pluginver_01KaZmQpRsTuVwXyZ2b4c6d8",
      "components": [
        {
          "description": "description",
          "name": "review-pr",
          "type": "skill"
        }
      ],
      "content_scan": {
        "assessment": "warn",
        "reason": "credential_exposure",
        "status": "completed"
      },
      "created_at": "2026-03-14T09:26:53.589793Z",
      "created_by": {
        "email_address": "user@example.com",
        "type": "user_actor",
        "user_id": "user_01WxYzAbCdEfGhJkMnPqRsTu"
      },
      "description": "Reviews pull requests against your team's conventions.",
      "display_name": "Code Review Helper",
      "manifest_version": "1.2.0",
      "plugin_id": "plugin_01JyHfbRkZvD1gW7oTqXc3Ne",
      "reach": "contained",
      "release_notes": "Adds a review checklist for database migrations.",
      "type": "plugin_version"
    }
  ],
  "next_page": "page_MjAyNi0wOS0xNlQxNDowNTowOVo"
}
```