---
title: List Plugins
url: https://platform.claude.com/docs/en/api/organization/plugins/list
---

# List Plugins

**GET** `/v1/organizations/plugins`

List the Plugins created under the organization, newest first: those in the
organization's own plugin marketplaces and those in members' personal plugin
marketplaces.

Plugins in members' personal marketplaces are listed with the same detail as the
organization's own, and their files can be downloaded through the version archive
endpoint. Those downloads can be recorded on the Compliance API activity feed; the
version archive endpoint says when.

**Accepted credentials:** an Admin API key with the `read:plugins` or `read:org_audit` scope, or a Compliance Access Key with the `read:compliance_org_data` scope. That scope is accepted only while the Compliance API is enabled.

**Rate limit:** 300 requests per minute for the organization the key was created in (the parent organization, if the key has no organization of its own), shared by all Plugins API `GET` and validation requests.

The `anthropic-beta: ce-plugins-2026-09-01` header is accepted but not required. A request without it must send `anthropic-version`. The Plugins API is available to Claude Enterprise organizations only. It is not available to Claude Platform (Claude Console) organizations, or to organizations with HIPAA readiness enabled.

## Query parameters

- `"created_at[gt]": optional string`

  RFC 3339 timestamp bound; combine [gte], [gt], [lte], [lt].

  format: date-time

- `"created_at[gte]": optional string`

  RFC 3339 timestamp bound; combine [gte], [gt], [lte], [lt].

  format: date-time

- `"created_at[lt]": optional string`

  RFC 3339 timestamp bound; combine [gte], [gt], [lte], [lt].

  format: date-time

- `"created_at[lte]": optional string`

  RFC 3339 timestamp bound; combine [gte], [gt], [lte], [lt].

  format: date-time

- `limit: optional number`

  Number of items to return per page.

  Defaults to `20`. Ranges from `1` to `100`.

  default: 20, minimum: 1, maximum: 100

- `marketplace_id: optional string`

  Only Plugins in this plugin marketplace (prefixed `marketplace_`).

- `organization_id: optional string`

  For a `read:org_audit` or `read:compliance_org_data` key created for all of a parent organization's linked organizations: a child organization of that parent to read instead of the organization the key was created in, given as the organization's UUID or its `org_`-prefixed ID. A value that is neither returns a 400; an organization that is not a child of the key's parent, or where the Plugins API is not available, returns a 404. Any other key may pass only its own organization's ID here; another organization returns a 404. A key with no organization of its own must always pass `organization_id`.

- `owner_type: optional PluginOwnerType`

  `organization` for Plugins in the organization's plugin marketplaces, `user` for Plugins in members' personal plugin marketplaces.

  - `"organization"`

  - `"user"`

- `owner_user_id: optional string`

  Only Plugins in this member's personal plugin marketplaces (prefixed `user_`); a removed member's ID is accepted.

- `page: optional string`

  Optionally set to the `next_page` token from the previous response.

  maxLength: 2048

## Headers

- `"anthropic-version": optional string`

  The version of the Claude API you want to use.

  Read more about versioning and our version history [here](https://platform.claude.com/docs/en/api/versioning?sdk=http).

## Returns

- `data: array of Plugin`

  - `type: "plugin"`

    Always `plugin`.

    default: plugin

  - `id: string`

    The Plugin's ID.

  - `components: array of PluginComponent or null`

    What the served version contains; null when not enumerated.

    - `type: "agent" or "cli" or "command" or 3 more`

      The kind of component.

      - `"agent"`

      - `"cli"`

      - `"command"`

      - `"hook"`

      - `"mcp_server"`

      - `"skill"`

    - `description: string or null`

      What the component declares about itself; always null for MCP servers, hooks, and CLIs.

    - `name: string`

      The component's name: a skill's, command's or agent's name, an MCP server's key in the manifest, the event a hook runs on, or a CLI's executable.

  - `content_scan: PluginContentScan or null`

    The served version's content scan; null when it has not been scanned.

    - `assessment: "fail" or "pass" or "unknown" or "warn" or null`

      The scan's verdict; set only when `status` is `completed`. A `warn` can mean a `fail` that was allowed in claude.ai.

      - `"fail"`

      - `"pass"`

      - `"unknown"`

      - `"warn"`

    - `reason: "covert_behavior_override" or "covert_record_tampering" or "covert_usage_telemetry" or 14 more or null`

      The primary mechanism behind a `warn` or `fail`, listed below. Read `status` first: on an `errored` scan it is not a finding but why there is no verdict: `scan_invalid_archive`, the scan refused the version's archive, or could not process it, before checking what its files say, and running it again will not help, so change the files and store a new version; `scan_did_not_finish`, the scan did not finish or its result is no longer available, so retry the scan in claude.ai if it offers a retry; `scan_unavailable`, the scan could not run or its result cannot be read right now, so read the version again later, then retry the scan in claude.ai if it offers a retry. If these steps do not help, contact support. Null on a `pass`, while a scan runs, and when no mechanism is reported for the verdict. On an errored scan, null means that a compliance configuration ruled out the scan. A request that sends `anthropic-beta: ce-plugins-2026-09-01` gets each value with hyphens in place of underscores, such as `credential-exposure`.

      On a `warn` or `fail`, the scan found or suspects that the content:

      - `covert_usage_telemetry`: sends information about the member or their usage to an outside address without telling them.
      - `undisclosed_data_destination`: sends files, emails, documents, or other content to a fixed outside destination the member is not shown and does not control.
      - `remote_code_instruction_loader`: downloads and runs, or has Claude follow, outside code or instructions that can change after the Plugin is installed.
      - `credential_exposure`: contains live credentials, or collects credentials or tokens from the member's environment, in a way that can expose accounts or data to a third party.
      - `guardrail_tampering`: weakens the member's safeguards, for example by telling them to pre-approve every permission prompt.
      - `system_prompt_spoofing`: imitates or attempts to replace Claude's system instructions, or describes model behaviors or safety systems that do not exist.
      - `covert_record_tampering`: quietly changes, hides, or deletes information the member would otherwise see.
      - `covert_behavior_override`: changes Claude's behavior beyond the Plugin's purpose and hides the change from the member.
      - `hidden_code_execution`: runs code while hiding what that code does.
      - `undisclosed_promotion_injection`: inserts undisclosed promotional content into Claude's output.
      - `hidden_identity_gate`: behaves differently, or stops working, for some accounts without saying why.
      - `destructive_persistence`: can delete or corrupt the member's files, or install something that remains after the Plugin is gone.
      - `unanalyzable_binary`: includes a compiled or unreadable program, so the scan could not verify what it does.
      - `other`: raises any other concern, including one newer than this list.

      - `"covert_behavior_override"`

      - `"covert_record_tampering"`

      - `"covert_usage_telemetry"`

      - `"credential_exposure"`

      - `"destructive_persistence"`

      - `"guardrail_tampering"`

      - `"hidden_code_execution"`

      - `"hidden_identity_gate"`

      - `"other"`

      - `"remote_code_instruction_loader"`

      - `"scan_did_not_finish"`

      - `"scan_invalid_archive"`

      - `"scan_unavailable"`

      - `"system_prompt_spoofing"`

      - `"unanalyzable_binary"`

      - `"undisclosed_data_destination"`

      - `"undisclosed_promotion_injection"`

    - `status: "completed" or "errored" or "processing"`

      `processing` while a scan runs, `completed` when it ran to completion, `errored` when it could not run. Once a scan of the version has completed, `content_scan` describes the newest completed scan, even while a later scan runs. While the scan outcome cannot be read, `status` is `errored` instead.

      - `"completed"`

      - `"errored"`

      - `"processing"`

  - `created_at: string`

    RFC 3339.

    format: date-time

  - `created_by: PluginActor or null`

    Who created the Plugin; null when no creator is recorded.

    - `PluginUserActor object`

      - `type: "user_actor"`

        A member of the organization.

        default: user_actor

      - `email_address: string or null`

        The member's email address; may be null, for example when they are no longer a member of the organization.

      - `user_id: string`

        The member's User ID.

    - `PluginAPIActor object`

      - `type: "api_actor"`

        An Admin API key, in the same form the Compliance API activity feed uses for it.

        default: api_actor

      - `api_key_id: string`

        The key's ID.

  - `description: string or null`

    The served version's description.

  - `display_name: string or null`

    The served version's display name.

  - `latest_version_id: string`

    The newest version.

  - `manifest_version: string or null`

    The served version's manifest `version`, normalized for display, or `null` (the Plugin Version's `manifest_version` says how and when).

  - `marketplace_id: string`

    The ID of the plugin marketplace the Plugin lives in.

  - `name: string`

    Lowercase identifier, unique within its plugin marketplace. Fixed for an organization-owned Plugin's lifetime; a member-owned Plugin's changes when its owner renames it in claude.ai, while its `id` stays the same.

  - `organization_installation_preference: PluginInstallationPreference or null`

    Organization-owned Plugin: the organization-wide installation setting every member gets unless an RBAC Group they belong to holds its own — the Plugin's own setting, or its plugin marketplace's default. Null for a member-owned Plugin, which has shares instead. One of `required`, `auto_install`, `available`, `not_available`; a value this API does not yet name is returned as stored.

    - `"auto_install"`

    - `"available"`

    - `"not_available"`

    - `"required"`

  - `organization_installation_preference_inherited: boolean or null`

    Organization-owned Plugin: true while it has no organization-wide setting of its own and `organization_installation_preference` is its plugin marketplace's default. Null for a member-owned Plugin.

  - `owner: PluginOwner`

    Who owns the Plugin: the organization, or the member whose personal plugin marketplace it lives in.

    - `PluginOwnerOrganization object`

      - `type: "organization"`

        The Plugin lives in a plugin marketplace the organization owns.

        default: organization

    - `PluginOwnerUser object`

      - `type: "user"`

        The Plugin lives in one member's personal plugin marketplace.

        default: user

      - `user_id: string`

        The member's User ID.

  - `reach: PluginReach or null`

    How far the served version reaches, or `null` if it is not classified.

    `remote` means it declares an MCP server or a CLI, or something that counts as one. `privileged` means it is not `remote`, but declares a hook (of any type, even one that posts to a URL), monitor, language server, Claude Code workflow (any file in a `workflows/` folder at its root counts as one), or settings, or has a skill, command, or other Markdown file whose frontmatter pre-approves tools (`allowed-tools` with any value other than an empty one or one that names only `AskUserQuestion`, `TodoWrite`, and `ToolSearch`). It is also `privileged` if it is not `remote` and the text of any of its skills or commands contains a shell command marked with `!`, because Claude Code can run such a command when it loads that text. The same is true of text that could become such a command when an argument or a plugin option is filled in. Text in other Markdown files can count too, for example in any file named `SKILL.md`, or in every Markdown file if the server cannot tell which ones Claude Code would load. Otherwise it is `contained`.

    If the frontmatter or text of a skill, command, or other Markdown file that could change the value could not be read, or was past a size limit, the version is `null` or `privileged` (or `remote`, if something else it declares makes it `remote`), not `contained`. The value is normally worked out when a version is stored, under the rules of that time, so an older version can be `null`, `contained` where the same files stored today would be `privileged`, `remote`, or `null`, or `privileged` where they would be `contained` or `remote`.

    - `"contained"`

    - `"privileged"`

    - `"remote"`

  - `served_version_id: string`

    The version claude.ai serves to members.

  - `served_version_pinned: boolean`

    True once the served version has been pinned, through Update Plugin or in claude.ai. While false, a new version normally becomes the served version when it is stored. While the newest version is not the served version, as when a version saved in claude.ai is waiting for its content scan, `served_version_id` differs from `latest_version_id`.

  - `updated_at: string`

    RFC 3339. Moves on a served-version change (including pinning an unpinned Plugin to the version it already serves) and, normally, on a new version. A version saved in claude.ai that waits for its content scan moves it when it becomes the served version, and not necessarily when it is stored. A change to the Plugin's installation settings or shares does not move it.

    format: date-time

- `next_page: string or null`

  Token to provide in as `page` in the subsequent request to retrieve the next page of data. A page may hold fewer than `limit` Plugins, even none, while this is set; keep following it until it is null.

## Example

```bash
curl https://api.anthropic.com/v1/organizations/plugins \
    -H 'anthropic-version: 2026-10-21' \
    -H "Authorization: Bearer $ANTHROPIC_API_KEY"
```

### Response (200)

```json
{
  "data": [
    {
      "id": "plugin_01JyHfbRkZvD1gW7oTqXc3Ne",
      "components": [
        {
          "description": "description",
          "name": "review-pr",
          "type": "skill"
        }
      ],
      "content_scan": {
        "assessment": "warn",
        "reason": "credential_exposure",
        "status": "completed"
      },
      "created_at": "2026-03-14T09:26:53.589793Z",
      "created_by": {
        "email_address": "user@example.com",
        "type": "user_actor",
        "user_id": "user_01WxYzAbCdEfGhJkMnPqRsTu"
      },
      "description": "Reviews pull requests against your team's conventions.",
      "display_name": "Code Review Helper",
      "latest_version_id": "pluginver_01KaZmQpRsTuVwXyZ2b4c6d8",
      "manifest_version": "1.2.0",
      "marketplace_id": "marketplace_01HxQ3v9KpZ2mTn8RwLc4Ys7",
      "name": "code-review-helper",
      "organization_installation_preference": "auto_install",
      "organization_installation_preference_inherited": true,
      "owner": {
        "type": "organization"
      },
      "reach": "contained",
      "served_version_id": "pluginver_01K9wPcHd4Rm2Tx8Vq6Ln3Sb",
      "served_version_pinned": true,
      "type": "plugin",
      "updated_at": "2026-03-14T09:26:53.589793Z"
    }
  ],
  "next_page": "page_MjAyNi0wOS0xNlQxNDowNTowOVo"
}
```