---
title: List RBAC Group Members
url: https://platform.claude.com/docs/en/api/organization/rbac_groups/members/list
---

# List RBAC Group Members

**GET** `/v1/organizations/rbac_groups/{rbac_group_id}/members`

List members of an RBAC Group.

The RBAC Groups API is available to Claude Enterprise organizations only.

## Path parameters

- `rbac_group_id: string`

  ID of the RBAC Group.

## Query parameters

- `limit: optional number`

  Number of items to return per page.

  Defaults to `20`. Ranges from `1` to `1000`.

  default: 20, minimum: 1, maximum: 1000

- `page: optional string`

  Optionally set to the `next_page` token from the previous response.

## Headers

- `"anthropic-version": optional string`

  The version of the Claude API you want to use.

  Read more about versioning and our version history [here](https://platform.claude.com/docs/en/api/versioning?sdk=http).

## Returns

- `data: array of RBACGroupMember`

  - `type: "rbac_group_member"`

    Object type.

    For RBAC Group Members, this is always `"rbac_group_member"`.

    default: rbac_group_member

  - `created_at: string`

    RFC 3339 timestamp of when the User was added to the RBAC Group.

    format: date-time

  - `email: string`

    Email of the User.

  - `rbac_group_id: string`

    ID of the RBAC Group.

  - `user_id: string`

    ID of the User.

- `has_more: boolean`

  Indicates if there are more results in the requested page direction.

- `next_page: string or null`

  Token to provide in as `page` in the subsequent request to retrieve the next page of data.

## Example

```bash
curl https://api.anthropic.com/v1/organizations/rbac_groups/$RBAC_GROUP_ID/members \
    -H 'anthropic-version: 2026-10-21' \
    -H "Authorization: Bearer $ANTHROPIC_API_KEY"
```

### Response (200)

```json
{
  "data": [
    {
      "created_at": "2024-10-30T23:58:27.427722Z",
      "email": "user@example.com",
      "rbac_group_id": "rbac_group_012rppKaSVsmTo6NqRDXQXNF",
      "type": "rbac_group_member",
      "user_id": "user_01WxYzAbCdEfGhJkMnPqRsTu"
    }
  ],
  "has_more": false,
  "next_page": "eyJjdXJzb3IiOiAicmJhY19ncm91cF8wMSJ9"
}
```