---
title: List RBAC Groups
url: https://platform.claude.com/docs/en/api/organization/rbac_groups/list
---

# List RBAC Groups

**GET** `/v1/organizations/rbac_groups`

List RBAC Groups in the Claude Enterprise tenant.

The RBAC Groups API is available to Claude Enterprise organizations only.

## Query parameters

- `limit: optional number`

  Number of items to return per page.

  Defaults to `20`. Ranges from `1` to `1000`.

  default: 20, minimum: 1, maximum: 1000

- `page: optional string`

  Optionally set to the `next_page` token from the previous response.

## Headers

- `"anthropic-version": optional string`

  The version of the Claude API you want to use.

  Read more about versioning and our version history [here](https://platform.claude.com/docs/en/api/versioning?sdk=http).

## Returns

- `data: array of RBACGroup`

  - `type: "rbac_group"`

    Object type.

    For RBAC Groups, this is always `"rbac_group"`.

    default: rbac_group

  - `id: string`

    ID of the RBAC Group.

  - `created_at: string`

    RFC 3339 timestamp of when the RBAC Group was created.

    format: date-time

  - `name: string`

    Name of the RBAC Group. Not uniqueness-enforced.

  - `role_ids: array of string or null`

    RBAC Role IDs attached to this RBAC Group. Role attachment is managed in the admin settings and is read-only on this API. `null` means role data was temporarily unavailable — retry to distinguish from an empty list.

  - `source_type: "direct" or "scim"`

    How the RBAC Group was created: `"direct"` for groups created directly (for example, in the organization's admin settings), `"scim"` for groups provisioned by the identity provider.

    - `"direct"`

    - `"scim"`

  - `updated_at: string`

    RFC 3339 timestamp of when the RBAC Group was last updated.

    format: date-time

- `has_more: boolean`

  Indicates if there are more results in the requested page direction.

- `next_page: string or null`

  Token to provide in as `page` in the subsequent request to retrieve the next page of data.

## Example

```bash
curl https://api.anthropic.com/v1/organizations/rbac_groups \
    -H 'anthropic-version: 2026-10-21' \
    -H "Authorization: Bearer $ANTHROPIC_API_KEY"
```

### Response (200)

```json
{
  "data": [
    {
      "id": "rbac_group_012rppKaSVsmTo6NqRDXQXNF",
      "created_at": "2024-10-30T23:58:27.427722Z",
      "name": "Engineering",
      "role_ids": [
        "rbac_role_016J8xVtKpDq3Wy9ZmN2hR4s"
      ],
      "source_type": "direct",
      "type": "rbac_group",
      "updated_at": "2024-10-30T23:58:27.427722Z"
    }
  ],
  "has_more": false,
  "next_page": "eyJjdXJzb3IiOiAicmJhY19ncm91cF8wMSJ9"
}
```