---
title: List RBAC Role Permissions
url: https://platform.claude.com/docs/en/api/organization/rbac_roles/permissions/list
---

# List RBAC Role Permissions

**GET** `/v1/organizations/rbac_roles/{rbac_role_id}/permissions`

List the permissions an RBAC Role grants.

The RBAC Roles API is available to Claude Enterprise organizations only.

## Path parameters

- `rbac_role_id: string`

  ID of the RBAC Role.

## Query parameters

- `limit: optional number`

  Number of items to return per page.

  Defaults to `20`. Ranges from `1` to `1000`.

  default: 20, minimum: 1, maximum: 1000

- `page: optional string`

  Optionally set to the `next_page` token from the previous response.

## Headers

- `"anthropic-version": optional string`

  The version of the Claude API you want to use.

  Read more about versioning and our version history [here](https://platform.claude.com/docs/en/api/versioning?sdk=http).

## Returns

- `data: array of RBACRolePermission`

  - `type: "rbac_role_permission"`

    Object type.

    For RBAC Role Permissions, this is always `"rbac_role_permission"`.

    default: rbac_role_permission

  - `action: string`

    Action the permission grants on the resource.

    The vocabulary follows the resource: an `organization` grant carries a
    product-feature entitlement (for example `chat`), an admin-panel
    permission entitlement (`permission_*`), or a blanket capability-access
    mode — `capability_access_all` grants every product-feature entitlement
    except `inference_hooks_inspection`, which a role holds only through its
    own row, and `capability_access_all_ga` grants the subset of those for
    stable features as it stands at permission-check time; neither mode grants
    model-access entitlements. A consumer enumerating a role's per-feature grants should
    treat a blanket row as granting every product-feature entitlement it
    covers, or it will under-report the role's effective access. A `connector_tool` grant carries
    a tool-access action (`use` or `always_allow`); a `connector_scope` grant
    carries the scope action `grant` (the role may receive the named OAuth
    scope when tokens are minted for the connector); `connector` and
    `all_connectors` grants carry a tool-access action, the scope action, or
    an authentication-method action (`interactive` or `managed`).

  - `resource: RBACOrganizationPermissionResource or RBACConnectorToolPermissionResource or RBACConnectorScopePermissionResource or 2 more`

    What the permission applies to.

    A tagged union: `type` names the kind of resource and determines which
    identifier fields are present.

    - `RBACOrganizationPermissionResource object`

      - `type: "organization"`

        Kind of resource the permission applies to.

        default: organization

      - `organization_id: string`

        UUID of the organization the permission applies to.

    - `RBACConnectorToolPermissionResource object`

      - `type: "connector_tool"`

        Kind of resource the permission applies to.

        default: connector_tool

      - `connector_id: string`

        ID of the connector the permission applies to.

      - `tool_name: string`

        Published name of the connector tool the permission applies to.

        When the published name contains characters outside `[a-zA-Z0-9_-]` (or
        collides with a reserved form), it is server-encoded into a stable
        `{prefix}_{32-hex}` form — a shortened readable prefix of the name plus
        a hash — from which the published name is not recoverable.

    - `RBACConnectorScopePermissionResource object`

      - `type: "connector_scope"`

        Kind of resource the permission applies to.

        default: connector_scope

      - `connector_id: string`

        ID of the connector the permission applies to.

      - `scope: string`

        OAuth scope the permission names — the role may receive this scope when
        tokens are minted for the connector.

        Subject to the same encoding rule as `tool_name`: a scope containing
        characters outside `[a-zA-Z0-9_-]` (or colliding with a reserved form)
        appears server-encoded in a stable `{prefix}_{32-hex}` form. OAuth
        scopes routinely contain `:` and `/`, so most appear encoded.

    - `RBACConnectorPermissionResource object`

      - `type: "connector"`

        Kind of resource the permission applies to.

        default: connector

      - `connector_id: string`

        ID of the connector the permission applies to.

    - `RBACAllConnectorsPermissionResource object`

      - `type: "all_connectors"`

        Kind of resource the permission applies to.

        default: all_connectors

- `has_more: boolean`

  Indicates whether there are more results beyond this page.

- `next_page: string or null`

  Opaque cursor for the next page. Pass as the `page` parameter on the next
  request.

## Errors

Any method can also return the general [HTTP errors](https://platform.claude.com/docs/en/api/errors?sdk=http).

Each code below is the value of `error.details.error_code` in the response body.

- `organization_type_not_supported` (HTTP status 400)

  The endpoint does not support the organization's type. Each endpoint's description says which organization types it supports.

- `parent_organization_required` (HTTP status 400)

  The endpoint serves only organizations that belong to a parent organization, and this organization belongs to none.

- `rbac_role_not_found` (HTTP status 404)

  No RBAC Role with this ID was found.

## Example

```bash
curl https://api.anthropic.com/v1/organizations/rbac_roles/$RBAC_ROLE_ID/permissions \
    -H 'anthropic-version: 2026-10-21' \
    -H "Authorization: Bearer $ANTHROPIC_API_KEY"
```

### Response (200)

```json
{
  "data": [
    {
      "action": "use",
      "resource": {
        "organization_id": "3c4f5e6d-7a8b-49c0-9d1e-2f3a4b5c6d7e",
        "type": "organization"
      },
      "type": "rbac_role_permission"
    }
  ],
  "has_more": true,
  "next_page": "eyJjdXJzb3IiOiAicmJhY19yb2xlXzAxIn0"
}
```