---
title: List RBAC Roles
url: https://platform.claude.com/docs/en/api/organization/rbac_roles/list
---

# List RBAC Roles

**GET** `/v1/organizations/rbac_roles`

List RBAC Roles in the organization.

The RBAC Roles API is available to Claude Enterprise organizations only.

## Query parameters

- `limit: optional number`

  Number of items to return per page.

  Defaults to `20`. Ranges from `1` to `1000`.

  default: 20, minimum: 1, maximum: 1000

- `page: optional string`

  Optionally set to the `next_page` token from the previous response.

## Headers

- `"anthropic-version": optional string`

  The version of the Claude API you want to use.

  Read more about versioning and our version history [here](https://platform.claude.com/docs/en/api/versioning?sdk=http).

## Returns

- `data: array of RBACRole`

  - `type: "rbac_role"`

    Object type.

    For RBAC Roles, this is always `"rbac_role"`.

    default: rbac_role

  - `id: string`

    ID of the RBAC Role.

  - `created_at: string`

    RFC 3339 datetime string indicating when the RBAC Role was created.

    format: date-time

  - `display_name: string`

    Name of the RBAC Role. For a built-in role, this is Anthropic's name for the access that the role grants. Anthropic may change this name, so to keep a lasting reference to a role, store its `id`.

  - `source: RBACRoleSource`

    Whether the RBAC Role is built-in or custom. More values of `type` may be added, so do not treat every role that is not `built_in` as `custom`.

    - `RBACRoleSourceBuiltIn object`

      - `type: "built_in"`

        Anthropic provisions the RBAC Role, and the organization's administrators cannot change or delete it.

        default: built_in

    - `RBACRoleSourceCustom object`

      - `type: "custom"`

        The organization's administrators can change and delete the RBAC Role.

        default: custom

  - `updated_at: string`

    RFC 3339 datetime string indicating when the RBAC Role was last updated.

    format: date-time

- `has_more: boolean`

  Indicates whether there are more results beyond this page.

- `next_page: string or null`

  Opaque cursor for the next page. Pass as the `page` parameter on the next
  request.

## Errors

Any method can also return the general [HTTP errors](https://platform.claude.com/docs/en/api/errors?sdk=http).

Each code below is the value of `error.details.error_code` in the response body.

- `organization_type_not_supported` (HTTP status 400)

  The endpoint does not support the organization's type. Each endpoint's description says which organization types it supports.

- `parent_organization_required` (HTTP status 400)

  The endpoint serves only organizations that belong to a parent organization, and this organization belongs to none.

## Example

```bash
curl https://api.anthropic.com/v1/organizations/rbac_roles \
    -H 'anthropic-version: 2026-10-21' \
    -H "Authorization: Bearer $ANTHROPIC_API_KEY"
```

### Response (200)

```json
{
  "data": [
    {
      "id": "rbac_role_016J8xVtKpDq3Wy9ZmN2hR4s",
      "created_at": "2024-10-30T23:58:27.427722Z",
      "display_name": "Project Editor",
      "source": {
        "type": "built_in"
      },
      "type": "rbac_role",
      "updated_at": "2024-10-30T23:58:27.427722Z"
    }
  ],
  "has_more": true,
  "next_page": "eyJjdXJzb3IiOiAicmJhY19yb2xlXzAxIn0"
}
```