---
title: List Service Account Workspace Members
url: https://platform.claude.com/docs/en/api/organization/workspaces/service_accounts/list
---

# List Service Account Workspace Members

**GET** `/v1/organizations/workspaces/{workspace_id}/service_accounts`

**Requires an OAuth access token with the `org:admin` scope**, from `ant auth login --scope org:admin` or a workload identity federation rule; Admin API keys are not accepted. See [Manage WIF with the Admin API](https://platform.claude.com/docs/en/manage-claude/wif-admin-api?sdk=http).

List the service accounts that are members of a workspace.

Each entry includes the service account's `workspace_role`. Use `limit`
and the `next_page` cursor to paginate. Archived workspaces return 400;
use `GET /service_accounts/{id}/workspaces` to audit memberships of an
archived workspace. The implicit default-workspace membership is not
included in this list. Memberships of archived service accounts are
omitted from the results.

## Path parameters

- `workspace_id: string`

  ID of the workspace.

## Query parameters

- `limit: optional number`

  Number of results per page.

  default: 20, minimum: 1, maximum: 100

- `page: optional string`

  Opaque cursor from a previous response's `next_page`.

## Headers

- `"anthropic-version": optional string`

  The version of the Claude API you want to use.

  Read more about versioning and our version history [here](https://platform.claude.com/docs/en/api/versioning?sdk=http).

## Returns

- `data: array of ServiceAccountWorkspaceMember`

  - `type: "service_account_workspace_member"`

    default: service_account_workspace_member

  - `created_by_actor_id: string or null`

    Tagged ID (`user_...`/`svac_...`) of the actor who created this membership.

  - `implicit: boolean or null`

    True when this is the implicit default-workspace membership every service account has when no explicit membership exists. Implicit memberships have role `workspace_user` and cannot be removed.

  - `service_account_id: string`

    Tagged service account ID (`svac_...`).

  - `workspace_id: string`

    Tagged workspace ID (`wrkspc_...`).

  - `workspace_role: WorkspaceRole`

    Role of the service account in this workspace. Service accounts cannot hold the `workspace_billing` role.

    - `"workspace_admin"`

    - `"workspace_billing"`

    - `"workspace_developer"`

    - `"workspace_restricted_developer"`

    - `"workspace_user"`

- `next_page: string or null`

  Opaque cursor for the next page, or null if no more results.

## Example

```bash
curl https://api.anthropic.com/v1/organizations/workspaces/$WORKSPACE_ID/service_accounts \
    -H 'anthropic-version: 2026-10-21' \
    -H "Authorization: Bearer $ANTHROPIC_API_KEY"
```

### Response (200)

```json
{
  "data": [
    {
      "created_by_actor_id": "created_by_actor_id",
      "implicit": true,
      "service_account_id": "service_account_id",
      "type": "service_account_workspace_member",
      "workspace_id": "workspace_id",
      "workspace_role": "workspace_admin"
    }
  ],
  "next_page": "next_page"
}
```