---
title: List Service Accounts
url: https://platform.claude.com/docs/en/api/organization/service_accounts/list
---

# List Service Accounts

**GET** `/v1/organizations/service_accounts`

**Requires an OAuth access token with the `org:admin` scope**, from `ant auth login --scope org:admin` or a workload identity federation rule; Admin API keys are not accepted. See [Manage WIF with the Admin API](https://platform.claude.com/docs/en/manage-claude/wif-admin-api?sdk=http).

List service accounts in the caller's organization.

Results are ordered by creation time, newest first. Use `limit` and the
`next_page` cursor to paginate; set `include_archived=true` to include
archived service accounts.

## Query parameters

- `include_archived: optional boolean`

  Include archived resources. Defaults to false.

  default: false

- `limit: optional number`

  Number of results per page.

  default: 20, minimum: 1, maximum: 100

- `page: optional string`

  Opaque cursor from a previous response's `next_page`.

## Headers

- `"anthropic-version": optional string`

  The version of the Claude API you want to use.

  Read more about versioning and our version history [here](https://platform.claude.com/docs/en/api/versioning?sdk=http).

## Returns

- `data: array of ServiceAccount`

  - `type: "service_account"`

    default: service_account

  - `id: string`

    Tagged ID of the service account.

  - `archived_at: string or null`

    If set, this service account is archived.

    format: date-time

  - `archived_by_actor_id: string or null`

    Tagged ID (`user_`/`svac_`) of the actor that archived this service account.

  - `created_at: string`

    When this service account was created.

    format: date-time

  - `created_by_actor_id: string or null`

    Tagged ID (`user_`/`svac_`) of the actor that created this service account.

  - `description: string or null`

    Optional free-text description.

  - `name: string`

    Admin-chosen slug identifier.

  - `organization_role: "admin" or "developer"`

    Org-level role. A token with `org:admin` scope can do only what the service account's roles allow. Rules granting `org:admin` are managed in the Console.

    - `"admin"`

    - `"developer"`

  - `updated_at: string`

    When this service account was last updated.

    format: date-time

  - `updated_by_actor_id: string or null`

    Tagged ID (`user_`/`svac_`) of the actor that last updated this service account.

- `next_page: string or null`

  Opaque cursor for the next page, or null if no more results.

## Example

```bash
curl https://api.anthropic.com/v1/organizations/service_accounts \
    -H 'anthropic-version: 2026-10-21' \
    -H "Authorization: Bearer $ANTHROPIC_API_KEY"
```

### Response (200)

```json
{
  "data": [
    {
      "id": "svac_01SDCCSbTxrXDpWc1phhtcfK",
      "archived_at": "2019-12-27T18:11:19.117Z",
      "archived_by_actor_id": "archived_by_actor_id",
      "created_at": "2024-10-30T23:58:27.427722Z",
      "created_by_actor_id": "created_by_actor_id",
      "description": "description",
      "name": "ci-deploy-bot",
      "organization_role": "admin",
      "type": "service_account",
      "updated_at": "2024-10-30T23:58:27.427722Z",
      "updated_by_actor_id": "updated_by_actor_id"
    }
  ],
  "next_page": "next_page"
}
```