---
title: List Spend Limit Increase Requests
url: https://platform.claude.com/docs/en/api/organization/spend_limits/increase_requests/list
---

# List Spend Limit Increase Requests

**GET** `/v1/organizations/spend_limit_increase_requests`

List spend limit increase requests, most recent first.

Pending requests include a live `spend_summary` for the requester.
Requests whose requester is no longer a member are excluded.

## Query parameters

- `"actor_ids[]": optional array of string`

  Filter by requester, as `user_...` tagged IDs.

- `limit: optional number`

  default: 20, minimum: 1, maximum: 1000

- `page: optional string`

  Opaque cursor from a previous response's `next_page`.

- `"status[]": optional array of SpendLimitIncreaseRequestStatus`

  Filter by status. Omit to return all.

  - `"approved"`

  - `"denied"`

  - `"pending"`

## Headers

- `"anthropic-version": optional string`

  The version of the Claude API you want to use.

  Read more about versioning and our version history [here](https://platform.claude.com/docs/en/api/versioning?sdk=http).

## Returns

- `data: array of SpendLimitIncreaseRequest`

  - `type: "spend_limit_increase_request"`

    default: spend_limit_increase_request

  - `id: string`

  - `actor: SpendLimitIncreaseRequestActor`

    Who submitted the increase request.

    - `SpendLimitUserActor object`

      A user within the organization. `name` and `email_address` are
      null when the underlying account is unavailable or has been deleted;
      `deleted` is true only for deleted accounts.

      - `type: "user_actor"`

        Actor type. Always `user_actor`.

        default: user_actor

      - `deleted: boolean`

        True only when the underlying account has been deleted.

        default: false

      - `email_address: string or null`

        The user's email address. Null when the account is unavailable or has been deleted.

      - `name: string or null`

        The user's current display name. Null when the account is unavailable, has been deleted, or has no name set.

      - `user_id: string`

        Tagged ID of the user.

    - `SpendLimitScopedAPIKeyActor object`

      A scoped Admin API key acting on behalf of the organization.

      - `type: "scoped_api_key_actor"`

        default: scoped_api_key_actor

      - `scoped_api_key_id: string`

  - `created_at: string`

    format: date-time

  - `period: SpendLimitPeriod`

    - `"daily"`

    - `"monthly"`

    - `"weekly"`

  - `resolution: SpendLimitIncreaseRequestResolution or null`

    How the request was resolved, or `null` while it is pending.

    - `SpendLimitIncreaseRequestDecisionResolution object`

      The request was resolved in some way other than automatic approval: an
      approve or deny call to this API, an admin's action in claude.ai, or an
      action by Anthropic.

      - `type: "decision"`

        Always `decision` for this variant.

        default: decision

    - `SpendLimitIncreaseRequestAutoApprovalResolution object`

      The request was approved automatically under the organization's
      auto-approval setting. The member's per-user limit for the request's
      `period` was raised by a fixed amount for the rest of that period. While
      the raise is in place, that limit's `auto_raise` field says when it
      expires.

      - `type: "auto_approval"`

        Always `auto_approval` for this variant.

        default: auto_approval

      - `amount: string`

        The per-user limit the approval set, as a non-negative integer decimal string in the minor unit of `currency`.

      - `currency: string`

        ISO 4217 code of the currency of `amount` and `increase_amount`.

      - `increase_amount: string`

        What the approval added to the limit that stopped the member, as a non-negative integer decimal string in the minor unit of `currency`.

  - `resolved_at: string or null`

    format: date-time

  - `resolved_by: SpendLimitIncreaseRequestResolvedBy or null`

    Who approved or denied the increase request.

    - `SpendLimitUserActor object`

      A user within the organization. `name` and `email_address` are
      null when the underlying account is unavailable or has been deleted;
      `deleted` is true only for deleted accounts.

    - `SpendLimitScopedAPIKeyActor object`

      A scoped Admin API key acting on behalf of the organization.

  - `spend_summary: SpendSummary or null`

    Per-member effective-limit report row (`GET /spend_limits/effective`).

    - `actor: SpendLimitUserActor or SpendLimitScopedAPIKeyActor`

      - `SpendLimitUserActor object`

        A user within the organization. `name` and `email_address` are
        null when the underlying account is unavailable or has been deleted;
        `deleted` is true only for deleted accounts.

      - `SpendLimitScopedAPIKeyActor object`

        A scoped Admin API key acting on behalf of the organization.

    - `amount: string or null`

      Effective limit amount as a non-negative integer decimal string in the minor unit of `currency` (cents for USD). `null` means no limit applies for this row's `period` — each period resolves independently, so another period may still cap this member.

    - `auto_raise: SpendLimitAutoRaise or null`

      The `auto_raise` of the limit that `spend_limit_id` identifies: `null` unless `source` is the member's own per-user limit (type `user`) and that limit has an automatic raise.

      - `expires_at: string`

        RFC 3339 datetime at which the raise expires: the start of the limit's next period. The limit keeps the raised amount until Anthropic reverts it some time later, so this can be in the past.

        format: date-time

      - `reverts_to: SpendLimitAutoRaiseRevertsTo`

        What the revert does: restore the member's earlier per-user amount, or remove this limit so an inherited one applies again.

        - `SpendLimitAutoRaiseRevertsToAmount object`

          The member had a per-user limit before the raise. The revert restores
          this amount.

          - `type: "amount"`

            Always `amount` for this variant.

            default: amount

          - `amount: string`

            The per-user limit the member had before the raise, as a non-negative integer decimal string in the minor unit of the limit's `currency`.

        - `SpendLimitAutoRaiseRevertsToInherited object`

          The member had no per-user limit for this period before the raise. The
          revert removes this limit, and any inherited limit applies again.

          - `type: "inherited"`

            Always `inherited` for this variant.

            default: inherited

      - `spend_limit_increase_request_id: string`

        Tagged ID (`slir_...`) of the spend-limit increase request whose automatic approval set this limit.

    - `currency: string`

      ISO 4217 code of the organization's billing currency; the unit for `amount` and `period_to_date_spend`.

    - `period: SpendLimitPeriod`

      Period this row's effective limit and spend are reported for.

    - `period_to_date_spend: string`

      The member's spend so far in the current period, as a non-negative decimal string in the minor unit of `currency` (cents for USD). May carry fractional minor units up to three decimal places (e.g. `"12050.5"`) — metered usage is not rounded to whole cents. Reads as `"0"` when the spend reading is temporarily unavailable.

    - `scope: SpendLimitUserScope or SpendLimitSeatTierScope or SpendLimitRBACGroupScope or 4 more`

      - `SpendLimitUserScope object`

        Scope selecting a single member of the organization.

        - `type: "user"`

          Scope type. Always `user` for this scope.

          default: user

        - `user_id: string`

          Tagged ID of the member the spend limit applies to.

      - `SpendLimitSeatTierScope object`

        - `type: "seat_tier"`

          default: seat_tier

        - `seat_tier: string`

      - `SpendLimitRBACGroupScope object`

        - `type: "rbac_group"`

          default: rbac_group

        - `rbac_group_id: string`

      - `SpendLimitOrganizationServiceScope object`

        - `type: "organization_service"`

          default: organization_service

        - `service: string`

      - `SpendLimitOrganizationScope object`

        - `type: "organization"`

          default: organization

      - `SpendLimitWorkspaceScope object`

        Scope selecting one workspace of a Claude Console organization.

        - `type: "workspace"`

          Scope type. Always `workspace` for this scope.

          default: workspace

        - `workspace_id: string`

          Tagged ID of the workspace the spend limit applies to.

      - `SpendLimitUsageTierScope object`

        Scope of the monthly spend cap Anthropic sets for a Claude Console
        organization from its usage tier, or a higher cap Anthropic granted the
        organization. Read-only; its `created_at` and `updated_at` are the
        organization's creation time, so `amount` can change while `updated_at` stays
        the same.

        - `type: "usage_tier"`

          Scope type. Always `usage_tier` for this scope.

          default: usage_tier

    - `source: SpendLimitUserScope or SpendLimitSeatTierScope or SpendLimitRBACGroupScope or 4 more`

      - `SpendLimitUserScope object`

        Scope selecting a single member of the organization.

      - `SpendLimitSeatTierScope object`

      - `SpendLimitRBACGroupScope object`

      - `SpendLimitOrganizationServiceScope object`

      - `SpendLimitOrganizationScope object`

      - `SpendLimitWorkspaceScope object`

        Scope selecting one workspace of a Claude Console organization.

      - `SpendLimitUsageTierScope object`

        Scope of the monthly spend cap Anthropic sets for a Claude Console
        organization from its usage tier, or a higher cap Anthropic granted the
        organization. Read-only; its `created_at` and `updated_at` are the
        organization's creation time, so `amount` can change while `updated_at` stays
        the same.

    - `spend_limit_id: string`

  - `status: SpendLimitIncreaseRequestStatus`

    - `"approved"`

    - `"denied"`

    - `"pending"`

- `next_page: string or null`

## Example

```bash
curl https://api.anthropic.com/v1/organizations/spend_limit_increase_requests \
    -H 'anthropic-version: 2026-10-21' \
    -H "Authorization: Bearer $ANTHROPIC_API_KEY"
```

### Response (200)

```json
{
  "data": [
    {
      "id": "id",
      "actor": {
        "deleted": true,
        "email_address": "email_address",
        "name": "name",
        "type": "user_actor",
        "user_id": "user_01WxYzAbCdEfGhJkMnPqRsTu"
      },
      "created_at": "2019-12-27T18:11:19.117Z",
      "period": "daily",
      "resolution": {
        "type": "decision"
      },
      "resolved_at": "2019-12-27T18:11:19.117Z",
      "resolved_by": {
        "deleted": true,
        "email_address": "email_address",
        "name": "name",
        "type": "user_actor",
        "user_id": "user_01WxYzAbCdEfGhJkMnPqRsTu"
      },
      "spend_summary": {
        "actor": {
          "deleted": true,
          "email_address": "email_address",
          "name": "name",
          "type": "user_actor",
          "user_id": "user_01WxYzAbCdEfGhJkMnPqRsTu"
        },
        "amount": "50000",
        "auto_raise": {
          "expires_at": "2019-12-27T18:11:19.117Z",
          "reverts_to": {
            "amount": "50000",
            "type": "amount"
          },
          "spend_limit_increase_request_id": "spend_limit_increase_request_id"
        },
        "currency": "USD",
        "period": "daily",
        "period_to_date_spend": "12050.5",
        "scope": {
          "type": "user",
          "user_id": "user_01WxYzAbCdEfGhJkMnPqRsTu"
        },
        "source": {
          "type": "user",
          "user_id": "user_01WxYzAbCdEfGhJkMnPqRsTu"
        },
        "spend_limit_id": "spend_limit_id"
      },
      "status": "approved",
      "type": "spend_limit_increase_request"
    }
  ],
  "next_page": "next_page"
}
```