---
title: List Telemetry Destination Workspaces
url: https://platform.claude.com/docs/en/api/organization/telemetry_destinations/workspaces/list
---

# List Telemetry Destination Workspaces

**GET** `/v1/organizations/telemetry_destinations/{destination_id}/workspaces`

List the workspaces on a destination's workspace list, newest entry first.

A destination whose `workspaces.type` is `all` doesn't have a list, so its page is empty. The list includes archived workspaces.

See the [OpenTelemetry export guide](https://platform.claude.com/docs/en/manage-claude/opentelemetry/api?sdk=http#choose-workspaces-for-a-destination) to learn more about choosing the workspaces of a destination.

## Path parameters

- `destination_id: string`

  ID of the destination (`tdst_...`).

## Query parameters

- `limit: optional number`

  Number of entries to return per page, between 1 and 1,000. Defaults to 20.

  format: int32

- `page: optional string`

  Opaque cursor from a previous response's `next_page`. Leave it out to get the first page.

## Headers

- `"anthropic-version": optional string`

  The version of the Claude API you want to use.

  Read more about versioning and our version history [here](https://platform.claude.com/docs/en/api/versioning?sdk=http).

## Returns

- `data: array of TelemetryDestinationWorkspace`

  Entries on this page, newest first.

  - `type: "telemetry_destination_workspace"`

  - `created_at: string`

    Time the workspace was added to the list.

    format: date-time

  - `telemetry_destination_id: string`

    ID of the telemetry destination (`tdst_...`).

  - `workspace_id: string`

    ID of the workspace (`wrkspc_...`).

- `next_page: string or null`

  Cursor for the next page. Null on the last page.

## Example

```bash
curl https://api.anthropic.com/v1/organizations/telemetry_destinations/$DESTINATION_ID/workspaces \
    -H 'anthropic-version: 2026-10-21' \
    -H "Authorization: Bearer $ANTHROPIC_API_KEY"
```

### Response (200)

```json
{
  "data": [
    {
      "created_at": "2019-12-27T18:11:19.117Z",
      "telemetry_destination_id": "telemetry_destination_id",
      "type": "telemetry_destination_workspace",
      "workspace_id": "workspace_id"
    }
  ],
  "next_page": "next_page"
}
```

## Example (Claude Platform on AWS)

```bash
curl https://aws-external-anthropic.$AWS_REGION.api.aws/v1/organizations/telemetry_destinations/$DESTINATION_ID/workspaces \
    -H 'anthropic-version: 2026-10-21' \
    --aws-sigv4 "aws:amz:$AWS_REGION:aws-external-anthropic" \
    --user "$AWS_ACCESS_KEY_ID:$AWS_SECRET_ACCESS_KEY" \
    -H "x-amz-security-token: $AWS_SESSION_TOKEN" \
    -H "anthropic-workspace-id: $ANTHROPIC_AWS_WORKSPACE_ID"
```

## Example (Google Cloud, Anthropic managed)

```bash
curl https://claude.googleapis.com/v1/projects/$ANTHROPIC_GOOGLE_CLOUD_PROJECT/locations/global/claudeOrganization/invoke/v1/organizations/telemetry_destinations/$DESTINATION_ID/workspaces \
    -H 'anthropic-version: 2026-10-21' \
    -H "Authorization: Bearer $(gcloud auth application-default print-access-token)"
```