---
title: List Telemetry Destinations
url: https://platform.claude.com/docs/en/api/organization/telemetry_destinations/list
---

# List Telemetry Destinations

**GET** `/v1/organizations/telemetry_destinations`

List the organization's destinations, newest first, optionally only those that cover given workspaces.

See the [OpenTelemetry export guide](https://platform.claude.com/docs/en/manage-claude/opentelemetry/api?sdk=http) to learn more about destinations.

## Query parameters

- `limit: optional number`

  Number of destinations to return per page, between 1 and 1,000. Defaults to 20.

  format: int32

- `page: optional string`

  Opaque cursor from a previous response's `next_page`. Leave it out to get the first page.

- `"workspace_ids[]": optional array of string`

  Return only the destinations that cover at least one of these workspaces (`wrkspc_...`).

  Send at most 100 IDs, as `workspace_ids[]`. A destination covers a workspace when its `workspaces.type` is `all`, when its `include` list has the workspace, or when its `exclude` list doesn't have it. Destinations in either state can match. An ID that isn't the ID of one of the organization's workspaces doesn't match any destination, not even one whose type is `all`.

## Headers

- `"anthropic-version": optional string`

  The version of the Claude API you want to use.

  Read more about versioning and our version history [here](https://platform.claude.com/docs/en/api/versioning?sdk=http).

## Returns

- `data: array of TelemetryDestination`

  Destinations on this page, newest first.

  - `type: "telemetry_destination"`

  - `id: string`

    The unique ID of the destination (`tdst_...`).

  - `created_at: string`

    Time the destination was created.

    format: date-time

  - `delivery_health: TelemetryDestinationDeliveryHealth`

    The most recent delivery results for this destination.

    - `traces: TelemetryDestinationSignalDeliveryHealth`

      The most recent results of the deliveries of spans to this destination.

      - `last_error: string or null`

        A message that describes the most recent failed delivery to the destination, or `null` if no delivery has failed yet.

        Examples are `temporary DNS failure`, `TLS failure`, `timeout`, `connection failure`, `invalid address`, `HTTP error (status 503)`, and `redirect (status 301)`. The message is `invalid address` both for a hostname that doesn't exist and for an address that isn't publicly routable. It never contains the endpoint's response body, a header value, a network address, or TLS details.

        `last_error` and `last_error_at` always change together. A later successful delivery doesn't clear them. If `last_success_at` is later than `last_error_at`, a delivery has succeeded since this failure.

        See the [OpenTelemetry export guide](https://platform.claude.com/docs/en/manage-claude/opentelemetry/api?sdk=http#delivery-errors) to learn the likely cause of each error.

      - `last_error_at: string or null`

        Time of the failure that `last_error` describes. Changes together with `last_error`. Null until a delivery first fails.

        format: date-time

      - `last_success_at: string or null`

        Time of the most recent successful delivery to the destination, or `null` if no delivery has succeeded yet.

        format: date-time

  - `display_name: string or null`

    Human-readable name for the destination. Null when none was set.

  - `endpoint_url: string`

    The base URL of the destination's OTLP/HTTP endpoint, exactly as registered.

    The API appends the per-signal path, such as `/v1/traces`, on delivery, unless `traces.endpoint_url` is set.

  - `header_names: array of string`

    Names of the registered request headers. Header values are write-only and are never returned.

  - `state: TelemetryDestinationState`

    Whether the destination receives deliveries.

    - `TelemetryDestinationStateEnabled object`

      The telemetry destination receives the spans of the workspaces that it covers.

      - `type: "enabled"`

    - `TelemetryDestinationStateDisabled object`

      The API doesn't deliver anything to the telemetry destination.

      Spans produced while it is disabled aren't delivered later.

      - `type: "disabled"`

      - `reason: TelemetryDestinationDisabledReason`

        Whether a caller or the API disabled the destination and, when the API did, why. Read-only.

        - `TelemetryDestinationDisabledReasonCaller object`

          A caller disabled the destination with an update that set `state` to `disabled`.

          - `type: "caller"`

        - `TelemetryDestinationDisabledReasonSustainedFailure object`

          The API disabled the destination because deliveries to it failed, with no successful delivery in between, for longer than a threshold that Anthropic configures and that is not part of this contract. The reason is `invalid_address` instead when the most recent failed delivery failed with an invalid address.

          - `type: "sustained_failure"`

        - `TelemetryDestinationDisabledReasonInvalidAddress object`

          The API disabled the destination because deliveries to it failed for longer than the same threshold as for `sustained_failure`, and the most recent failed delivery failed with an invalid address: the DNS answer says that the endpoint's hostname doesn't exist or doesn't have an address, or the address that the API would connect to isn't publicly routable or is reserved, for example a loopback, link-local, private-network, or cloud-metadata address. The API doesn't connect to such an address, and retries the delivery a bounded number of times as it does after a timeout. A timeout or a server failure of the DNS lookup is a temporary DNS failure instead, not an invalid address.

          - `type: "invalid_address"`

        - `TelemetryDestinationDisabledReasonRedirect object`

          The API disabled the destination because the endpoint answered a delivery with a 3xx status. Redirects are never followed, and one such answer disables the destination at once.

          - `type: "redirect"`

  - `traces: TelemetryDestinationTraces`

    The destination's settings for the traces it receives.

    - `content_mode: TelemetryDestinationContentMode`

      What the exported spans contain.

      - `"metadata_only"`

        The spans contain identifiers, timing, status, token counts, and similar metadata. They don't contain prompt text, completion text, or tool inputs and outputs.

      - `"content"`

        The spans contain the same metadata as `metadata_only`, plus message and tool content.

        An organization with a data-handling restriction, such as under HIPAA, can't choose this mode. The API exports only metadata for such an organization, even to a destination that already has `content`.

    - `enabled: boolean`

      Whether the destination receives traces. A destination whose `enabled` is false keeps its other settings.

    - `endpoint_url: string or null`

      The full URL that the API posts traces to, exactly as registered, or `null` if the destination doesn't have one.

      When it is `null`, the API posts traces to the destination's `endpoint_url` with `/v1/traces` appended.

    - `max_content_bytes: number or null`

      The most bytes of content that one exported span can contain, or `null` if only the API's maximum applies.

      Content means model prompts and responses, and tool inputs and outputs. The API shortens longer content to this size before it delivers the span. A destination whose `content_mode` is `metadata_only` keeps this value. It applies once `content_mode` is `content`.

      format: int32

  - `updated_at: string`

    Time of the last change to the destination's configuration or state. Changes to `delivery_health` don't change it.

    An update that sets a header value always changes it, even when the value is the same as before. Adding or removing a single workspace on the destination's list doesn't change it. An update that changes the list does.

    format: date-time

  - `workspaces: TelemetryDestinationWorkspaces`

    Which of the organization's workspaces the destination covers.

    - `TelemetryDestinationWorkspacesAll object`

      The destination covers every workspace of the organization, including the default workspace, archived workspaces, and workspaces created later. It doesn't have a list.

      - `type: "all"`

    - `TelemetryDestinationWorkspacesInclude object`

      The destination covers the workspaces on its list, and no others.

      - `type: "include"`

    - `TelemetryDestinationWorkspacesExclude object`

      The destination covers every workspace of the organization except the workspaces on its list. A workspace created later is covered until it is added to the list.

      - `type: "exclude"`

- `next_page: string or null`

  Cursor for the next page. Null on the last page.

## Example

```bash
curl https://api.anthropic.com/v1/organizations/telemetry_destinations \
    -H 'anthropic-version: 2026-10-21' \
    -H "Authorization: Bearer $ANTHROPIC_API_KEY"
```

### Response (200)

```json
{
  "data": [
    {
      "id": "id",
      "created_at": "2019-12-27T18:11:19.117Z",
      "delivery_health": {
        "traces": {
          "last_error": "last_error",
          "last_error_at": "2019-12-27T18:11:19.117Z",
          "last_success_at": "2019-12-27T18:11:19.117Z"
        }
      },
      "display_name": "display_name",
      "endpoint_url": "endpoint_url",
      "header_names": [
        "string"
      ],
      "state": {
        "type": "enabled"
      },
      "traces": {
        "content_mode": "metadata_only",
        "enabled": true,
        "endpoint_url": "endpoint_url",
        "max_content_bytes": 0
      },
      "type": "telemetry_destination",
      "updated_at": "2019-12-27T18:11:19.117Z",
      "workspaces": {
        "type": "all"
      }
    }
  ],
  "next_page": "next_page"
}
```

## Example (Claude Platform on AWS)

```bash
curl https://aws-external-anthropic.$AWS_REGION.api.aws/v1/organizations/telemetry_destinations \
    -H 'anthropic-version: 2026-10-21' \
    --aws-sigv4 "aws:amz:$AWS_REGION:aws-external-anthropic" \
    --user "$AWS_ACCESS_KEY_ID:$AWS_SECRET_ACCESS_KEY" \
    -H "x-amz-security-token: $AWS_SESSION_TOKEN" \
    -H "anthropic-workspace-id: $ANTHROPIC_AWS_WORKSPACE_ID"
```

## Example (Google Cloud, Anthropic managed)

```bash
curl https://claude.googleapis.com/v1/projects/$ANTHROPIC_GOOGLE_CLOUD_PROJECT/locations/global/claudeOrganization/invoke/v1/organizations/telemetry_destinations \
    -H 'anthropic-version: 2026-10-21' \
    -H "Authorization: Bearer $(gcloud auth application-default print-access-token)"
```