---
title: List User Activity
url: https://platform.claude.com/docs/en/api/organization/analytics/users/list
---

# List User Activity

**GET** `/v1/organizations/analytics/users`

Get per-user activity for a given day, with cursor-based pagination.

Returns activity metrics for each user in the organization, sorted by email
address. Use `group_by[]` for per-RBAC-group aggregates, or `filter[]` to
scope results to specific members, groups, or a chat project. Available
to organizations on a Claude Enterprise plan. Requires an API key with
the `read:analytics` scope.

## Query parameters

- `date: optional string`

  UTC date in YYYY-MM-DD format. The day to get user activity for. Data is typically available with a 1-day lag (varies by query; the error for a too-recent date names the latest available day) and may be revised by a few percent over the following days. No earlier than 2026-01-01.

  format: date

- `ending_date: optional string`

  UTC date in YYYY-MM-DD format. End of the date range (exclusive); only valid with `starting_date`. Data is typically available with a 1-day lag (varies by query; the error for a too-recent date names the latest available day), so this can be at most today — which is also the default when omitted, resolved once when the first page is served and reused for the rest of the pagination sequence. At most 366 days after `starting_date`.

  format: date

- `"filter[]": optional array of string`

  Filters as `dimension:value`, e.g. `filter[]=rbac_group_id:{id}`. Repeat the param for OR within a dimension and across dimensions for AND. Supported dimensions on this endpoint: `project_id`, `rbac_group_id`, `user_id`. Value forms: `project_id` takes a tagged project id (`claude_proj_...`); `rbac_group_id` takes the tagged id (`rbac_group_...`, as emitted in responses and by the spend-limits API) or a bare group UUID, and matches users who held the group at any point during each covered UTC day (time-of-usage attribution); `user_id` takes a tagged user id (`user_...`), as emitted in responses. An unsupported dimension returns 400. At most 100 entries. A `project_id` filter limits each member's row to their claude.ai chat activity in that project and cannot be combined with `group_by[]` or an `rbac_group_id` filter. On these rows, every count in `chat_cowork_unified_metrics.sessions` is 0, because sessions are not measured per project. On any day a member sent a chat message in Chat and Cowork unified, all of that member's project activity for the day is counted in `chat_cowork_unified_metrics.chat` instead of `chat_metrics`.

  maxItems: 100

- `"group_by[]": optional array of AnalyticsUserGroupBy`

  Dimensions to break results out by (e.g. `group_by[]=rbac_group_id`). Supported on this endpoint: `rbac_group_id`. Rows are already per-member, so the one supported grouping aggregates them per RBAC group instead. Grouped rows carry the requested dimension values as additional fields and paginate like ungrouped responses via `next_page`; an unsupported dimension returns 400. `rbac_group_id` attributes a user to every group they held at any point during each covered UTC day, so grouped rows are not an exclusive partition and can sum above org-level totals. At most 100 entries.

  maxItems: 100

- `limit: optional number`

  Number of results per page (1-1000, default 100).

  minimum: 1, maximum: 1000

- `order: optional AnalyticsOrder`

  Sort direction: `asc` or `desc`. Defaults to `asc` for the endpoint's sort column and to `desc` when `order_by` names a metric (a top-N ranking). Applies to `order_by`, or to the endpoint's default sort field when `order_by` is omitted.

  - `"asc"`

  - `"desc"`

- `order_by: optional string`

  Sort field. Supported on this endpoint: `email_address`, `chat_cowork_unified_metrics.chat.message_count`, `chat_cowork_unified_metrics.sessions.action_count`, `chat_cowork_unified_metrics.sessions.artifacts_created_count`, `chat_cowork_unified_metrics.sessions.file_edit_count`, `chat_cowork_unified_metrics.sessions.message_count`, `chat_metrics.distinct_skills_used_count`, `chat_metrics.message_count`, `claude_code_metrics.core_metrics.artifacts_created_count`, `claude_code_metrics.core_metrics.commit_count`, `claude_code_metrics.core_metrics.distinct_session_count`, `claude_code_metrics.core_metrics.lines_of_code.added_count`, `claude_code_metrics.core_metrics.lines_of_code.removed_count`, `claude_code_metrics.core_metrics.pull_request_count`, `cowork_metrics.action_count`, `cowork_metrics.artifacts_created_count`, `cowork_metrics.distinct_connectors_used_count`, `cowork_metrics.distinct_plugins_used_count`, `cowork_metrics.distinct_session_count`, `cowork_metrics.file_edit_count`, `cowork_metrics.message_count`, `design_metrics.distinct_projects_used_count`, `design_metrics.distinct_session_count`, `design_metrics.message_count`, `last_activity_date`, `office_metrics.excel.distinct_session_count`, `office_metrics.excel.message_count`, `office_metrics.outlook.distinct_session_count`, `office_metrics.outlook.message_count`, `office_metrics.powerpoint.distinct_session_count`, `office_metrics.powerpoint.message_count`, `office_metrics.word.distinct_session_count`, `office_metrics.word.message_count`, `web_search_count`. An unsupported value returns 400. The default is `email_address`. Sending it, or `order` without `order_by`, returns 400 if the request also has `group_by[]`. `last_activity_date` can be used only with `starting_date`. The `chat_cowork_unified_metrics` values can be used only where Chat and Cowork unified is available. With a `project_id` filter, the only metrics supported are `chat_metrics.message_count`, `chat_cowork_unified_metrics.chat.message_count`, and `last_activity_date`.

- `page: optional string`

  Opaque cursor from a previous response's `next_page` field.

- `starting_date: optional string`

  UTC date in YYYY-MM-DD format. Start of a date range (inclusive). Enables rollup mode: one row per entity aggregated over the whole range — addable counters are summed across days, and a distinct count is never summed where summing could double-count (a field's range value is recomputed exactly over the window, approximate with typical error under 2%, null, or — for the creation-event counts, whose per-day values cannot overlap — a per-day sum that is itself exact; each field's own description says which). Use either `date` or `starting_date`, not both. Data is typically available with a 1-day lag (varies by query; the error for a too-recent date names the latest available day) and may be revised by a few percent over the following days. No earlier than 2026-01-01.

  format: date

## Headers

- `"anthropic-version": optional string`

  The version of the Claude API you want to use.

  Read more about versioning and our version history [here](https://platform.claude.com/docs/en/api/versioning?sdk=http).

## Returns

- `data: array of AnalyticsUserActivity`

  - `chat_metrics: AnalyticsChatMetrics`

    Claude.ai activity metrics for a single user on a given day.

    - `connectors_used_count: number`

      Number of MCP connector invocations.

    - `distinct_artifacts_created_count: number`

      Number of distinct artifacts created. Exact in date-range mode: a creation belongs to exactly one day, so the per-day counts never overlap and their sum over the window is the exact count of distinct creations in it.

    - `distinct_connectors_used_count: number or null`

      Distinct claude.ai connectors this user used. Excludes calls whose connector could not be identified and all calls from organizations with zero data retention. Approximate (typical error <2%) in date-range mode. Null on aggregated rows where a distinct count cannot be computed.

    - `distinct_conversation_count: number or null`

      Number of distinct conversations the user participated in. Approximate (typical error <2%) in date-range mode. Null on aggregated rows where a distinct count cannot be computed.

    - `distinct_files_uploaded_count: number or null`

      Number of distinct files linked to the user. This includes files they upload and images Claude's tools return while it works, but usually not files Claude delivers to them in Chat. An image or PDF uploaded to a chat while code execution and file creation is on often counts as two files. Long text pasted into Chat usually counts as one file. Approximate (typical error <2%) in date-range mode. Null on aggregated rows where a distinct count cannot be computed.

    - `distinct_projects_created_count: number`

      Number of distinct projects created. Exact in date-range mode: a creation belongs to exactly one day, so the per-day counts never overlap and their sum over the window is the exact count of distinct creations in it.

    - `distinct_projects_used_count: number or null`

      Number of distinct projects used. Approximate (typical error <2%) in date-range mode. Null on aggregated rows where a distinct count cannot be computed.

    - `distinct_shared_artifacts_viewed_count: number or null`

      Number of distinct shared artifacts the user viewed. Approximate (typical error <2%) in date-range mode. Null on aggregated rows where a distinct count cannot be computed.

    - `distinct_skills_used_count: number or null`

      Number of distinct skills used. Approximate (typical error <2%) in date-range mode. Null on aggregated rows where a distinct count cannot be computed.

    - `message_count: number`

      Number of messages sent

    - `shared_conversations_viewed_count: number`

      Number of times the user opened a shared conversation in a project

    - `thinking_message_count: number`

      Number of messages that used extended thinking

  - `claude_apps_tagged_request_count: number or null`

    Number of the user's requests to Claude models that ran under a tag, across all products. A request in a project counts if the project has a tag. Any other request counts if its chat or session has one. A recent day's count can still grow. Null if tags aren't available to the organization, the date range is over 31 days, rows are grouped, the request filters by `rbac_group_id` or `project_id`, or the counts can't be read.

  - `claude_code_metrics: AnalyticsClaudeCodeMetrics`

    Claude Code activity metrics for a single user on a given day.

    - `core_metrics: AnalyticsCoreCodeMetrics`

      Core Claude Code activity metrics for a single user on a given day.

      - `artifacts_created_count: number`

        Number of artifacts created in Claude Code sessions: an artifact counts once, on the day a session first saves it. Counted from 2026-08-17; 0 on earlier days. Exact in date-range mode: a creation belongs to exactly one day, so the per-day counts never overlap and their sum over the window is the exact count of distinct creations in it.

      - `commit_count: number`

        Number of commits made via Claude Code

      - `distinct_session_count: number or null`

        Number of distinct Claude Code sessions. On aggregated rows and in date-range mode: summed per-day distinct counts. A session essentially never spans a UTC day, so the sum is in practice the true distinct count.

      - `lines_of_code: AnalyticsLinesOfCode`

        Lines of code added and removed via Claude Code.

        - `added_count: number`

          Lines of code added

        - `removed_count: number`

          Lines of code removed

      - `pull_request_count: number`

        Number of pull requests created via Claude Code

    - `tool_actions: AnalyticsToolActions`

      Per-tool accepted/rejected counts for Claude Code file modification tools.

      - `edit_tool: AnalyticsToolActionCounts`

        Accepted/rejected counts for a single Claude Code tool type.

        - `accepted_count: number`

          Number of tool proposals accepted

        - `rejected_count: number`

          Number of tool proposals rejected

      - `multi_edit_tool: AnalyticsToolActionCounts`

        Accepted/rejected counts for a single Claude Code tool type.

      - `notebook_edit_tool: AnalyticsToolActionCounts`

        Accepted/rejected counts for a single Claude Code tool type.

      - `write_tool: AnalyticsToolActionCounts`

        Accepted/rejected counts for a single Claude Code tool type.

  - `connector_file_download_count: number or null`

    Number of completed connector file downloads by the user, into any product. File content that a connector takes or returns inside a tool call does not count, which leaves out the Google Drive, Gmail and Microsoft 365 connectors. A transfer on a day when the user had no other activity is not reported. Null if the organization has a customer-managed encryption key, on a row filtered by project, when no covered day was measured, and when the value cannot be read for the request. Counted from 2026-12-14; a date range that starts earlier covers only the days since.

  - `connector_file_upload_count: number or null`

    Number of completed connector file uploads by the user, from any product. File content that a connector takes or returns inside a tool call does not count, which leaves out the Google Drive, Gmail and Microsoft 365 connectors. A transfer on a day when the user had no other activity is not reported. Null if the organization has a customer-managed encryption key, on a row filtered by project, when no covered day was measured, and when the value cannot be read for the request. Counted from 2026-12-14; a date range that starts earlier covers only the days since.

  - `cowork_metrics: AnalyticsCoworkMetrics`

    Cowork activity metrics for a single user on a given day.

    - `action_count: number`

      Number of tool actions completed in Cowork sessions

    - `artifacts_created_count: number`

      Number of artifacts created in Cowork sessions: an artifact counts once, on the day a session first saves it. Counted from 2026-08-17; 0 on earlier days. Exact in date-range mode: a creation belongs to exactly one day, so the per-day counts never overlap and their sum over the window is the exact count of distinct creations in it.

    - `connectors_used_count: number`

      Total number of connector invocations in Cowork sessions

    - `dispatch_turn_count: number`

      Number of Dispatch (background agent) turns completed

    - `distinct_connectors_used_count: number or null`

      Number of distinct connectors used in Cowork sessions. Approximate (typical error <2%) in date-range mode. Null on aggregated rows where a distinct count cannot be computed.

    - `distinct_plugins_used_count: number or null`

      Number of distinct plugins used in Cowork sessions. Null while Cowork plugin-use metrics are not enabled for this organization. Approximate (typical error <2%) in date-range mode. Null on aggregated rows where a distinct count cannot be computed.

    - `distinct_session_count: number or null`

      Number of distinct Cowork sessions. Approximate (typical error <2%) in date-range mode. Null on aggregated rows where a distinct count cannot be computed.

    - `distinct_skills_used_count: number or null`

      Number of distinct skills used in Cowork sessions. Approximate (typical error <2%) in date-range mode. Null on aggregated rows where a distinct count cannot be computed.

    - `edit_tool_count: number or null`

      Number of successful Edit tool calls in Cowork sessions. Null while the file-edit metrics are not enabled for this organization.

    - `file_edit_count: number or null`

      Number of successful file-edit tool calls (Edit, MultiEdit, Write, NotebookEdit) in Cowork sessions. Null, never 0, while the file-edit metrics are not enabled for this organization.

    - `message_count: number`

      Number of messages sent in Cowork sessions

    - `multi_edit_tool_count: number or null`

      Number of successful MultiEdit tool calls in Cowork sessions. Null while the file-edit metrics are not enabled for this organization.

    - `notebook_edit_tool_count: number or null`

      Number of successful NotebookEdit tool calls in Cowork sessions. Null while the file-edit metrics are not enabled for this organization.

    - `plugins_used_count: number or null`

      Total number of plugin invocations in Cowork sessions. Null while Cowork plugin-use metrics are not enabled for this organization.

    - `sessions_with_file_edits_count: number or null`

      Number of distinct Cowork sessions with at least one successful file-edit tool call. Null while the file-edit metrics are not enabled for this organization. Approximate (typical error <2%) in date-range mode. Null on aggregated rows where a distinct count cannot be computed.

    - `skills_used_count: number`

      Total number of skill invocations in Cowork sessions

    - `write_tool_count: number or null`

      Number of successful Write tool calls in Cowork sessions. Null while the file-edit metrics are not enabled for this organization.

  - `design_metrics: AnalyticsDesignMetrics`

    Claude Design activity metrics for a single user on a given day.

    - `distinct_projects_created_count: number`

      Number of distinct Claude Design projects created. Exact in date-range mode: a creation belongs to exactly one day, so the per-day counts never overlap and their sum over the window is the exact count of distinct creations in it.

    - `distinct_projects_used_count: number or null`

      Number of distinct Claude Design projects the user worked in. Approximate (typical error <2%) in date-range mode. Null on aggregated rows where a distinct count cannot be computed.

    - `distinct_session_count: number or null`

      Number of distinct Claude Design sessions. Approximate (typical error <2%) in date-range mode. Null on aggregated rows where a distinct count cannot be computed.

    - `message_count: number`

      Number of messages sent in Claude Design sessions

  - `distinct_user_count: number or null`

    Number of distinct active users represented by this row. Only set for grouped rollups (`group_by[]`); null for per-user rows. In date-range mode, recomputed as an exact distinct count of the group's active members over the requested window, never a sum of per-day values.

  - `office_metrics: AnalyticsOfficeMetrics`

    Office Agent activity metrics for a single user on a given day, broken out by Office product.

    - `excel: AnalyticsOfficeProductMetrics`

      Office Agent activity metrics for a single user on a given day within one Office product.

      - `connectors_used_count: number`

        Number of MCP connector invocations

      - `distinct_connectors_used_count: number or null`

        Number of distinct MCP connectors used. Approximate (typical error <2%) in date-range mode. Null on aggregated rows where a distinct count cannot be computed.

      - `distinct_session_count: number or null`

        Number of distinct Office Agent sessions. Approximate (typical error <2%) in date-range mode. Null on aggregated rows where a distinct count cannot be computed.

      - `distinct_skills_used_count: number or null`

        Number of distinct skills used. Approximate (typical error <2%) in date-range mode. Null on aggregated rows where a distinct count cannot be computed.

      - `message_count: number`

        Number of messages sent

      - `skills_used_count: number`

        Number of skill invocations

    - `outlook: AnalyticsOfficeProductMetrics`

      Office Agent activity metrics for a single user on a given day within one Office product.

    - `powerpoint: AnalyticsOfficeProductMetrics`

      Office Agent activity metrics for a single user on a given day within one Office product.

    - `word: AnalyticsOfficeProductMetrics`

      Office Agent activity metrics for a single user on a given day within one Office product.

  - `science_metrics: AnalyticsScienceMetrics`

    Claude Science activity metrics for a single user on a given day.

    - `delegation_count: number`

      Number of delegations (handoffs to a specialized agent) in Claude Science sessions

    - `distinct_session_count: number or null`

      Number of distinct Claude Science sessions. Approximate (typical error <2%) in date-range mode. Null on aggregated rows where a distinct count cannot be computed.

    - `message_count: number`

      Number of messages sent in Claude Science sessions

    - `remote_compute_job_count: number`

      Number of remote compute jobs launched from Claude Science sessions

    - `skills_used_count: number`

      Total number of skill invocations in Claude Science sessions

  - `user: AnalyticsUser or null`

    The user this row describes. Null on rows aggregated across users.

    - `type: "user"`

      Object type. Always `user`.

      default: user

    - `id: string`

      Tagged user identifier (e.g. `user_...`)

    - `email_address: string`

      Email address of the user

  - `web_search_count: number`

    Number of web searches performed

  - `chat_cowork_unified_metrics: optional AnalyticsChatCoworkUnifiedMetrics or null`

    Activity recorded while the member had Chat and Cowork unified (Cowork's features inside claude.ai chat) turned on, split into `chat` (chat activity) and `sessions` (Cowork activity). Omitted from the response where Chat and Cowork unified is not available.

    - `chat: AnalyticsChatCoworkUnifiedChatMetrics`

      Chat activity recorded while members had Chat and Cowork unified turned
      on.

      - `connectors_used_count: number`

        Same measure as `chat_metrics.connectors_used_count`, for activity recorded while members had Chat and Cowork unified turned on.

      - `distinct_artifacts_created_count: number`

        Same measure as `chat_metrics.distinct_artifacts_created_count`, for activity recorded while members had Chat and Cowork unified turned on. Exact in date-range mode: a creation belongs to exactly one day, so the per-day counts never overlap and their sum over the window is the exact count of distinct creations in it.

      - `distinct_connectors_used_count: number or null`

        Same measure as `chat_metrics.distinct_connectors_used_count`, for activity recorded while members had Chat and Cowork unified turned on. Approximate (typical error <2%) in date-range mode. Null on aggregated rows where a distinct count cannot be computed.

      - `distinct_conversation_count: number or null`

        Number of distinct chat conversations the user participated in while they had Chat and Cowork unified turned on. A chat can be left out on a day when all its messages count in `sessions.message_count`. Approximate (typical error <2%) in date-range mode. Null on aggregated rows where a distinct count cannot be computed.

      - `distinct_files_uploaded_count: number or null`

        Number of distinct files linked to the user while they had Chat and Cowork unified turned on, such as files they upload and images Claude's tools return while it works. Unlike `chat_metrics.distinct_files_uploaded_count`, it often includes files Claude delivers to them in Chat. Long text pasted into Chat usually counts as one file. Approximate (typical error <2%) in date-range mode. Null on aggregated rows where a distinct count cannot be computed.

      - `distinct_projects_created_count: number`

        Same measure as `chat_metrics.distinct_projects_created_count`, for activity recorded while members had Chat and Cowork unified turned on. Exact in date-range mode: a creation belongs to exactly one day, so the per-day counts never overlap and their sum over the window is the exact count of distinct creations in it.

      - `distinct_projects_used_count: number or null`

        Same measure as `chat_metrics.distinct_projects_used_count`, for activity recorded while members had Chat and Cowork unified turned on. Approximate (typical error <2%) in date-range mode. Null on aggregated rows where a distinct count cannot be computed.

      - `distinct_shared_artifacts_viewed_count: number or null`

        Always null: shared-artifact views are not currently measured.

      - `distinct_skills_used_count: number or null`

        Same measure as `chat_metrics.distinct_skills_used_count`, for activity recorded while members had Chat and Cowork unified turned on. Approximate (typical error <2%) in date-range mode. Null on aggregated rows where a distinct count cannot be computed.

      - `message_count: number`

        Number of chat messages sent while members had Chat and Cowork unified
        turned on. A chat can start counting as a Cowork session, for example when
        Claude runs code or edits a file in it. Later messages in that chat can then
        count in `sessions.message_count` instead of here. So don't compare this
        count directly with `chat_metrics.message_count`.

      - `shared_conversations_viewed_count: number`

        Same measure as `chat_metrics.shared_conversations_viewed_count`, for activity recorded while members had Chat and Cowork unified turned on.

      - `thinking_message_count: number`

        Number of chat messages that used extended thinking while members had
        Chat and Cowork unified turned on. It leaves out messages that count in
        `sessions.message_count`, and `sessions` has no thinking count.

    - `sessions: AnalyticsChatCoworkUnifiedSessionsMetrics`

      Cowork session activity recorded while members had Chat and Cowork
      unified turned on.

      - `action_count: number`

        Same measure as `cowork_metrics.action_count`, for activity recorded while members had Chat and Cowork unified turned on.

      - `artifacts_created_count: number`

        Same measure as `cowork_metrics.artifacts_created_count`, for activity recorded while members had Chat and Cowork unified turned on. Exact in date-range mode: a creation belongs to exactly one day, so the per-day counts never overlap and their sum over the window is the exact count of distinct creations in it.

      - `connectors_used_count: number`

        Same measure as `cowork_metrics.connectors_used_count`, for activity recorded while members had Chat and Cowork unified turned on.

      - `dispatch_turn_count: number`

        Same measure as `cowork_metrics.dispatch_turn_count`, for activity recorded while members had Chat and Cowork unified turned on.

      - `distinct_connectors_used_count: number or null`

        Same measure as `cowork_metrics.distinct_connectors_used_count`, for activity recorded while members had Chat and Cowork unified turned on. Approximate (typical error <2%) in date-range mode. Null on aggregated rows where a distinct count cannot be computed.

      - `distinct_plugins_used_count: number or null`

        Same measure as `cowork_metrics.distinct_plugins_used_count`, for activity recorded while members had Chat and Cowork unified turned on. Approximate (typical error <2%) in date-range mode. Null on aggregated rows where a distinct count cannot be computed.

      - `distinct_session_count: number or null`

        Same measure as `cowork_metrics.distinct_session_count`, for activity recorded while members had Chat and Cowork unified turned on. Approximate (typical error <2%) in date-range mode. Null on aggregated rows where a distinct count cannot be computed.

      - `distinct_skills_used_count: number or null`

        Same measure as `cowork_metrics.distinct_skills_used_count`, for activity recorded while members had Chat and Cowork unified turned on. Approximate (typical error <2%) in date-range mode. Null on aggregated rows where a distinct count cannot be computed.

      - `edit_tool_count: number or null`

        Same measure as `cowork_metrics.edit_tool_count`, for activity recorded while members had Chat and Cowork unified turned on.

      - `file_edit_count: number or null`

        Same measure as `cowork_metrics.file_edit_count`, for activity recorded while members had Chat and Cowork unified turned on.

      - `message_count: number`

        Same measure as `cowork_metrics.message_count`, for activity recorded while members had Chat and Cowork unified turned on.

      - `multi_edit_tool_count: number or null`

        Same measure as `cowork_metrics.multi_edit_tool_count`, for activity recorded while members had Chat and Cowork unified turned on. Claude no longer has a multi-edit tool, so expect 0 when not null; each edit is now a separate Edit tool call, counted in `edit_tool_count` and `file_edit_count`.

      - `notebook_edit_tool_count: number or null`

        Same measure as `cowork_metrics.notebook_edit_tool_count`, for activity recorded while members had Chat and Cowork unified turned on.

      - `plugins_used_count: number or null`

        Same measure as `cowork_metrics.plugins_used_count`, for activity recorded while members had Chat and Cowork unified turned on.

      - `sessions_with_file_edits_count: number or null`

        Same measure as `cowork_metrics.sessions_with_file_edits_count`, for activity recorded while members had Chat and Cowork unified turned on. Approximate (typical error <2%) in date-range mode. Null on aggregated rows where a distinct count cannot be computed.

      - `skills_used_count: number`

        Same measure as `cowork_metrics.skills_used_count`, for activity recorded while members had Chat and Cowork unified turned on.

      - `write_tool_count: number or null`

        Same measure as `cowork_metrics.write_tool_count`, for activity recorded while members had Chat and Cowork unified turned on.

  - `claude_tag_metrics: optional AnalyticsClaudeTagMetrics or null`

    Claude Tag activity in Slack by a user who has linked a Claude account. Activity by Slack users who have not linked an account appears only in the `/summaries` Claude Tag counts, so these rows do not add up to those counts. Omitted from the response on deployments that do not offer Claude Tag reporting.

    - `active_day_count: number or null`

      1 on a day the user was active in Claude Tag in Slack, otherwise 0. Summed over the window in date-range mode, so it is the number of active days; on grouped rows, the total of each member's active days. Null when Claude Tag data cannot be read for the request. Otherwise, 0 on a row filtered by project, and null on any other row when no covered day was measured.

    - `active_message_count: number or null`

      Number of the user's Slack messages that made them active: @-mentions, direct messages, group direct message asks, and thread posts Claude answered. Other messages are not counted. Null when Claude Tag data cannot be read for the request. Otherwise, 0 on a row filtered by project, and null on any other row when no covered day was measured.

  - `last_activity_date: optional string or null`

    Most recent UTC day (YYYY-MM-DD) on which the user had any counted activity, within the requested window: equal to the requested `date` in single-day mode, and to the latest active day from `starting_date` (inclusive) to `ending_date` (exclusive) in date-range rollup mode — never a day earlier than the window start. On filtered requests (`filter[]`) only days matching the filter count: with `filter[]=rbac_group_id:{id}` it is the last day the user was active while a member of that group, consistent with the row's other metrics. On grouped (`group_by[]`) rows it is the latest day any member of the group was active (the requested `date` in single-day mode). Omitted from the response while last-activity reporting is not enabled for this organization.

    format: date

  - `rbac_group_id: optional string or null`

    Tagged RBAC group identifier (`rbac_group_...`), matching the spend-limits API spelling. Present only when the request grouped by `rbac_group_id`.

  - `rbac_group_name: optional string or null`

    Resolved RBAC group display name, alongside `rbac_group_id` when name resolution is available. Null if the group has been deleted or its name could not be resolved; `rbac_group_id` remains the stable key.

- `next_page: string or null`

  Opaque cursor for the next page, or null if no more results

## Example

```bash
curl https://api.anthropic.com/v1/organizations/analytics/users \
    -H 'anthropic-version: 2026-10-21' \
    -H "Authorization: Bearer $ANTHROPIC_API_KEY"
```

### Response (200)

```json
{
  "data": [
    {
      "chat_metrics": {
        "connectors_used_count": 0,
        "distinct_artifacts_created_count": 0,
        "distinct_connectors_used_count": 0,
        "distinct_conversation_count": 0,
        "distinct_files_uploaded_count": 0,
        "distinct_projects_created_count": 0,
        "distinct_projects_used_count": 0,
        "distinct_shared_artifacts_viewed_count": 0,
        "distinct_skills_used_count": 0,
        "message_count": 0,
        "shared_conversations_viewed_count": 0,
        "thinking_message_count": 0
      },
      "claude_apps_tagged_request_count": 0,
      "claude_code_metrics": {
        "core_metrics": {
          "artifacts_created_count": 0,
          "commit_count": 0,
          "distinct_session_count": 0,
          "lines_of_code": {
            "added_count": 0,
            "removed_count": 0
          },
          "pull_request_count": 0
        },
        "tool_actions": {
          "edit_tool": {
            "accepted_count": 0,
            "rejected_count": 0
          },
          "multi_edit_tool": {
            "accepted_count": 0,
            "rejected_count": 0
          },
          "notebook_edit_tool": {
            "accepted_count": 0,
            "rejected_count": 0
          },
          "write_tool": {
            "accepted_count": 0,
            "rejected_count": 0
          }
        }
      },
      "connector_file_download_count": 0,
      "connector_file_upload_count": 0,
      "cowork_metrics": {
        "action_count": 0,
        "artifacts_created_count": 0,
        "connectors_used_count": 0,
        "dispatch_turn_count": 0,
        "distinct_connectors_used_count": 0,
        "distinct_plugins_used_count": 0,
        "distinct_session_count": 0,
        "distinct_skills_used_count": 0,
        "edit_tool_count": 0,
        "file_edit_count": 0,
        "message_count": 0,
        "multi_edit_tool_count": 0,
        "notebook_edit_tool_count": 0,
        "plugins_used_count": 0,
        "sessions_with_file_edits_count": 0,
        "skills_used_count": 0,
        "write_tool_count": 0
      },
      "design_metrics": {
        "distinct_projects_created_count": 0,
        "distinct_projects_used_count": 0,
        "distinct_session_count": 0,
        "message_count": 0
      },
      "distinct_user_count": 0,
      "office_metrics": {
        "excel": {
          "connectors_used_count": 0,
          "distinct_connectors_used_count": 0,
          "distinct_session_count": 0,
          "distinct_skills_used_count": 0,
          "message_count": 0,
          "skills_used_count": 0
        },
        "outlook": {
          "connectors_used_count": 0,
          "distinct_connectors_used_count": 0,
          "distinct_session_count": 0,
          "distinct_skills_used_count": 0,
          "message_count": 0,
          "skills_used_count": 0
        },
        "powerpoint": {
          "connectors_used_count": 0,
          "distinct_connectors_used_count": 0,
          "distinct_session_count": 0,
          "distinct_skills_used_count": 0,
          "message_count": 0,
          "skills_used_count": 0
        },
        "word": {
          "connectors_used_count": 0,
          "distinct_connectors_used_count": 0,
          "distinct_session_count": 0,
          "distinct_skills_used_count": 0,
          "message_count": 0,
          "skills_used_count": 0
        }
      },
      "science_metrics": {
        "delegation_count": 0,
        "distinct_session_count": 0,
        "message_count": 0,
        "remote_compute_job_count": 0,
        "skills_used_count": 0
      },
      "user": {
        "id": "id",
        "email_address": "email_address",
        "type": "user"
      },
      "web_search_count": 0,
      "chat_cowork_unified_metrics": {
        "chat": {
          "connectors_used_count": 0,
          "distinct_artifacts_created_count": 0,
          "distinct_connectors_used_count": 0,
          "distinct_conversation_count": 0,
          "distinct_files_uploaded_count": 0,
          "distinct_projects_created_count": 0,
          "distinct_projects_used_count": 0,
          "distinct_shared_artifacts_viewed_count": 0,
          "distinct_skills_used_count": 0,
          "message_count": 0,
          "shared_conversations_viewed_count": 0,
          "thinking_message_count": 0
        },
        "sessions": {
          "action_count": 0,
          "artifacts_created_count": 0,
          "connectors_used_count": 0,
          "dispatch_turn_count": 0,
          "distinct_connectors_used_count": 0,
          "distinct_plugins_used_count": 0,
          "distinct_session_count": 0,
          "distinct_skills_used_count": 0,
          "edit_tool_count": 0,
          "file_edit_count": 0,
          "message_count": 0,
          "multi_edit_tool_count": 0,
          "notebook_edit_tool_count": 0,
          "plugins_used_count": 0,
          "sessions_with_file_edits_count": 0,
          "skills_used_count": 0,
          "write_tool_count": 0
        }
      },
      "claude_tag_metrics": {
        "active_day_count": 0,
        "active_message_count": 0
      },
      "last_activity_date": "2019-12-27",
      "rbac_group_id": "rbac_group_id",
      "rbac_group_name": "rbac_group_name"
    }
  ],
  "next_page": "next_page"
}
```