---
title: List Users
url: https://platform.claude.com/docs/en/api/organization/users/list
---

# List Users

**GET** `/v1/organizations/users`

List the organization's members.

## Query parameters

- `after_id: optional string`

  ID of the object to use as a cursor for pagination. When provided, returns the page of results immediately after this object.

- `before_id: optional string`

  ID of the object to use as a cursor for pagination. When provided, returns the page of results immediately before this object.

- `email: optional string`

  Filter by user email.

  format: email

- `limit: optional number`

  Number of items to return per page.

  Defaults to `20`. Ranges from `1` to `1000`.

  default: 20, minimum: 1, maximum: 1000

- `"roles[]": optional array of string`

  Filter to items whose `role` equals one of the supplied values. Repeatable; values are OR'ed together.

  Accepted values depend on the organization type: Console and API organizations accept `user`, `developer`, `billing`, `admin`, and `claude_code_user`; Claude Enterprise organizations accept `user`, `owner`, `primary_owner`, `membership_admin`, and `managed`.

## Headers

- `"anthropic-version": optional string`

  The version of the Claude API you want to use.

  Read more about versioning and our version history [here](https://platform.claude.com/docs/en/api/versioning?sdk=http).

## Returns

- `data: array of OrganizationUser`

  - `type: "user"`

    Object type.

    For Users, this is always `"user"`.

    default: user

  - `id: string`

    ID of the User.

  - `added_at: string`

    RFC 3339 datetime string indicating when the User joined the Organization.

    format: date-time

  - `email: string`

    Email of the User.

  - `name: string`

    Name of the User.

  - `role: OrganizationRole`

    Organization role of the User.

    - `"admin"`

    - `"billing"`

    - `"claude_code_user"`

    - `"developer"`

    - `"managed"`

    - `"membership_admin"`

    - `"owner"`

    - `"primary_owner"`

    - `"user"`

- `first_id: string or null`

  First ID in the `data` list. Can be used as the `before_id` for the previous page.

- `has_more: boolean`

  Indicates if there are more results in the requested page direction.

- `last_id: string or null`

  Last ID in the `data` list. Can be used as the `after_id` for the next page.

## Example

```bash
curl https://api.anthropic.com/v1/organizations/users \
    -H 'anthropic-version: 2026-10-21' \
    -H "Authorization: Bearer $ANTHROPIC_API_KEY"
```

### Response (200)

```json
{
  "data": [
    {
      "id": "user_01WxYzAbCdEfGhJkMnPqRsTu",
      "added_at": "2024-10-30T23:58:27.427722Z",
      "email": "user@example.com",
      "name": "Jane Doe",
      "role": "admin",
      "type": "user"
    }
  ],
  "first_id": "first_id",
  "has_more": true,
  "last_id": "last_id"
}
```