---
title: List Workspace Members
url: https://platform.claude.com/docs/en/api/organization/workspaces/members/list
---

# List Workspace Members

**GET** `/v1/organizations/workspaces/{workspace_id}/members`

List Workspace Members

## Path parameters

- `workspace_id: string`

  ID of the Workspace.

## Query parameters

- `after_id: optional string`

  ID of the object to use as a cursor for pagination. When provided, returns the page of results immediately after this object.

- `before_id: optional string`

  ID of the object to use as a cursor for pagination. When provided, returns the page of results immediately before this object.

- `limit: optional number`

  Number of items to return per page.

  Defaults to `20`. Ranges from `1` to `1000`.

  default: 20, minimum: 1, maximum: 1000

## Headers

- `"anthropic-version": optional string`

  The version of the Claude API you want to use.

  Read more about versioning and our version history [here](https://platform.claude.com/docs/en/api/versioning?sdk=http).

## Returns

- `data: array of WorkspaceMember`

  - `type: "workspace_member"`

    Object type.

    For Workspace Members, this is always `"workspace_member"`.

    default: workspace_member

  - `user_id: string`

    ID of the User.

  - `workspace_id: string`

    ID of the Workspace.

  - `workspace_role: WorkspaceRole`

    Role of the Workspace Member.

    - `"workspace_admin"`

    - `"workspace_billing"`

    - `"workspace_developer"`

    - `"workspace_restricted_developer"`

    - `"workspace_user"`

- `first_id: string or null`

  First ID in the `data` list. Can be used as the `before_id` for the previous page.

- `has_more: boolean`

  Indicates if there are more results in the requested page direction.

- `last_id: string or null`

  Last ID in the `data` list. Can be used as the `after_id` for the next page.

## Example

```bash
curl https://api.anthropic.com/v1/organizations/workspaces/$WORKSPACE_ID/members \
    -H 'anthropic-version: 2026-10-21' \
    -H "Authorization: Bearer $ANTHROPIC_API_KEY"
```

### Response (200)

```json
{
  "data": [
    {
      "type": "workspace_member",
      "user_id": "user_01WxYzAbCdEfGhJkMnPqRsTu",
      "workspace_id": "wrkspc_01AbCdEfGhJkLmNpQrStUvWx",
      "workspace_role": "workspace_admin"
    }
  ],
  "first_id": "first_id",
  "has_more": true,
  "last_id": "last_id"
}
```