---
title: List Workspace Rate Limits
url: https://platform.claude.com/docs/en/api/organization/workspaces/rate_limits/list
---

# List Workspace Rate Limits

**GET** `/v1/organizations/workspaces/{workspace_id}/rate_limits`

List a workspace's rate limits.

By default, returns only the groups and limiter types that have a
workspace-level override. With `include_inherited=true`, returns every
group with organization-level limits the workspace can see, listing for
each the values it inherits from the organization as well as its own
overrides. Each value's `source` says which it is.

When `limit` is omitted, every matching entry is returned in a single
page; when `limit` truncates the result, follow `next_page` to fetch
the remaining entries.

## Path parameters

- `workspace_id: string`

  The ID of the workspace.

## Query parameters

- `group_type: optional "batch" or "files" or "model_group" or 3 more`

  Filter by group type.

  - `"batch"`

  - `"files"`

  - `"model_group"`

  - `"skills"`

  - `"token_count"`

  - `"web_search"`

- `include_inherited: optional boolean`

  Also list the limiter values the workspace inherits from the organization, including groups with no workspace-level override.

  default: false

- `limit: optional number`

  Maximum number of items to return per page. Ranges from `1` to `1000`.

  When omitted, every remaining entry is returned in a single page and `next_page` is `null`.

  minimum: 1, maximum: 1000

- `page: optional string`

  Opaque cursor from a previous response's `next_page`.

## Headers

- `"anthropic-version": optional string`

  The version of the Claude API you want to use.

  Read more about versioning and our version history [here](https://platform.claude.com/docs/en/api/versioning?sdk=http).

## Returns

- `data: array of WorkspaceRateLimit`

  Rate-limit entries for the workspace: one per group with at least one override, or, with `include_inherited` set to `true`, one per group the workspace can see that has organization-level limits.

  - `type: "workspace_rate_limit"`

    Object type. Always `workspace_rate_limit` for workspace rate-limit entries.

    default: workspace_rate_limit

  - `group: OrganizationRateLimitModelGroup or OrganizationRateLimitBatchGroup or OrganizationRateLimitTokenCountGroup or 3 more`

    The rate-limit group this entry's limits apply to.

    - `OrganizationRateLimitModelGroup object`

      - `type: "model_group"`

        Always `model_group`: a family of models.

        default: model_group

      - `id: string`

        Opaque identifier of the rate-limit group (for example, `rlg_01VPTCmyiu5ZLsWkcxYG2pY8`). It is the same in every organization and never changes, unlike the entry's own identifier, which differs per organization.

      - `display_name: string`

        Human-readable name of the model group (for example, `Claude Sonnet 4.x`). For display only; it may change.

    - `OrganizationRateLimitBatchGroup object`

      - `type: "batch"`

        Always `batch`: the Message Batches API.

        default: batch

      - `id: string`

        Opaque identifier of the rate-limit group (for example, `rlg_01VPTCmyiu5ZLsWkcxYG2pY8`). It is the same in every organization and never changes, unlike the entry's own identifier, which differs per organization.

    - `OrganizationRateLimitTokenCountGroup object`

      - `type: "token_count"`

        Always `token_count`: the Token Count API.

        default: token_count

      - `id: string`

        Opaque identifier of the rate-limit group (for example, `rlg_01VPTCmyiu5ZLsWkcxYG2pY8`). It is the same in every organization and never changes, unlike the entry's own identifier, which differs per organization.

    - `OrganizationRateLimitFilesGroup object`

      - `type: "files"`

        Always `files`: the Files API.

        default: files

      - `id: string`

        Opaque identifier of the rate-limit group (for example, `rlg_01VPTCmyiu5ZLsWkcxYG2pY8`). It is the same in every organization and never changes, unlike the entry's own identifier, which differs per organization.

    - `OrganizationRateLimitSkillsGroup object`

      - `type: "skills"`

        Always `skills`: the Skills API.

        default: skills

      - `id: string`

        Opaque identifier of the rate-limit group (for example, `rlg_01VPTCmyiu5ZLsWkcxYG2pY8`). It is the same in every organization and never changes, unlike the entry's own identifier, which differs per organization.

    - `OrganizationRateLimitWebSearchGroup object`

      - `type: "web_search"`

        Always `web_search`: the Messages API web search tool.

        default: web_search

      - `id: string`

        Opaque identifier of the rate-limit group (for example, `rlg_01VPTCmyiu5ZLsWkcxYG2pY8`). It is the same in every organization and never changes, unlike the entry's own identifier, which differs per organization.

  - `limits: array of WorkspaceRateLimitValue`

    The workspace's limiter values for this group. By default only the limiter types with a workspace-level override are listed. With `include_inherited` set to `true`, the limiter types the workspace inherits from the organization are listed too, each marked by `source`.

    - `type: string`

      The limiter type (for example, `requests_per_minute` or `input_tokens_per_minute_cache_aware`).

    - `org_limit: number or null`

      The organization-level value for the same limiter type, for reference. `null` when the organization has no limit configured for this limiter type.

    - `source: WorkspaceRateLimitWorkspaceSource or WorkspaceRateLimitOrganizationSource`

      Where `value` comes from. `organization` values are listed only when `include_inherited` is `true`, and then `value` equals `org_limit`.

      - `WorkspaceRateLimitWorkspaceSource object`

        - `type: "workspace"`

          Always `workspace`: a workspace-level override is stored.

          default: workspace

      - `WorkspaceRateLimitOrganizationSource object`

        - `type: "organization"`

          Always `organization`: no workspace-level override is stored, so the organization's value applies.

          default: organization

    - `value: number`

      The workspace's value for this limiter type: the workspace-level override when `source.type` is `workspace`, otherwise the organization's value.

  - `models: array of string or null`

    Model names this entry's limits apply to, including aliases. `null` when `group.type` is not `"model_group"`. The list covers the models this workspace has access to, so it can differ between workspaces.

  - `rate_limit_id: string`

    The `id` of the organization's RateLimit entry this entry applies to.

  - `workspace_id: string`

    ID of the Workspace this entry applies to.

- `next_page: string or null`

  Opaque cursor for the next page of results, or `null` when no entries remain beyond this response.

## Example

```bash
curl https://api.anthropic.com/v1/organizations/workspaces/$WORKSPACE_ID/rate_limits \
    -H 'anthropic-version: 2026-10-21' \
    -H "Authorization: Bearer $ANTHROPIC_API_KEY"
```

### Response (200)

```json
{
  "data": [
    {
      "group": {
        "id": "id",
        "display_name": "display_name",
        "type": "model_group"
      },
      "limits": [
        {
          "org_limit": 0,
          "source": {
            "type": "workspace"
          },
          "type": "type",
          "value": 0
        }
      ],
      "models": [
        "string"
      ],
      "rate_limit_id": "rate_limit_id",
      "type": "workspace_rate_limit",
      "workspace_id": "workspace_id"
    }
  ],
  "next_page": "next_page"
}
```

## Example (Claude Platform on AWS)

```bash
curl https://aws-external-anthropic.$AWS_REGION.api.aws/v1/organizations/workspaces/$WORKSPACE_ID/rate_limits \
    -H 'anthropic-version: 2026-10-21' \
    --aws-sigv4 "aws:amz:$AWS_REGION:aws-external-anthropic" \
    --user "$AWS_ACCESS_KEY_ID:$AWS_SECRET_ACCESS_KEY" \
    -H "x-amz-security-token: $AWS_SESSION_TOKEN" \
    -H "anthropic-workspace-id: $ANTHROPIC_AWS_WORKSPACE_ID"
```

## Example (Google Cloud, Anthropic managed)

```bash
curl https://claude.googleapis.com/v1/projects/$ANTHROPIC_GOOGLE_CLOUD_PROJECT/locations/global/claudeOrganization/invoke/v1/organizations/workspaces/$WORKSPACE_ID/rate_limits \
    -H 'anthropic-version: 2026-10-21' \
    -H "Authorization: Bearer $(gcloud auth application-default print-access-token)"
```