---
title: List Workspaces
url: https://platform.claude.com/docs/en/api/organization/workspaces/list
---

# List Workspaces

**GET** `/v1/organizations/workspaces`

List Workspaces

## Query parameters

- `after_id: optional string`

  ID of the object to use as a cursor for pagination. When provided, returns the page of results immediately after this object.

- `before_id: optional string`

  ID of the object to use as a cursor for pagination. When provided, returns the page of results immediately before this object.

- `"ids[]": optional array of string`

  Only the Workspaces with these IDs, at most 100. `include_archived` and `include_default` still apply, and IDs of Workspaces the caller can't list are left out.

- `include_archived: optional boolean`

  Whether to include Workspaces that have been archived in the response

  default: false

- `include_default: optional boolean`

  Whether to include the organization's default Workspace in the response

  default: false

- `limit: optional number`

  Number of items to return per page.

  Defaults to `20`. Ranges from `1` to `1000`.

  default: 20, minimum: 1, maximum: 1000

- `"user_profile_ids[]": optional array of string`

  Only the Workspaces with one of these user profiles (`uprof_...`) attached. At most 10 IDs. `before_id` isn't accepted with this filter; page forward with `after_id`.

  maxItems: 10

## Headers

- `"anthropic-version": optional string`

  The version of the Claude API you want to use.

  Read more about versioning and our version history [here](https://platform.claude.com/docs/en/api/versioning?sdk=http).

## Returns

- `data: array of Workspace`

  - `type: "workspace"`

    Object type.

    For Workspaces, this is always `"workspace"`.

    default: workspace

  - `id: string`

    ID of the Workspace.

  - `archived_at: string or null`

    RFC 3339 datetime string indicating when the Workspace was archived, or `null` if the Workspace is not archived.

    format: date-time

  - `compartment_id: string`

    Identifier for this Workspace's encryption compartment. When you configure an
    AWS KMS customer-managed encryption key (CMEK) that isn't bound to a user
    profile, reference this value in your KMS key-policy condition so the key is
    scoped to this compartment. On GCP and Azure, Anthropic enforces the compartment
    binding automatically; you do not need to reference this value in your key
    configuration. See the CMEK integration guide for the required key
    configuration; unless your organization is on Claude Platform on AWS, it
    includes a separate value used during key validation. On Claude Platform on AWS
    there is no separate validation value: your organization's own key is validated
    against this Workspace's own value when it is attached, so if its key policy
    uses the compartment condition, add this value to it before attaching the key.

  - `created_at: string`

    RFC 3339 datetime string indicating when the Workspace was created.

    format: date-time

  - `data_residency: DataResidency`

    Data residency configuration.

    - `allowed_inference_geos: array of AllowedInferenceGeo or "unrestricted"`

      Permitted inference geo values. 'unrestricted' means all geos are allowed.

      - `Geos = array of AllowedInferenceGeo`

        - `"global"`

        - `"us"`

      - `"unrestricted"`

    - `default_inference_geo: "global" or "us"`

      Default inference geo applied when requests omit the parameter.

      - `"global"`

      - `"us"`

    - `workspace_geo: "us"`

      Geographic region for workspace data storage. Immutable after creation.

  - `display_color: string`

    Hex color code representing the Workspace in the Anthropic Console.

  - `external_key_id: string or null`

    ID of the customer-managed encryption key (CMEK) configuration to use for this
    Workspace. Setting this field requires CMEK to be enabled for your
    organization. When set, data stored for this Workspace is encrypted with the
    referenced key. Create key configurations with the External Keys API. On
    Claude Platform on AWS the value for an AWS KMS key is the key's ARN, and your
    organization's own key must be a single-Region key in the same Region as the
    Workspace. If that key is outside the Workspace's AWS account, it can be attached
    only by updating an active Workspace. On that platform the key is validated
    against this Workspace when it is attached, so a key-policy problem is reported
    as an error on this request. This field is write-once: once a key is attached to
    a Workspace it cannot be detached or replaced. To rotate key material, rotate
    the underlying key on your cloud KMS; the `external_key_id` stays the same.

  - `name: string`

    Name of the Workspace.

  - `tags: map[string]`

    User-defined tags as string key-value pairs. Keys may not begin with `anthropic`.

  - `user_profile_id: string or null`

    ID of the user profile attached to the Workspace, or null if it has none. Every inference request through a Workspace that has a user profile must name that profile.

- `first_id: string or null`

  First ID in the `data` list. Can be used as the `before_id` for the previous page.

- `has_more: boolean`

  Indicates if there are more results in the requested page direction.

- `last_id: string or null`

  Last ID in the `data` list. Can be used as the `after_id` for the next page.

## Example

```bash
curl https://api.anthropic.com/v1/organizations/workspaces \
    -H 'anthropic-version: 2026-10-21' \
    -H "Authorization: Bearer $ANTHROPIC_API_KEY"
```

### Response (200)

```json
{
  "data": [
    {
      "id": "wrkspc_01AbCdEfGhJkLmNpQrStUvWx",
      "archived_at": "2024-11-01T23:59:27.427722Z",
      "compartment_id": "f8a7b6c5-4d3e-4f1a-8b9c-0d1e2f3a4b5c",
      "created_at": "2024-10-30T23:58:27.427722Z",
      "data_residency": {
        "allowed_inference_geos": "unrestricted",
        "default_inference_geo": "global",
        "workspace_geo": "us"
      },
      "display_color": "#6C5BB9",
      "external_key_id": "ekey_01SDCCSbTxrXDpWc1phhtcfK",
      "name": "Workspace Name",
      "tags": {
        "env": "prod",
        "team": "platform"
      },
      "type": "workspace",
      "user_profile_id": "uprof_01SDCCSbTxrXDpWc1phhtcfK"
    }
  ],
  "first_id": "first_id",
  "has_more": true,
  "last_id": "last_id"
}
```

## Example (Claude Platform on AWS)

```bash
curl https://aws-external-anthropic.$AWS_REGION.api.aws/v1/organizations/workspaces \
    -H 'anthropic-version: 2026-10-21' \
    --aws-sigv4 "aws:amz:$AWS_REGION:aws-external-anthropic" \
    --user "$AWS_ACCESS_KEY_ID:$AWS_SECRET_ACCESS_KEY" \
    -H "x-amz-security-token: $AWS_SESSION_TOKEN" \
    -H "anthropic-workspace-id: $ANTHROPIC_AWS_WORKSPACE_ID"
```

## Example (Google Cloud, Anthropic managed)

```bash
curl https://claude.googleapis.com/v1/projects/$ANTHROPIC_GOOGLE_CLOUD_PROJECT/locations/global/claudeOrganization/invoke/v1/organizations/workspaces \
    -H 'anthropic-version: 2026-10-21' \
    -H "Authorization: Bearer $(gcloud auth application-default print-access-token)"
```