---
title: List Workspaces For Service Account
url: https://platform.claude.com/docs/en/api/organization/service_accounts/workspaces/list
---

# List Workspaces For Service Account

**GET** `/v1/organizations/service_accounts/{service_account_id}/workspaces`

**Requires an OAuth access token with the `org:admin` scope**, from `ant auth login --scope org:admin` or a workload identity federation rule; Admin API keys are not accepted. See [Manage WIF with the Admin API](https://platform.claude.com/docs/en/manage-claude/wif-admin-api?sdk=http).

List the workspaces a service account is a member of.

Each entry includes the service account's `workspace_role` in that
workspace. Use `limit` and the `next_page` cursor to paginate. When the
service account has no explicit default-workspace membership, the
implicit (`implicit: true`) membership is returned as the first entry on
the first page; with `limit=1` the first page may return up to 2 entries
(the implicit entry plus one explicit membership) so a pagination cursor
can be derived. Memberships are returned only while
the service account is active. Without a `page` cursor, an archived
service account returns an empty list. A `page` cursor that does not
match an active membership returns a 400 invalid-request error. A cursor
stops matching when the membership is removed, the workspace is deleted,
or the service account is archived. Restart pagination from the first
page to recover.

## Path parameters

- `service_account_id: string`

  ID of the service account.

## Query parameters

- `limit: optional number`

  Number of results per page.

  default: 20, minimum: 1, maximum: 100

- `page: optional string`

  Opaque cursor from a previous response's `next_page`.

## Headers

- `"anthropic-version": optional string`

  The version of the Claude API you want to use.

  Read more about versioning and our version history [here](https://platform.claude.com/docs/en/api/versioning?sdk=http).

## Returns

- `data: array of ServiceAccountWorkspaceMember`

  - `type: "service_account_workspace_member"`

    default: service_account_workspace_member

  - `created_by_actor_id: string or null`

    Tagged ID (`user_...`/`svac_...`) of the actor who created this membership.

  - `implicit: boolean or null`

    True when this is the implicit default-workspace membership every service account has when no explicit membership exists. Implicit memberships have role `workspace_user` and cannot be removed.

  - `service_account_id: string`

    Tagged service account ID (`svac_...`).

  - `workspace_id: string`

    Tagged workspace ID (`wrkspc_...`).

  - `workspace_role: WorkspaceRole`

    Role of the service account in this workspace. Service accounts cannot hold the `workspace_billing` role.

    - `"workspace_admin"`

    - `"workspace_billing"`

    - `"workspace_developer"`

    - `"workspace_restricted_developer"`

    - `"workspace_user"`

- `next_page: string or null`

  Opaque cursor for the next page, or null if no more results.

## Example

```bash
curl https://api.anthropic.com/v1/organizations/service_accounts/$SERVICE_ACCOUNT_ID/workspaces \
    -H 'anthropic-version: 2026-10-21' \
    -H "Authorization: Bearer $ANTHROPIC_API_KEY"
```

### Response (200)

```json
{
  "data": [
    {
      "created_by_actor_id": "created_by_actor_id",
      "implicit": true,
      "service_account_id": "service_account_id",
      "type": "service_account_workspace_member",
      "workspace_id": "workspace_id",
      "workspace_role": "workspace_admin"
    }
  ],
  "next_page": "next_page"
}
```