---
title: Members
url: https://platform.claude.com/docs/en/api/organization/workspaces/members
---

# Members

## List Workspace Members

**GET** `/v1/organizations/workspaces/{workspace_id}/members`

List Workspace Members

### Path parameters

- `workspace_id: string`

  ID of the Workspace.

### Query parameters

- `after_id: optional string`

  ID of the object to use as a cursor for pagination. When provided, returns the page of results immediately after this object.

- `before_id: optional string`

  ID of the object to use as a cursor for pagination. When provided, returns the page of results immediately before this object.

- `limit: optional number`

  Number of items to return per page.

  Defaults to `20`. Ranges from `1` to `1000`.

  default: 20, minimum: 1, maximum: 1000

### Headers

- `"anthropic-version": optional string`

  The version of the Claude API you want to use.

  Read more about versioning and our version history [here](https://platform.claude.com/docs/en/api/versioning?sdk=http).

### Returns

- `data: array of WorkspaceMember`

  - `type: "workspace_member"`

    Object type.

    For Workspace Members, this is always `"workspace_member"`.

    default: workspace_member

  - `user_id: string`

    ID of the User.

  - `workspace_id: string`

    ID of the Workspace.

  - `workspace_role: WorkspaceRole`

    Role of the Workspace Member.

    - `"workspace_admin"`

    - `"workspace_billing"`

    - `"workspace_developer"`

    - `"workspace_restricted_developer"`

    - `"workspace_user"`

- `first_id: string or null`

  First ID in the `data` list. Can be used as the `before_id` for the previous page.

- `has_more: boolean`

  Indicates if there are more results in the requested page direction.

- `last_id: string or null`

  Last ID in the `data` list. Can be used as the `after_id` for the next page.

### Example

```bash
curl https://api.anthropic.com/v1/organizations/workspaces/$WORKSPACE_ID/members \
    -H 'anthropic-version: 2026-10-21' \
    -H "Authorization: Bearer $ANTHROPIC_API_KEY"
```

#### Response (200)

```json
{
  "data": [
    {
      "type": "workspace_member",
      "user_id": "user_01WxYzAbCdEfGhJkMnPqRsTu",
      "workspace_id": "wrkspc_01AbCdEfGhJkLmNpQrStUvWx",
      "workspace_role": "workspace_admin"
    }
  ],
  "first_id": "first_id",
  "has_more": true,
  "last_id": "last_id"
}
```

## Create Workspace Member

**POST** `/v1/organizations/workspaces/{workspace_id}/members`

Create Workspace Member

### Path parameters

- `workspace_id: string`

  ID of the Workspace.

### Headers

- `"anthropic-version": optional string`

  The version of the Claude API you want to use.

  Read more about versioning and our version history [here](https://platform.claude.com/docs/en/api/versioning?sdk=http).

### Body parameters

- `user_id: string`

  ID of the User.

- `workspace_role: NoBillingWorkspaceRole`

  Role of the new Workspace Member. Cannot be `workspace_billing`.

  - `"workspace_admin"`

  - `"workspace_developer"`

  - `"workspace_restricted_developer"`

  - `"workspace_user"`

### Returns

- `WorkspaceMember object`

  - `type: "workspace_member"`

    Object type.

    For Workspace Members, this is always `"workspace_member"`.

    default: workspace_member

  - `user_id: string`

    ID of the User.

  - `workspace_id: string`

    ID of the Workspace.

  - `workspace_role: WorkspaceRole`

    Role of the Workspace Member.

    - `"workspace_admin"`

    - `"workspace_billing"`

    - `"workspace_developer"`

    - `"workspace_restricted_developer"`

    - `"workspace_user"`

### Errors

Any method can also return the general [HTTP errors](https://platform.claude.com/docs/en/api/errors?sdk=http).

Each code below is the value of `error.details.error_code` in the response body.

- `workspace_member_limit_exceeded` (HTTP status 400)

  The workspace has reached the member limit that Anthropic set for it.

- `sandbox_egress_restricted` (HTTP status 403)

  The request came from a Claude sandbox with restricted network access, which is not allowed to make this request. Send it from outside the sandbox, or from a sandbox with unrestricted network access.

### Example

```bash
curl https://api.anthropic.com/v1/organizations/workspaces/$WORKSPACE_ID/members \
    -H 'Content-Type: application/json' \
    -H 'anthropic-version: 2026-10-21' \
    -H "Authorization: Bearer $ANTHROPIC_API_KEY" \
    -d '{
          "user_id": "user_01WxYzAbCdEfGhJkMnPqRsTu",
          "workspace_role": "workspace_admin"
        }'
```

#### Response (200)

```json
{
  "type": "workspace_member",
  "user_id": "user_01WxYzAbCdEfGhJkMnPqRsTu",
  "workspace_id": "wrkspc_01AbCdEfGhJkLmNpQrStUvWx",
  "workspace_role": "workspace_admin"
}
```

## Get Workspace Member

**GET** `/v1/organizations/workspaces/{workspace_id}/members/{user_id}`

Get Workspace Member

### Path parameters

- `workspace_id: string`

  ID of the Workspace.

- `user_id: string`

  ID of the User.

### Headers

- `"anthropic-version": optional string`

  The version of the Claude API you want to use.

  Read more about versioning and our version history [here](https://platform.claude.com/docs/en/api/versioning?sdk=http).

### Returns

- `WorkspaceMember object`

  - `type: "workspace_member"`

    Object type.

    For Workspace Members, this is always `"workspace_member"`.

    default: workspace_member

  - `user_id: string`

    ID of the User.

  - `workspace_id: string`

    ID of the Workspace.

  - `workspace_role: WorkspaceRole`

    Role of the Workspace Member.

    - `"workspace_admin"`

    - `"workspace_billing"`

    - `"workspace_developer"`

    - `"workspace_restricted_developer"`

    - `"workspace_user"`

### Example

```bash
curl https://api.anthropic.com/v1/organizations/workspaces/$WORKSPACE_ID/members/$USER_ID \
    -H 'anthropic-version: 2026-10-21' \
    -H "Authorization: Bearer $ANTHROPIC_API_KEY"
```

#### Response (200)

```json
{
  "type": "workspace_member",
  "user_id": "user_01WxYzAbCdEfGhJkMnPqRsTu",
  "workspace_id": "wrkspc_01AbCdEfGhJkLmNpQrStUvWx",
  "workspace_role": "workspace_admin"
}
```

## Update Workspace Member

**POST** `/v1/organizations/workspaces/{workspace_id}/members/{user_id}`

Update Workspace Member

### Path parameters

- `workspace_id: string`

  ID of the Workspace.

- `user_id: string`

  ID of the User.

### Headers

- `"anthropic-version": optional string`

  The version of the Claude API you want to use.

  Read more about versioning and our version history [here](https://platform.claude.com/docs/en/api/versioning?sdk=http).

### Body parameters

- `workspace_role: WorkspaceRole`

  New workspace role for the User.

  - `"workspace_admin"`

  - `"workspace_billing"`

  - `"workspace_developer"`

  - `"workspace_restricted_developer"`

  - `"workspace_user"`

### Returns

- `WorkspaceMember object`

  - `type: "workspace_member"`

    Object type.

    For Workspace Members, this is always `"workspace_member"`.

    default: workspace_member

  - `user_id: string`

    ID of the User.

  - `workspace_id: string`

    ID of the Workspace.

  - `workspace_role: WorkspaceRole`

    Role of the Workspace Member.

    - `"workspace_admin"`

    - `"workspace_billing"`

    - `"workspace_developer"`

    - `"workspace_restricted_developer"`

    - `"workspace_user"`

### Errors

Any method can also return the general [HTTP errors](https://platform.claude.com/docs/en/api/errors?sdk=http).

Each code below is the value of `error.details.error_code` in the response body.

- `workspace_member_limit_exceeded` (HTTP status 400)

  The workspace has reached the member limit that Anthropic set for it.

- `sandbox_egress_restricted` (HTTP status 403)

  The request came from a Claude sandbox with restricted network access, which is not allowed to make this request. Send it from outside the sandbox, or from a sandbox with unrestricted network access.

### Example

```bash
curl https://api.anthropic.com/v1/organizations/workspaces/$WORKSPACE_ID/members/$USER_ID \
    -H 'Content-Type: application/json' \
    -H 'anthropic-version: 2026-10-21' \
    -H "Authorization: Bearer $ANTHROPIC_API_KEY" \
    -d '{
          "workspace_role": "workspace_admin"
        }'
```

#### Response (200)

```json
{
  "type": "workspace_member",
  "user_id": "user_01WxYzAbCdEfGhJkMnPqRsTu",
  "workspace_id": "wrkspc_01AbCdEfGhJkLmNpQrStUvWx",
  "workspace_role": "workspace_admin"
}
```

## Delete Workspace Member

**DELETE** `/v1/organizations/workspaces/{workspace_id}/members/{user_id}`

Delete Workspace Member

### Path parameters

- `workspace_id: string`

  ID of the Workspace.

- `user_id: string`

  ID of the User.

### Headers

- `"anthropic-version": optional string`

  The version of the Claude API you want to use.

  Read more about versioning and our version history [here](https://platform.claude.com/docs/en/api/versioning?sdk=http).

### Returns

- `type: "workspace_member_deleted"`

  Deleted object type.

  For Workspace Members, this is always `"workspace_member_deleted"`.

  default: workspace_member_deleted

- `user_id: string`

  ID of the User.

- `workspace_id: string`

  ID of the Workspace.

### Errors

Any method can also return the general [HTTP errors](https://platform.claude.com/docs/en/api/errors?sdk=http).

Each code below is the value of `error.details.error_code` in the response body.

- `sandbox_egress_restricted` (HTTP status 403)

  The request came from a Claude sandbox with restricted network access, which is not allowed to make this request. Send it from outside the sandbox, or from a sandbox with unrestricted network access.

### Example

```bash
curl https://api.anthropic.com/v1/organizations/workspaces/$WORKSPACE_ID/members/$USER_ID \
    -X DELETE \
    -H 'anthropic-version: 2026-10-21' \
    -H "Authorization: Bearer $ANTHROPIC_API_KEY"
```

#### Response (200)

```json
{
  "type": "workspace_member_deleted",
  "user_id": "user_01WxYzAbCdEfGhJkMnPqRsTu",
  "workspace_id": "wrkspc_01AbCdEfGhJkLmNpQrStUvWx"
}
```

## Domain types

### Member Remove Response

- `MemberRemoveResponse object`

  - `type: "workspace_member_deleted"`

    Deleted object type.

    For Workspace Members, this is always `"workspace_member_deleted"`.

    default: workspace_member_deleted

  - `user_id: string`

    ID of the User.

  - `workspace_id: string`

    ID of the Workspace.