---
title: Members
url: https://platform.claude.com/docs/en/api/organization/rbac_groups/members
---

# Members

## List RBAC Group Members

**GET** `/v1/organizations/rbac_groups/{rbac_group_id}/members`

List members of an RBAC Group.

The RBAC Groups API is available to Claude Enterprise organizations only.

### Path parameters

- `rbac_group_id: string`

  ID of the RBAC Group.

### Query parameters

- `limit: optional number`

  Number of items to return per page.

  Defaults to `20`. Ranges from `1` to `1000`.

  default: 20, minimum: 1, maximum: 1000

- `page: optional string`

  Optionally set to the `next_page` token from the previous response.

### Headers

- `"anthropic-version": optional string`

  The version of the Claude API you want to use.

  Read more about versioning and our version history [here](https://platform.claude.com/docs/en/api/versioning?sdk=http).

### Returns

- `data: array of RBACGroupMember`

  - `type: "rbac_group_member"`

    Object type.

    For RBAC Group Members, this is always `"rbac_group_member"`.

    default: rbac_group_member

  - `created_at: string`

    RFC 3339 timestamp of when the User was added to the RBAC Group.

    format: date-time

  - `email: string`

    Email of the User.

  - `rbac_group_id: string`

    ID of the RBAC Group.

  - `user_id: string`

    ID of the User.

- `has_more: boolean`

  Indicates if there are more results in the requested page direction.

- `next_page: string or null`

  Token to provide in as `page` in the subsequent request to retrieve the next page of data.

### Example

```bash
curl https://api.anthropic.com/v1/organizations/rbac_groups/$RBAC_GROUP_ID/members \
    -H 'anthropic-version: 2026-10-21' \
    -H "Authorization: Bearer $ANTHROPIC_API_KEY"
```

#### Response (200)

```json
{
  "data": [
    {
      "created_at": "2024-10-30T23:58:27.427722Z",
      "email": "user@example.com",
      "rbac_group_id": "rbac_group_012rppKaSVsmTo6NqRDXQXNF",
      "type": "rbac_group_member",
      "user_id": "user_01WxYzAbCdEfGhJkMnPqRsTu"
    }
  ],
  "has_more": false,
  "next_page": "eyJjdXJzb3IiOiAicmJhY19ncm91cF8wMSJ9"
}
```

## Add RBAC Group Member

**POST** `/v1/organizations/rbac_groups/{rbac_group_id}/members`

Add a User to an RBAC Group. Membership of groups provisioned by an identity provider (source type `"scim"`) cannot be modified via the API.

The RBAC Groups API is available to Claude Enterprise organizations only.

### Path parameters

- `rbac_group_id: string`

  ID of the RBAC Group.

### Headers

- `"anthropic-version": optional string`

  The version of the Claude API you want to use.

  Read more about versioning and our version history [here](https://platform.claude.com/docs/en/api/versioning?sdk=http).

### Body parameters

- `user_id: string`

  ID of the User.

### Returns

- `RBACGroupMember object`

  - `type: "rbac_group_member"`

    Object type.

    For RBAC Group Members, this is always `"rbac_group_member"`.

    default: rbac_group_member

  - `created_at: string`

    RFC 3339 timestamp of when the User was added to the RBAC Group.

    format: date-time

  - `email: string`

    Email of the User.

  - `rbac_group_id: string`

    ID of the RBAC Group.

  - `user_id: string`

    ID of the User.

### Errors

Any method can also return the general [HTTP errors](https://platform.claude.com/docs/en/api/errors?sdk=http).

Each code below is the value of `error.details.error_code` in the response body.

- `rbac_group_grants_owner_access` (HTTP status 400)

  A role attached to an RBAC Group in the request grants owner access, so this API does not add members to that group (directly or through an invite), remove its members, or delete it. Make the change in the organization's admin settings in Claude.

- `rbac_group_owner_access_unconfirmed` (HTTP status 400)

  The API could not finish checking whether an RBAC Group in the request grants owner access, so it made no change. Retrying the same request will not help. Make the change in the organization's admin settings in Claude.

- `sandbox_egress_restricted` (HTTP status 403)

  The request came from a Claude sandbox with restricted network access, which is not allowed to make this request. Send it from outside the sandbox, or from a sandbox with unrestricted network access.

### Example

```bash
curl https://api.anthropic.com/v1/organizations/rbac_groups/$RBAC_GROUP_ID/members \
    -H 'Content-Type: application/json' \
    -H 'anthropic-version: 2026-10-21' \
    -H "Authorization: Bearer $ANTHROPIC_API_KEY" \
    -d '{
          "user_id": "user_01WxYzAbCdEfGhJkMnPqRsTu"
        }'
```

#### Response (200)

```json
{
  "created_at": "2024-10-30T23:58:27.427722Z",
  "email": "user@example.com",
  "rbac_group_id": "rbac_group_012rppKaSVsmTo6NqRDXQXNF",
  "type": "rbac_group_member",
  "user_id": "user_01WxYzAbCdEfGhJkMnPqRsTu"
}
```

## Remove RBAC Group Member

**DELETE** `/v1/organizations/rbac_groups/{rbac_group_id}/members/{user_id}`

Remove a User from an RBAC Group. Membership of groups provisioned by an identity provider (source type `"scim"`) cannot be modified via the API.

The RBAC Groups API is available to Claude Enterprise organizations only.

### Path parameters

- `rbac_group_id: string`

  ID of the RBAC Group.

- `user_id: string`

  ID of the User.

### Headers

- `"anthropic-version": optional string`

  The version of the Claude API you want to use.

  Read more about versioning and our version history [here](https://platform.claude.com/docs/en/api/versioning?sdk=http).

### Returns

- `DeletedRBACGroupMember object`

  - `type: "rbac_group_member_deleted"`

    Deleted object type. For RBAC Group Members, this is always `"rbac_group_member_deleted"`.

    default: rbac_group_member_deleted

  - `rbac_group_id: string`

    ID of the RBAC Group.

  - `user_id: string`

    ID of the User.

### Errors

Any method can also return the general [HTTP errors](https://platform.claude.com/docs/en/api/errors?sdk=http).

Each code below is the value of `error.details.error_code` in the response body.

- `rbac_group_grants_owner_access` (HTTP status 400)

  A role attached to an RBAC Group in the request grants owner access, so this API does not add members to that group (directly or through an invite), remove its members, or delete it. Make the change in the organization's admin settings in Claude.

- `rbac_group_owner_access_unconfirmed` (HTTP status 400)

  The API could not finish checking whether an RBAC Group in the request grants owner access, so it made no change. Retrying the same request will not help. Make the change in the organization's admin settings in Claude.

- `sandbox_egress_restricted` (HTTP status 403)

  The request came from a Claude sandbox with restricted network access, which is not allowed to make this request. Send it from outside the sandbox, or from a sandbox with unrestricted network access.

### Example

```bash
curl https://api.anthropic.com/v1/organizations/rbac_groups/$RBAC_GROUP_ID/members/$USER_ID \
    -X DELETE \
    -H 'anthropic-version: 2026-10-21' \
    -H "Authorization: Bearer $ANTHROPIC_API_KEY"
```

#### Response (200)

```json
{
  "rbac_group_id": "rbac_group_012rppKaSVsmTo6NqRDXQXNF",
  "type": "rbac_group_member_deleted",
  "user_id": "user_01WxYzAbCdEfGhJkMnPqRsTu"
}
```

## Domain types

### Deleted RBAC Group Member

- `DeletedRBACGroupMember object`

  - `type: "rbac_group_member_deleted"`

    Deleted object type. For RBAC Group Members, this is always `"rbac_group_member_deleted"`.

    default: rbac_group_member_deleted

  - `rbac_group_id: string`

    ID of the RBAC Group.

  - `user_id: string`

    ID of the User.

### RBAC Group Member

- `RBACGroupMember object`

  - `type: "rbac_group_member"`

    Object type.

    For RBAC Group Members, this is always `"rbac_group_member"`.

    default: rbac_group_member

  - `created_at: string`

    RFC 3339 timestamp of when the User was added to the RBAC Group.

    format: date-time

  - `email: string`

    Email of the User.

  - `rbac_group_id: string`

    ID of the RBAC Group.

  - `user_id: string`

    ID of the User.