---
title: Permissions
url: https://platform.claude.com/docs/en/api/organization/rbac_roles/permissions
---

# Permissions

## List RBAC Role Permissions

**GET** `/v1/organizations/rbac_roles/{rbac_role_id}/permissions`

List the permissions an RBAC Role grants.

The RBAC Roles API is available to Claude Enterprise organizations only.

### Path parameters

- `rbac_role_id: string`

  ID of the RBAC Role.

### Query parameters

- `limit: optional number`

  Number of items to return per page.

  Defaults to `20`. Ranges from `1` to `1000`.

  default: 20, minimum: 1, maximum: 1000

- `page: optional string`

  Optionally set to the `next_page` token from the previous response.

### Headers

- `"anthropic-version": optional string`

  The version of the Claude API you want to use.

  Read more about versioning and our version history [here](https://platform.claude.com/docs/en/api/versioning?sdk=http).

### Returns

- `data: array of RBACRolePermission`

  - `type: "rbac_role_permission"`

    Object type.

    For RBAC Role Permissions, this is always `"rbac_role_permission"`.

    default: rbac_role_permission

  - `action: string`

    Action the permission grants on the resource.

    The vocabulary follows the resource: an `organization` grant carries a
    product-feature entitlement (for example `chat`), an admin-panel
    permission entitlement (`permission_*`), or a blanket capability-access
    mode — `capability_access_all` grants every product-feature entitlement
    except `inference_hooks_inspection`, which a role holds only through its
    own row, and `capability_access_all_ga` grants the subset of those for
    stable features as it stands at permission-check time; neither mode grants
    model-access entitlements. A consumer enumerating a role's per-feature grants should
    treat a blanket row as granting every product-feature entitlement it
    covers, or it will under-report the role's effective access. A `connector_tool` grant carries
    a tool-access action (`use` or `always_allow`); a `connector_scope` grant
    carries the scope action `grant` (the role may receive the named OAuth
    scope when tokens are minted for the connector); `connector` and
    `all_connectors` grants carry a tool-access action, the scope action, or
    an authentication-method action (`interactive` or `managed`).

  - `resource: RBACOrganizationPermissionResource or RBACConnectorToolPermissionResource or RBACConnectorScopePermissionResource or 2 more`

    What the permission applies to.

    A tagged union: `type` names the kind of resource and determines which
    identifier fields are present.

    - `RBACOrganizationPermissionResource object`

      - `type: "organization"`

        Kind of resource the permission applies to.

        default: organization

      - `organization_id: string`

        UUID of the organization the permission applies to.

    - `RBACConnectorToolPermissionResource object`

      - `type: "connector_tool"`

        Kind of resource the permission applies to.

        default: connector_tool

      - `connector_id: string`

        ID of the connector the permission applies to.

      - `tool_name: string`

        Published name of the connector tool the permission applies to.

        When the published name contains characters outside `[a-zA-Z0-9_-]` (or
        collides with a reserved form), it is server-encoded into a stable
        `{prefix}_{32-hex}` form — a shortened readable prefix of the name plus
        a hash — from which the published name is not recoverable.

    - `RBACConnectorScopePermissionResource object`

      - `type: "connector_scope"`

        Kind of resource the permission applies to.

        default: connector_scope

      - `connector_id: string`

        ID of the connector the permission applies to.

      - `scope: string`

        OAuth scope the permission names — the role may receive this scope when
        tokens are minted for the connector.

        Subject to the same encoding rule as `tool_name`: a scope containing
        characters outside `[a-zA-Z0-9_-]` (or colliding with a reserved form)
        appears server-encoded in a stable `{prefix}_{32-hex}` form. OAuth
        scopes routinely contain `:` and `/`, so most appear encoded.

    - `RBACConnectorPermissionResource object`

      - `type: "connector"`

        Kind of resource the permission applies to.

        default: connector

      - `connector_id: string`

        ID of the connector the permission applies to.

    - `RBACAllConnectorsPermissionResource object`

      - `type: "all_connectors"`

        Kind of resource the permission applies to.

        default: all_connectors

- `has_more: boolean`

  Indicates whether there are more results beyond this page.

- `next_page: string or null`

  Opaque cursor for the next page. Pass as the `page` parameter on the next
  request.

### Errors

Any method can also return the general [HTTP errors](https://platform.claude.com/docs/en/api/errors?sdk=http).

Each code below is the value of `error.details.error_code` in the response body.

- `organization_type_not_supported` (HTTP status 400)

  The endpoint does not support the organization's type. Each endpoint's description says which organization types it supports.

- `parent_organization_required` (HTTP status 400)

  The endpoint serves only organizations that belong to a parent organization, and this organization belongs to none.

- `rbac_role_not_found` (HTTP status 404)

  No RBAC Role with this ID was found.

### Example

```bash
curl https://api.anthropic.com/v1/organizations/rbac_roles/$RBAC_ROLE_ID/permissions \
    -H 'anthropic-version: 2026-10-21' \
    -H "Authorization: Bearer $ANTHROPIC_API_KEY"
```

#### Response (200)

```json
{
  "data": [
    {
      "action": "use",
      "resource": {
        "organization_id": "3c4f5e6d-7a8b-49c0-9d1e-2f3a4b5c6d7e",
        "type": "organization"
      },
      "type": "rbac_role_permission"
    }
  ],
  "has_more": true,
  "next_page": "eyJjdXJzb3IiOiAicmJhY19yb2xlXzAxIn0"
}
```

## Domain types

### RBAC All Connectors Permission Resource

- `RBACAllConnectorsPermissionResource object`

  - `type: "all_connectors"`

    Kind of resource the permission applies to.

    default: all_connectors

### RBAC Connector Permission Resource

- `RBACConnectorPermissionResource object`

  - `type: "connector"`

    Kind of resource the permission applies to.

    default: connector

  - `connector_id: string`

    ID of the connector the permission applies to.

### RBAC Connector Scope Permission Resource

- `RBACConnectorScopePermissionResource object`

  - `type: "connector_scope"`

    Kind of resource the permission applies to.

    default: connector_scope

  - `connector_id: string`

    ID of the connector the permission applies to.

  - `scope: string`

    OAuth scope the permission names — the role may receive this scope when
    tokens are minted for the connector.

    Subject to the same encoding rule as `tool_name`: a scope containing
    characters outside `[a-zA-Z0-9_-]` (or colliding with a reserved form)
    appears server-encoded in a stable `{prefix}_{32-hex}` form. OAuth
    scopes routinely contain `:` and `/`, so most appear encoded.

### RBAC Connector Tool Permission Resource

- `RBACConnectorToolPermissionResource object`

  - `type: "connector_tool"`

    Kind of resource the permission applies to.

    default: connector_tool

  - `connector_id: string`

    ID of the connector the permission applies to.

  - `tool_name: string`

    Published name of the connector tool the permission applies to.

    When the published name contains characters outside `[a-zA-Z0-9_-]` (or
    collides with a reserved form), it is server-encoded into a stable
    `{prefix}_{32-hex}` form — a shortened readable prefix of the name plus
    a hash — from which the published name is not recoverable.

### RBAC Organization Permission Resource

- `RBACOrganizationPermissionResource object`

  - `type: "organization"`

    Kind of resource the permission applies to.

    default: organization

  - `organization_id: string`

    UUID of the organization the permission applies to.

### RBAC Role Permission

- `RBACRolePermission object`

  - `type: "rbac_role_permission"`

    Object type.

    For RBAC Role Permissions, this is always `"rbac_role_permission"`.

    default: rbac_role_permission

  - `action: string`

    Action the permission grants on the resource.

    The vocabulary follows the resource: an `organization` grant carries a
    product-feature entitlement (for example `chat`), an admin-panel
    permission entitlement (`permission_*`), or a blanket capability-access
    mode — `capability_access_all` grants every product-feature entitlement
    except `inference_hooks_inspection`, which a role holds only through its
    own row, and `capability_access_all_ga` grants the subset of those for
    stable features as it stands at permission-check time; neither mode grants
    model-access entitlements. A consumer enumerating a role's per-feature grants should
    treat a blanket row as granting every product-feature entitlement it
    covers, or it will under-report the role's effective access. A `connector_tool` grant carries
    a tool-access action (`use` or `always_allow`); a `connector_scope` grant
    carries the scope action `grant` (the role may receive the named OAuth
    scope when tokens are minted for the connector); `connector` and
    `all_connectors` grants carry a tool-access action, the scope action, or
    an authentication-method action (`interactive` or `managed`).

  - `resource: RBACOrganizationPermissionResource or RBACConnectorToolPermissionResource or RBACConnectorScopePermissionResource or 2 more`

    What the permission applies to.

    A tagged union: `type` names the kind of resource and determines which
    identifier fields are present.

    - `RBACOrganizationPermissionResource object`

      - `type: "organization"`

        Kind of resource the permission applies to.

        default: organization

      - `organization_id: string`

        UUID of the organization the permission applies to.

    - `RBACConnectorToolPermissionResource object`

      - `type: "connector_tool"`

        Kind of resource the permission applies to.

        default: connector_tool

      - `connector_id: string`

        ID of the connector the permission applies to.

      - `tool_name: string`

        Published name of the connector tool the permission applies to.

        When the published name contains characters outside `[a-zA-Z0-9_-]` (or
        collides with a reserved form), it is server-encoded into a stable
        `{prefix}_{32-hex}` form — a shortened readable prefix of the name plus
        a hash — from which the published name is not recoverable.

    - `RBACConnectorScopePermissionResource object`

      - `type: "connector_scope"`

        Kind of resource the permission applies to.

        default: connector_scope

      - `connector_id: string`

        ID of the connector the permission applies to.

      - `scope: string`

        OAuth scope the permission names — the role may receive this scope when
        tokens are minted for the connector.

        Subject to the same encoding rule as `tool_name`: a scope containing
        characters outside `[a-zA-Z0-9_-]` (or colliding with a reserved form)
        appears server-encoded in a stable `{prefix}_{32-hex}` form. OAuth
        scopes routinely contain `:` and `/`, so most appear encoded.

    - `RBACConnectorPermissionResource object`

      - `type: "connector"`

        Kind of resource the permission applies to.

        default: connector

      - `connector_id: string`

        ID of the connector the permission applies to.

    - `RBACAllConnectorsPermissionResource object`

      - `type: "all_connectors"`

        Kind of resource the permission applies to.

        default: all_connectors