---
title: Plugin Marketplaces
url: https://platform.claude.com/docs/en/api/organization/plugin_marketplaces
---

# Plugin Marketplaces

## List Plugin Marketplaces

**GET** `/v1/organizations/plugin_marketplaces`

List the plugin marketplaces Plugins live in, newest first: the organization's own
and its members' personal ones.

Plugin marketplaces are created, connected to a repository and deleted in
claude.ai, not through this API. The organization's library marketplace, the
organization-owned `manual` marketplace that uploads go to when no marketplace is
named, is created the first time something is put in it and is listed from then on.

**Accepted credentials:** an Admin API key with the `read:plugins` or `read:org_audit` scope, or a Compliance Access Key with the `read:compliance_org_data` scope. That scope is accepted only while the Compliance API is enabled.

**Rate limit:** 300 requests per minute for the organization the key was created in (the parent organization, if the key has no organization of its own), shared by all Plugins API `GET` and validation requests.

The `anthropic-beta: ce-plugins-2026-09-01` header is accepted but not required. A request without it must send `anthropic-version`. The Plugins API is available to Claude Enterprise organizations only. It is not available to Claude Platform (Claude Console) organizations, or to organizations with HIPAA readiness enabled.

### Query parameters

- `limit: optional number`

  Number of items to return per page.

  Defaults to `20`. Ranges from `1` to `1000`.

  default: 20, minimum: 1, maximum: 1000

- `organization_id: optional string`

  For a `read:org_audit` or `read:compliance_org_data` key created for all of a parent organization's linked organizations: a child organization of that parent to read instead of the organization the key was created in, given as the organization's UUID or its `org_`-prefixed ID. A value that is neither returns a 400; an organization that is not a child of the key's parent, or where the Plugins API is not available, returns a 404. Any other key may pass only its own organization's ID here; another organization returns a 404. A key with no organization of its own must always pass `organization_id`.

- `owner_type: optional PluginOwnerType`

  `organization` for the organization's plugin marketplaces, `user` for members' personal plugin marketplaces.

  - `"organization"`

  - `"user"`

- `page: optional string`

  Optionally set to the `next_page` token from the previous response.

  maxLength: 2048

- `source: optional PluginMarketplaceSource`

  Only plugin marketplaces with this `source`: `manual` for those whose Plugins are uploaded; `github`, `gitlab` or `public_git` for those synchronized from a Git repository. `directory` (Anthropic's catalog) is never listed here.

  - `"directory"`

  - `"github"`

  - `"gitlab"`

  - `"manual"`

  - `"public_git"`

### Headers

- `"anthropic-version": optional string`

  The version of the Claude API you want to use.

  Read more about versioning and our version history [here](https://platform.claude.com/docs/en/api/versioning?sdk=http).

### Returns

- `data: array of PluginMarketplace`

  - `type: "plugin_marketplace"`

    Always `plugin_marketplace`.

    default: plugin_marketplace

  - `id: string`

    The plugin marketplace's ID, prefixed `marketplace_`.

  - `created_at: string`

    RFC 3339.

    format: date-time

  - `default_installation_preference: PluginInstallationPreference or null`

    Organization plugin marketplace: the organization-wide setting every Plugin in it with no setting of its own gets. Null for a member's personal plugin marketplace. One of `required`, `auto_install`, `available`, `not_available`; a value this API does not yet name is returned as stored.

    - `"auto_install"`

    - `"available"`

    - `"not_available"`

    - `"required"`

  - `last_sync_ended_at: string or null`

    RFC 3339. When the most recent synchronization attempt to finish did so, whatever its outcome; for a repository plugin marketplace no synchronization has run on yet, when it was created. Null for a plugin marketplace that is not synchronized from a repository.

    format: date-time

  - `last_sync_read_sha: string or null`

    The commit the last synchronization attempt that reached the repository read, whether or not its content was then accepted (see `sync_status`); an attempt that ends `failed_auth` or `failed_transient` leaves it unchanged. Null until an attempt has first read the repository, and for a plugin marketplace that is not synchronized from a repository.

  - `name: string`

    Fixed for the plugin marketplace's lifetime.

  - `owner: PluginOwner`

    The organization, or the member whose personal plugin marketplace it is.

    - `PluginOwnerOrganization object`

      - `type: "organization"`

        The Plugin lives in a plugin marketplace the organization owns.

        default: organization

    - `PluginOwnerUser object`

      - `type: "user"`

        The Plugin lives in one member's personal plugin marketplace.

        default: user

      - `user_id: string`

        The member's User ID.

  - `source: PluginMarketplaceSource`

    Where the plugin marketplace's Plugins come from: `manual` when they are uploaded; `github`, `gitlab` or `public_git` when they are synchronized from the Git repository the owner connected, into which nothing can be uploaded; `directory` is Anthropic's own catalog, which this API does not list. A value this API does not yet name is returned as stored.

    - `"directory"`

    - `"github"`

    - `"gitlab"`

    - `"manual"`

    - `"public_git"`

  - `sync_status: "failed_auth" or "failed_content" or "failed_limits" or 3 more or null`

    Outcome of the plugin marketplace's most recent synchronization: one of `success`, `in_progress`, `failed_content`, `failed_transient`, `failed_auth`, `failed_limits`; a value this API does not yet name is returned as stored. Null until a synchronization is first attempted — so always for a `manual` plugin marketplace.

    - `"failed_auth"`

    - `"failed_content"`

    - `"failed_limits"`

    - `"failed_transient"`

    - `"in_progress"`

    - `"success"`

- `next_page: string or null`

  Token to provide in as `page` in the subsequent request to retrieve the next page of data.

### Example

```bash
curl https://api.anthropic.com/v1/organizations/plugin_marketplaces \
    -H 'anthropic-version: 2026-10-21' \
    -H "Authorization: Bearer $ANTHROPIC_API_KEY"
```

#### Response (200)

```json
{
  "data": [
    {
      "id": "marketplace_01HxQ3v9KpZ2mTn8RwLc4Ys7",
      "created_at": "2026-03-14T09:26:53.589793Z",
      "default_installation_preference": "auto_install",
      "last_sync_ended_at": "2026-03-14T09:26:53.589793Z",
      "last_sync_read_sha": "9fceb02d0ae598e95dc970b74767f19372d61af8",
      "name": "engineering-tools",
      "owner": {
        "type": "organization"
      },
      "source": "directory",
      "sync_status": "success",
      "type": "plugin_marketplace"
    }
  ],
  "next_page": "page_MjAyNi0wOS0xNlQxNDowNTowOVo"
}
```

## Get Plugin Marketplace

**GET** `/v1/organizations/plugin_marketplaces/{marketplace_id}`

Retrieve a plugin marketplace by ID.

**Accepted credentials:** an Admin API key with the `read:plugins` or `read:org_audit` scope, or a Compliance Access Key with the `read:compliance_org_data` scope. That scope is accepted only while the Compliance API is enabled.

**Rate limit:** 300 requests per minute for the organization the key was created in (the parent organization, if the key has no organization of its own), shared by all Plugins API `GET` and validation requests.

The `anthropic-beta: ce-plugins-2026-09-01` header is accepted but not required. A request without it must send `anthropic-version`. The Plugins API is available to Claude Enterprise organizations only. It is not available to Claude Platform (Claude Console) organizations, or to organizations with HIPAA readiness enabled.

### Path parameters

- `marketplace_id: string`

  ID of the plugin marketplace (prefixed `marketplace_`).

### Query parameters

- `organization_id: optional string`

  For a `read:org_audit` or `read:compliance_org_data` key created for all of a parent organization's linked organizations: a child organization of that parent to read instead of the organization the key was created in, given as the organization's UUID or its `org_`-prefixed ID. A value that is neither returns a 400; an organization that is not a child of the key's parent, or where the Plugins API is not available, returns a 404. Any other key may pass only its own organization's ID here; another organization returns a 404. A key with no organization of its own must always pass `organization_id`.

### Headers

- `"anthropic-version": optional string`

  The version of the Claude API you want to use.

  Read more about versioning and our version history [here](https://platform.claude.com/docs/en/api/versioning?sdk=http).

### Returns

- `PluginMarketplace object`

  - `type: "plugin_marketplace"`

    Always `plugin_marketplace`.

    default: plugin_marketplace

  - `id: string`

    The plugin marketplace's ID, prefixed `marketplace_`.

  - `created_at: string`

    RFC 3339.

    format: date-time

  - `default_installation_preference: PluginInstallationPreference or null`

    Organization plugin marketplace: the organization-wide setting every Plugin in it with no setting of its own gets. Null for a member's personal plugin marketplace. One of `required`, `auto_install`, `available`, `not_available`; a value this API does not yet name is returned as stored.

    - `"auto_install"`

    - `"available"`

    - `"not_available"`

    - `"required"`

  - `last_sync_ended_at: string or null`

    RFC 3339. When the most recent synchronization attempt to finish did so, whatever its outcome; for a repository plugin marketplace no synchronization has run on yet, when it was created. Null for a plugin marketplace that is not synchronized from a repository.

    format: date-time

  - `last_sync_read_sha: string or null`

    The commit the last synchronization attempt that reached the repository read, whether or not its content was then accepted (see `sync_status`); an attempt that ends `failed_auth` or `failed_transient` leaves it unchanged. Null until an attempt has first read the repository, and for a plugin marketplace that is not synchronized from a repository.

  - `name: string`

    Fixed for the plugin marketplace's lifetime.

  - `owner: PluginOwner`

    The organization, or the member whose personal plugin marketplace it is.

    - `PluginOwnerOrganization object`

      - `type: "organization"`

        The Plugin lives in a plugin marketplace the organization owns.

        default: organization

    - `PluginOwnerUser object`

      - `type: "user"`

        The Plugin lives in one member's personal plugin marketplace.

        default: user

      - `user_id: string`

        The member's User ID.

  - `source: PluginMarketplaceSource`

    Where the plugin marketplace's Plugins come from: `manual` when they are uploaded; `github`, `gitlab` or `public_git` when they are synchronized from the Git repository the owner connected, into which nothing can be uploaded; `directory` is Anthropic's own catalog, which this API does not list. A value this API does not yet name is returned as stored.

    - `"directory"`

    - `"github"`

    - `"gitlab"`

    - `"manual"`

    - `"public_git"`

  - `sync_status: "failed_auth" or "failed_content" or "failed_limits" or 3 more or null`

    Outcome of the plugin marketplace's most recent synchronization: one of `success`, `in_progress`, `failed_content`, `failed_transient`, `failed_auth`, `failed_limits`; a value this API does not yet name is returned as stored. Null until a synchronization is first attempted — so always for a `manual` plugin marketplace.

    - `"failed_auth"`

    - `"failed_content"`

    - `"failed_limits"`

    - `"failed_transient"`

    - `"in_progress"`

    - `"success"`

### Example

```bash
curl https://api.anthropic.com/v1/organizations/plugin_marketplaces/$MARKETPLACE_ID \
    -H 'anthropic-version: 2026-10-21' \
    -H "Authorization: Bearer $ANTHROPIC_API_KEY"
```

#### Response (200)

```json
{
  "id": "marketplace_01HxQ3v9KpZ2mTn8RwLc4Ys7",
  "created_at": "2026-03-14T09:26:53.589793Z",
  "default_installation_preference": "auto_install",
  "last_sync_ended_at": "2026-03-14T09:26:53.589793Z",
  "last_sync_read_sha": "9fceb02d0ae598e95dc970b74767f19372d61af8",
  "name": "engineering-tools",
  "owner": {
    "type": "organization"
  },
  "source": "directory",
  "sync_status": "success",
  "type": "plugin_marketplace"
}
```

## Update Plugin Marketplace

**POST** `/v1/organizations/plugin_marketplaces/{marketplace_id}`

Set the default installation setting of one of the organization's own plugin
marketplaces. Every Plugin in it without a setting of its own gets this default as
its organization-wide setting, including Plugins added later.

Pass it as `default_installation_preference`. A member's personal marketplace
cannot be updated here (403).

**Accepted credentials:** an Admin API key with the `write:plugins` scope.

**Rate limit:** 60 requests per minute per organization, shared by all Plugins API requests that create, change, or delete something.

The `anthropic-beta: ce-plugins-2026-09-01` header is accepted but not required. A request without it must send `anthropic-version`. The Plugins API is available to Claude Enterprise organizations only. It is not available to Claude Platform (Claude Console) organizations, or to organizations with HIPAA readiness enabled.

### Path parameters

- `marketplace_id: string`

  ID of the plugin marketplace (prefixed `marketplace_`).

### Headers

- `"anthropic-version": optional string`

  The version of the Claude API you want to use.

  Read more about versioning and our version history [here](https://platform.claude.com/docs/en/api/versioning?sdk=http).

### Body parameters

- `default_installation_preference: PluginInstallationPreference`

  The organization-wide installation setting every Plugin in the marketplace without one of its own gets: one of `required`, `auto_install`, `available`, `not_available`. Once set it can be changed but not removed.

  - `"auto_install"`

  - `"available"`

  - `"not_available"`

  - `"required"`

### Returns

- `PluginMarketplace object`

  - `type: "plugin_marketplace"`

    Always `plugin_marketplace`.

    default: plugin_marketplace

  - `id: string`

    The plugin marketplace's ID, prefixed `marketplace_`.

  - `created_at: string`

    RFC 3339.

    format: date-time

  - `default_installation_preference: PluginInstallationPreference or null`

    Organization plugin marketplace: the organization-wide setting every Plugin in it with no setting of its own gets. Null for a member's personal plugin marketplace. One of `required`, `auto_install`, `available`, `not_available`; a value this API does not yet name is returned as stored.

    - `"auto_install"`

    - `"available"`

    - `"not_available"`

    - `"required"`

  - `last_sync_ended_at: string or null`

    RFC 3339. When the most recent synchronization attempt to finish did so, whatever its outcome; for a repository plugin marketplace no synchronization has run on yet, when it was created. Null for a plugin marketplace that is not synchronized from a repository.

    format: date-time

  - `last_sync_read_sha: string or null`

    The commit the last synchronization attempt that reached the repository read, whether or not its content was then accepted (see `sync_status`); an attempt that ends `failed_auth` or `failed_transient` leaves it unchanged. Null until an attempt has first read the repository, and for a plugin marketplace that is not synchronized from a repository.

  - `name: string`

    Fixed for the plugin marketplace's lifetime.

  - `owner: PluginOwner`

    The organization, or the member whose personal plugin marketplace it is.

    - `PluginOwnerOrganization object`

      - `type: "organization"`

        The Plugin lives in a plugin marketplace the organization owns.

        default: organization

    - `PluginOwnerUser object`

      - `type: "user"`

        The Plugin lives in one member's personal plugin marketplace.

        default: user

      - `user_id: string`

        The member's User ID.

  - `source: PluginMarketplaceSource`

    Where the plugin marketplace's Plugins come from: `manual` when they are uploaded; `github`, `gitlab` or `public_git` when they are synchronized from the Git repository the owner connected, into which nothing can be uploaded; `directory` is Anthropic's own catalog, which this API does not list. A value this API does not yet name is returned as stored.

    - `"directory"`

    - `"github"`

    - `"gitlab"`

    - `"manual"`

    - `"public_git"`

  - `sync_status: "failed_auth" or "failed_content" or "failed_limits" or 3 more or null`

    Outcome of the plugin marketplace's most recent synchronization: one of `success`, `in_progress`, `failed_content`, `failed_transient`, `failed_auth`, `failed_limits`; a value this API does not yet name is returned as stored. Null until a synchronization is first attempted — so always for a `manual` plugin marketplace.

    - `"failed_auth"`

    - `"failed_content"`

    - `"failed_limits"`

    - `"failed_transient"`

    - `"in_progress"`

    - `"success"`

### Errors

Any method can also return the general [HTTP errors](https://platform.claude.com/docs/en/api/errors?sdk=http).

Each code below is the value of `error.details.error_code` in the response body.

- `sandbox_egress_restricted` (HTTP status 403)

  The request came from a Claude sandbox with restricted network access, which is not allowed to make this request. Send it from outside the sandbox, or from a sandbox with unrestricted network access.

### Example

```bash
curl https://api.anthropic.com/v1/organizations/plugin_marketplaces/$MARKETPLACE_ID \
    -H 'Content-Type: application/json' \
    -H 'anthropic-version: 2026-10-21' \
    -H "Authorization: Bearer $ANTHROPIC_API_KEY" \
    -d '{
          "default_installation_preference": "available"
        }'
```

#### Response (200)

```json
{
  "id": "marketplace_01HxQ3v9KpZ2mTn8RwLc4Ys7",
  "created_at": "2026-03-14T09:26:53.589793Z",
  "default_installation_preference": "auto_install",
  "last_sync_ended_at": "2026-03-14T09:26:53.589793Z",
  "last_sync_read_sha": "9fceb02d0ae598e95dc970b74767f19372d61af8",
  "name": "engineering-tools",
  "owner": {
    "type": "organization"
  },
  "source": "directory",
  "sync_status": "success",
  "type": "plugin_marketplace"
}
```

## Validate Plugin Marketplace Repository

**POST** `/v1/organizations/plugin_marketplaces/validate_repository`

Check whether a plugin marketplace held in a public GitHub repository would
synchronize into claude.ai, without connecting or storing it.

To check a `.zip` of the marketplace directory instead, use Validate Plugin Marketplace Archive.

The report says whether `marketplace.json` is well-formed, which plugins a
synchronization would skip and why, and which plugins have warnings. A repository that is missing, private, or has no such branch or commit is reported, not refused: the response is a report with `valid: false`.
Plugin sources outside the marketplace
are fetched anonymously from GitHub, so a private one is reported as not found or as
needing a GitHub sign-in; a source on any other host is not fetched here, and the
report notes that it will be checked when the marketplace actually synchronizes.

Nothing is recorded on the Compliance API activity feed.

For a worked example, see [Validate marketplace content](https://platform.claude.com/docs/en/manage-claude/plugins-api?sdk=http#validate-marketplace-content)
in the Plugins API guide.

**Accepted credentials:** an Admin API key with the `read:plugins` or `write:plugins` scope; `read:org_audit` and `read:compliance_org_data` do not grant it.

**Rate limit:** 10 requests per minute per organization, shared by both validation endpoints. Each request also counts toward the 300 per minute that Plugins API `GET` requests share.

The `anthropic-beta: ce-plugins-2026-09-01` header is accepted but not required. A request without it must send `anthropic-version`. The Plugins API is available to Claude Enterprise organizations only. It is not available to Claude Platform (Claude Console) organizations, or to organizations with HIPAA readiness enabled.

### Headers

- `"anthropic-version": optional string`

  The version of the Claude API you want to use.

  Read more about versioning and our version history [here](https://platform.claude.com/docs/en/api/versioning?sdk=http).

### Body parameters

- `repository_url: string`

  The `https://` URL of a public repository on github.com that holds the marketplace. A URL longer than 2,048 characters, on any other host or scheme, with a port other than 443 or 80, with credentials in it, or that does not name exactly `owner/repo` (a trailing `.git` or `/` is accepted) is a 400. A private or missing repository is reported in the response, not refused.

  minLength: 1

- `ref: optional string or null`

  The branch to validate the tip of, or the full 40-character SHA of the commit to validate. When omitted, the branch a synchronization would read (usually the repository's default branch); if that is not the default branch, the report's `ref` says which branch was read. An empty string, a value longer than 255 characters, or one that contains `..` or a character other than ASCII letters, digits, `.`, `_`, `-`, `+`, and `/`, is a 400. Any other value that is not a 40-character SHA is read as a branch name; if the repository has no such branch, the response is a report with `valid: false`, not a 400.

  minLength: 1

### Returns

- `PluginMarketplaceValidationReport object`

  The outcome of validating plugin marketplace content: a report, not a
  stored object, so nothing in it can be retrieved afterwards.

  - `type: "plugin_marketplace_validation_report"`

    Always `plugin_marketplace_validation_report`.

    default: plugin_marketplace_validation_report

  - `commit_sha: string or null`

    The full SHA of the commit that was validated: for a repository, the commit that was read; for an uploaded archive, the commit recorded in the archive's comment (as a Git host's download writes it; not verified), else null.

  - `manifest_error: string or null`

    Set when nothing could be validated: the repository or archive could not be read, or marketplace.json is missing, malformed or over a limit. Null otherwise.

  - `manifest_error_code: string or null`

    A stable identifier for `manifest_error`; null when that is. For these codes, try the same request again later: `marketplace_host_rate_limited`, `marketplace_host_server_error`, `marketplace_host_timeout`, `marketplace_host_unreachable`, `marketplace_repo_access_denied`, `marketplace_validate_deadline_exceeded`, `marketplace_validate_network_error`. Any other code usually means something to fix, which `manifest_error` describes. More codes may be added. `marketplace_validate_deadline_exceeded` can recur when plugin sources outside the marketplace are too many or too large.

  - `plugin_errors: array of PluginMarketplaceValidationPluginErrorObject`

    One entry per plugin a synchronization would skip entirely, keyed by the plugin's name in marketplace.json.

    - `error: string`

      Why the plugin would be skipped by a synchronization.

    - `error_code: string`

      A stable identifier for the reason — the value to branch on. For these codes, try the same request again later: `marketplace_host_rate_limited`, `marketplace_host_server_error`, `marketplace_host_timeout`, `marketplace_host_unreachable`, `marketplace_repo_access_denied`, `marketplace_sync_transient_fetch_budget_exhausted`. Any other code usually means something to fix, which `error` describes. More codes may be added.

    - `name: string`

      The plugin's name, as its entry in marketplace.json declares it.

  - `plugin_warnings: array of PluginMarketplaceValidationPluginWarnings`

    One entry per plugin that has warnings, keyed by the plugin's name in marketplace.json.

    - `name: string`

      The plugin's name, as its entry in marketplace.json declares it.

    - `warnings: array of PluginMarketplaceValidationPluginWarning`

      The plugin's warnings.

      - `error_code: string`

        A stable identifier for the kind of warning. `message` says what to do, if anything. More codes may be added.

      - `message: string`

        What the warning is about, such as what would be left out and why.

  - `ref: string or null`

    For a repository, the branch that was read by name: the one requested, or else the branch a synchronization of this repository is set to read. Null when no branch is named or set and the repository's default branch was read, for a request by commit SHA, and for an uploaded archive.

  - `total_plugin_count: number`

    How many plugins marketplace.json declares; 0 when it could not be read.

  - `valid: boolean`

    True when marketplace.json is well-formed and no plugin would be skipped; warnings never make it false.

### Errors

Any method can also return the general [HTTP errors](https://platform.claude.com/docs/en/api/errors?sdk=http).

Each code below is the value of `error.details.error_code` in the response body.

- `sandbox_egress_restricted` (HTTP status 403)

  The request came from a Claude sandbox with restricted network access, which is not allowed to make this request. Send it from outside the sandbox, or from a sandbox with unrestricted network access.

### Example

```bash
curl https://api.anthropic.com/v1/organizations/plugin_marketplaces/validate_repository \
    -H 'Content-Type: application/json' \
    -H 'anthropic-version: 2026-10-21' \
    -H "Authorization: Bearer $ANTHROPIC_API_KEY" \
    -d '{
          "repository_url": "https://github.com/example-org/example-marketplace",
          "ref": "main"
        }'
```

#### Response (200)

```json
{
  "commit_sha": "9fceb02d0ae598e95dc970b74767f19372d61af8",
  "manifest_error": "manifest_error",
  "manifest_error_code": "marketplace_sync_manifest_not_found",
  "plugin_errors": [
    {
      "error": "error",
      "error_code": "marketplace_sync_plugin_missing_manifest",
      "name": "name"
    }
  ],
  "plugin_warnings": [
    {
      "name": "name",
      "warnings": [
        {
          "error_code": "marketplace_sync_zipball_symlink_dangling",
          "message": "message"
        }
      ]
    }
  ],
  "ref": "main",
  "total_plugin_count": 0,
  "type": "plugin_marketplace_validation_report",
  "valid": false
}
```

## Validate Plugin Marketplace Archive

**POST** `/v1/organizations/plugin_marketplaces/validate_archive`

Check whether a plugin marketplace, uploaded as a `.zip` of the marketplace
directory, would synchronize into claude.ai, without connecting or storing it.

To check a public GitHub repository instead, use Validate Plugin Marketplace Repository.

The report says whether `marketplace.json` is well-formed, which plugins a
synchronization would skip and why, and which plugins have warnings. An archive that cannot be read as a marketplace is reported, not refused: the response is a report with `valid: false`.
Plugin sources outside the marketplace
are fetched anonymously from GitHub, so a private one is reported as not found or as
needing a GitHub sign-in; a source on any other host is not fetched here, and the
report notes that it will be checked when the marketplace actually synchronizes.

Nothing is recorded on the Compliance API activity feed.

For a worked example, see [Validate marketplace content](https://platform.claude.com/docs/en/manage-claude/plugins-api?sdk=http#validate-marketplace-content)
in the Plugins API guide.

**Accepted credentials:** an Admin API key with the `read:plugins` or `write:plugins` scope; `read:org_audit` and `read:compliance_org_data` do not grant it.

**Rate limit:** 10 requests per minute per organization, shared by both validation endpoints. Each request also counts toward the 300 per minute that Plugins API `GET` requests share.

The `anthropic-beta: ce-plugins-2026-09-01` header is accepted but not required. A request without it must send `anthropic-version`. The Plugins API is available to Claude Enterprise organizations only. It is not available to Claude Platform (Claude Console) organizations, or to organizations with HIPAA readiness enabled.

### Headers

- `"anthropic-version": optional string`

  The version of the Claude API you want to use.

  Read more about versioning and our version history [here](https://platform.claude.com/docs/en/api/versioning?sdk=http).

### Body parameters (form-data)

- `archive: file`

  A .zip of the marketplace directory (its contents at the root, or wrapped in one folder as a Git host's download produces), sent as a file part with a filename; DEFLATE- or STORE-compressed, at most 32 MB. A part sent without a filename, a second archive part, or any other form field is a 400; a larger archive is a 413.

  format: binary

### Returns

- `PluginMarketplaceValidationReport object`

  The outcome of validating plugin marketplace content: a report, not a
  stored object, so nothing in it can be retrieved afterwards.

  - `type: "plugin_marketplace_validation_report"`

    Always `plugin_marketplace_validation_report`.

    default: plugin_marketplace_validation_report

  - `commit_sha: string or null`

    The full SHA of the commit that was validated: for a repository, the commit that was read; for an uploaded archive, the commit recorded in the archive's comment (as a Git host's download writes it; not verified), else null.

  - `manifest_error: string or null`

    Set when nothing could be validated: the repository or archive could not be read, or marketplace.json is missing, malformed or over a limit. Null otherwise.

  - `manifest_error_code: string or null`

    A stable identifier for `manifest_error`; null when that is. For these codes, try the same request again later: `marketplace_host_rate_limited`, `marketplace_host_server_error`, `marketplace_host_timeout`, `marketplace_host_unreachable`, `marketplace_repo_access_denied`, `marketplace_validate_deadline_exceeded`, `marketplace_validate_network_error`. Any other code usually means something to fix, which `manifest_error` describes. More codes may be added. `marketplace_validate_deadline_exceeded` can recur when plugin sources outside the marketplace are too many or too large.

  - `plugin_errors: array of PluginMarketplaceValidationPluginErrorObject`

    One entry per plugin a synchronization would skip entirely, keyed by the plugin's name in marketplace.json.

    - `error: string`

      Why the plugin would be skipped by a synchronization.

    - `error_code: string`

      A stable identifier for the reason — the value to branch on. For these codes, try the same request again later: `marketplace_host_rate_limited`, `marketplace_host_server_error`, `marketplace_host_timeout`, `marketplace_host_unreachable`, `marketplace_repo_access_denied`, `marketplace_sync_transient_fetch_budget_exhausted`. Any other code usually means something to fix, which `error` describes. More codes may be added.

    - `name: string`

      The plugin's name, as its entry in marketplace.json declares it.

  - `plugin_warnings: array of PluginMarketplaceValidationPluginWarnings`

    One entry per plugin that has warnings, keyed by the plugin's name in marketplace.json.

    - `name: string`

      The plugin's name, as its entry in marketplace.json declares it.

    - `warnings: array of PluginMarketplaceValidationPluginWarning`

      The plugin's warnings.

      - `error_code: string`

        A stable identifier for the kind of warning. `message` says what to do, if anything. More codes may be added.

      - `message: string`

        What the warning is about, such as what would be left out and why.

  - `ref: string or null`

    For a repository, the branch that was read by name: the one requested, or else the branch a synchronization of this repository is set to read. Null when no branch is named or set and the repository's default branch was read, for a request by commit SHA, and for an uploaded archive.

  - `total_plugin_count: number`

    How many plugins marketplace.json declares; 0 when it could not be read.

  - `valid: boolean`

    True when marketplace.json is well-formed and no plugin would be skipped; warnings never make it false.

### Errors

Any method can also return the general [HTTP errors](https://platform.claude.com/docs/en/api/errors?sdk=http).

Each code below is the value of `error.details.error_code` in the response body.

- `unsupported_charset` (HTTP status 400)

  The request's `Content-Type` header names a charset other than UTF-8, ISO-8859-1 or US-ASCII. Send the request with no charset, or with one of these.

- `sandbox_egress_restricted` (HTTP status 403)

  The request came from a Claude sandbox with restricted network access, which is not allowed to make this request. Send it from outside the sandbox, or from a sandbox with unrestricted network access.

### Example

```bash
curl https://api.anthropic.com/v1/organizations/plugin_marketplaces/validate_archive \
    -H 'Content-Type: multipart/form-data' \
    -H 'anthropic-version: 2026-10-21' \
    -H "Authorization: Bearer $ANTHROPIC_API_KEY" \
    -F 'archive=@/path/to/archive'
```

#### Response (200)

```json
{
  "commit_sha": "9fceb02d0ae598e95dc970b74767f19372d61af8",
  "manifest_error": "manifest_error",
  "manifest_error_code": "marketplace_sync_manifest_not_found",
  "plugin_errors": [
    {
      "error": "error",
      "error_code": "marketplace_sync_plugin_missing_manifest",
      "name": "name"
    }
  ],
  "plugin_warnings": [
    {
      "name": "name",
      "warnings": [
        {
          "error_code": "marketplace_sync_zipball_symlink_dangling",
          "message": "message"
        }
      ]
    }
  ],
  "ref": "main",
  "total_plugin_count": 0,
  "type": "plugin_marketplace_validation_report",
  "valid": false
}
```

## Domain types

### Plugin Marketplace

- `PluginMarketplace object`

  - `type: "plugin_marketplace"`

    Always `plugin_marketplace`.

    default: plugin_marketplace

  - `id: string`

    The plugin marketplace's ID, prefixed `marketplace_`.

  - `created_at: string`

    RFC 3339.

    format: date-time

  - `default_installation_preference: PluginInstallationPreference or null`

    Organization plugin marketplace: the organization-wide setting every Plugin in it with no setting of its own gets. Null for a member's personal plugin marketplace. One of `required`, `auto_install`, `available`, `not_available`; a value this API does not yet name is returned as stored.

    - `"auto_install"`

    - `"available"`

    - `"not_available"`

    - `"required"`

  - `last_sync_ended_at: string or null`

    RFC 3339. When the most recent synchronization attempt to finish did so, whatever its outcome; for a repository plugin marketplace no synchronization has run on yet, when it was created. Null for a plugin marketplace that is not synchronized from a repository.

    format: date-time

  - `last_sync_read_sha: string or null`

    The commit the last synchronization attempt that reached the repository read, whether or not its content was then accepted (see `sync_status`); an attempt that ends `failed_auth` or `failed_transient` leaves it unchanged. Null until an attempt has first read the repository, and for a plugin marketplace that is not synchronized from a repository.

  - `name: string`

    Fixed for the plugin marketplace's lifetime.

  - `owner: PluginOwner`

    The organization, or the member whose personal plugin marketplace it is.

    - `PluginOwnerOrganization object`

      - `type: "organization"`

        The Plugin lives in a plugin marketplace the organization owns.

        default: organization

    - `PluginOwnerUser object`

      - `type: "user"`

        The Plugin lives in one member's personal plugin marketplace.

        default: user

      - `user_id: string`

        The member's User ID.

  - `source: PluginMarketplaceSource`

    Where the plugin marketplace's Plugins come from: `manual` when they are uploaded; `github`, `gitlab` or `public_git` when they are synchronized from the Git repository the owner connected, into which nothing can be uploaded; `directory` is Anthropic's own catalog, which this API does not list. A value this API does not yet name is returned as stored.

    - `"directory"`

    - `"github"`

    - `"gitlab"`

    - `"manual"`

    - `"public_git"`

  - `sync_status: "failed_auth" or "failed_content" or "failed_limits" or 3 more or null`

    Outcome of the plugin marketplace's most recent synchronization: one of `success`, `in_progress`, `failed_content`, `failed_transient`, `failed_auth`, `failed_limits`; a value this API does not yet name is returned as stored. Null until a synchronization is first attempted — so always for a `manual` plugin marketplace.

    - `"failed_auth"`

    - `"failed_content"`

    - `"failed_limits"`

    - `"failed_transient"`

    - `"in_progress"`

    - `"success"`

### Plugin Marketplace Source

- `PluginMarketplaceSource = "directory" or "github" or "gitlab" or 2 more`

  - `"directory"`

  - `"github"`

  - `"gitlab"`

  - `"manual"`

  - `"public_git"`

### Plugin Marketplace Validation Plugin Error Object

- `PluginMarketplaceValidationPluginErrorObject object`

  - `error: string`

    Why the plugin would be skipped by a synchronization.

  - `error_code: string`

    A stable identifier for the reason — the value to branch on. For these codes, try the same request again later: `marketplace_host_rate_limited`, `marketplace_host_server_error`, `marketplace_host_timeout`, `marketplace_host_unreachable`, `marketplace_repo_access_denied`, `marketplace_sync_transient_fetch_budget_exhausted`. Any other code usually means something to fix, which `error` describes. More codes may be added.

  - `name: string`

    The plugin's name, as its entry in marketplace.json declares it.

### Plugin Marketplace Validation Plugin Warning

- `PluginMarketplaceValidationPluginWarning object`

  - `error_code: string`

    A stable identifier for the kind of warning. `message` says what to do, if anything. More codes may be added.

  - `message: string`

    What the warning is about, such as what would be left out and why.

### Plugin Marketplace Validation Plugin Warnings

- `PluginMarketplaceValidationPluginWarnings object`

  - `name: string`

    The plugin's name, as its entry in marketplace.json declares it.

  - `warnings: array of PluginMarketplaceValidationPluginWarning`

    The plugin's warnings.

    - `error_code: string`

      A stable identifier for the kind of warning. `message` says what to do, if anything. More codes may be added.

    - `message: string`

      What the warning is about, such as what would be left out and why.

### Plugin Marketplace Validation Report

- `PluginMarketplaceValidationReport object`

  The outcome of validating plugin marketplace content: a report, not a
  stored object, so nothing in it can be retrieved afterwards.

  - `type: "plugin_marketplace_validation_report"`

    Always `plugin_marketplace_validation_report`.

    default: plugin_marketplace_validation_report

  - `commit_sha: string or null`

    The full SHA of the commit that was validated: for a repository, the commit that was read; for an uploaded archive, the commit recorded in the archive's comment (as a Git host's download writes it; not verified), else null.

  - `manifest_error: string or null`

    Set when nothing could be validated: the repository or archive could not be read, or marketplace.json is missing, malformed or over a limit. Null otherwise.

  - `manifest_error_code: string or null`

    A stable identifier for `manifest_error`; null when that is. For these codes, try the same request again later: `marketplace_host_rate_limited`, `marketplace_host_server_error`, `marketplace_host_timeout`, `marketplace_host_unreachable`, `marketplace_repo_access_denied`, `marketplace_validate_deadline_exceeded`, `marketplace_validate_network_error`. Any other code usually means something to fix, which `manifest_error` describes. More codes may be added. `marketplace_validate_deadline_exceeded` can recur when plugin sources outside the marketplace are too many or too large.

  - `plugin_errors: array of PluginMarketplaceValidationPluginErrorObject`

    One entry per plugin a synchronization would skip entirely, keyed by the plugin's name in marketplace.json.

    - `error: string`

      Why the plugin would be skipped by a synchronization.

    - `error_code: string`

      A stable identifier for the reason — the value to branch on. For these codes, try the same request again later: `marketplace_host_rate_limited`, `marketplace_host_server_error`, `marketplace_host_timeout`, `marketplace_host_unreachable`, `marketplace_repo_access_denied`, `marketplace_sync_transient_fetch_budget_exhausted`. Any other code usually means something to fix, which `error` describes. More codes may be added.

    - `name: string`

      The plugin's name, as its entry in marketplace.json declares it.

  - `plugin_warnings: array of PluginMarketplaceValidationPluginWarnings`

    One entry per plugin that has warnings, keyed by the plugin's name in marketplace.json.

    - `name: string`

      The plugin's name, as its entry in marketplace.json declares it.

    - `warnings: array of PluginMarketplaceValidationPluginWarning`

      The plugin's warnings.

      - `error_code: string`

        A stable identifier for the kind of warning. `message` says what to do, if anything. More codes may be added.

      - `message: string`

        What the warning is about, such as what would be left out and why.

  - `ref: string or null`

    For a repository, the branch that was read by name: the one requested, or else the branch a synchronization of this repository is set to read. Null when no branch is named or set and the repository's default branch was read, for a request by commit SHA, and for an uploaded archive.

  - `total_plugin_count: number`

    How many plugins marketplace.json declares; 0 when it could not be read.

  - `valid: boolean`

    True when marketplace.json is well-formed and no plugin would be skipped; warnings never make it false.