---
title: Plugins
url: https://platform.claude.com/docs/en/api/organization/analytics/plugins
---

# Plugins

## Get Plugin Usage

**GET** `/v1/organizations/analytics/plugins`

Get per-plugin install + invocation usage for a given day, with pagination.

Returns plugin usage metrics for the organization across Claude Code,
Cowork, and Chat and Cowork unified (Cowork's features inside claude.ai
chat), sorted by plugin name. The `plugin_name` value `third-party` is an
aggregate bucket, not a plugin: it collects plugin activity, from any
surface, for which the reporting client did not provide a plugin name — so
an organization's own plugins can contribute both to their own named rows
and to this bucket.

The `plugin_name` value `anthropic-skills` is usually not a plugin that
members installed. It collects use of skills that the Claude desktop app
adds to some of the Cowork and Claude Code sessions it runs, such as
Anthropic's built-in skills and skills enabled on a member's account.
Skills used in chat or in cloud sessions almost never add to this row. So
it can fall even when skill use does not, for example when work moves to
chat or cloud sessions after Chat and Cowork unified is turned on.

Skill use recorded without any plugin is in no `/plugins` row.
`third-party` does not collect it, because that row is for plugins whose
name was not provided. Outside those desktop sessions, this can include
skills enabled on a member's account. Use `/skills` to track skill use.

Use `group_by[]` to break usage out per member, per RBAC group, or per
product surface, and `filter[]` to scope results; the parameter
descriptions list the supported dimensions. Requires an API key with the
`read:analytics` scope. `starting_date` / `ending_date` select
range-rollup mode like `/skills`.

### Query parameters

- `date: optional string`

  UTC date in YYYY-MM-DD format. The day to get plugin usage for. Data is typically available with a 1-day lag (varies by query; the error for a too-recent date names the latest available day) and may be revised by a few percent over the following days. No earlier than 2026-01-01.

  format: date

- `ending_date: optional string`

  UTC date in YYYY-MM-DD format. End of the date range (exclusive); only valid with `starting_date`. Data is typically available with a 1-day lag (varies by query; the error for a too-recent date names the latest available day), so this can be at most today — which is also the default when omitted, resolved once when the first page is served and reused for the rest of the pagination sequence. At most 366 days after `starting_date`.

  format: date

- `"filter[]": optional array of string`

  Filters as `dimension:value`, e.g. `filter[]=rbac_group_id:{id}`. Repeat the param for OR within a dimension and across dimensions for AND. Supported dimensions on this endpoint: `plugin_name`, `product`, `rbac_group_id`, `user_id`. Value forms: `plugin_name` matches case-insensitively; `product` is `chat_cowork_unified`, `claude_code`, or `cowork` (the only surfaces with plugin attribution); `rbac_group_id` takes the tagged id (`rbac_group_...`, as emitted in responses and by the spend-limits API) or a bare group UUID, and matches users who held the group at any point during each covered UTC day (time-of-usage attribution); `user_id` takes a tagged user id (`user_...`), as emitted in responses. An unsupported dimension returns 400. At most 100 entries. `chat_cowork_unified` is accepted as a `product` value only where Chat and Cowork unified is available.

  maxItems: 100

- `"group_by[]": optional array of AnalyticsPluginGroupBy`

  Dimensions to break results out by (e.g. `group_by[]=user_id`). Supported on this endpoint: `product`, `rbac_group_id`, `user_id`. On this endpoint `product` takes the values `chat_cowork_unified`, `claude_code`, or `cowork` only (the surfaces with plugin attribution). Grouped rows carry the requested dimension values as additional fields and paginate like ungrouped responses via `next_page`; an unsupported dimension returns 400. `rbac_group_id` attributes a user to every group they held at any point during each covered UTC day, so grouped rows are not an exclusive partition and can sum above org-level totals. At most 100 entries.

  maxItems: 100

  - `"product"`

  - `"rbac_group_id"`

  - `"user_id"`

- `limit: optional number`

  Number of results per page (1-1000, default 100).

  minimum: 1, maximum: 1000

- `order: optional AnalyticsOrder`

  Sort direction: `asc` or `desc`. Defaults to `asc` for the endpoint's sort column and to `desc` when `order_by` names a metric (a top-N ranking). Applies to `order_by`, or to the endpoint's default sort field when `order_by` is omitted.

  - `"asc"`

  - `"desc"`

- `order_by: optional string`

  Sort field. Supported on this endpoint: `plugin_name`, `distinct_user_count`, `install_count`, `invocation_count`. An unsupported value returns 400. The default is `plugin_name`. Sending it, or `order` without `order_by`, returns 400 if the request also has `group_by[]` or a filter on `product`, `rbac_group_id`, or `user_id`.

- `page: optional string`

  Opaque cursor from a previous response's `next_page` field.

- `starting_date: optional string`

  UTC date in YYYY-MM-DD format. Start of a date range (inclusive). Enables rollup mode: one row per entity aggregated over the whole range — addable counters are summed across days, and a distinct count is never summed where summing could double-count (a field's range value is recomputed exactly over the window, approximate with typical error under 2%, null, or — for the creation-event counts, whose per-day values cannot overlap — a per-day sum that is itself exact; each field's own description says which). Use either `date` or `starting_date`, not both. Data is typically available with a 1-day lag (varies by query; the error for a too-recent date names the latest available day) and may be revised by a few percent over the following days. No earlier than 2026-01-01.

  format: date

### Headers

- `"anthropic-version": optional string`

  The version of the Claude API you want to use.

  Read more about versioning and our version history [here](https://platform.claude.com/docs/en/api/versioning?sdk=http).

### Returns

- `data: array of AnalyticsPluginActivity`

  - `claude_code_metrics: AnalyticsPluginClaudeCodeMetrics`

    Claude Code activity metrics for a single plugin on a given day.

    - `distinct_session_plugin_used_count: number or null`

      Number of distinct Claude Code sessions in which the plugin was invoked. Null on aggregated rows where a distinct count cannot be computed.

  - `cowork_metrics: AnalyticsPluginCoworkMetrics`

    Cowork activity metrics for a single plugin on a given day.

    - `distinct_session_plugin_used_count: number or null`

      Number of distinct Cowork sessions in which the plugin was invoked. Null on aggregated rows where a distinct count cannot be computed.

  - `distinct_user_count: number`

    Number of distinct users with recorded install or invocation activity for the plugin on the requested day (install-only users count), or, in date-range mode, over the requested window — recomputed as an exact distinct count over the window, never a sum of per-day values.

  - `install_count: number or null`

    Number of distinct users who installed the plugin on the requested day, or, in date-range mode, over the requested window — recomputed as an exact distinct count over the window, never a sum of per-day values.

  - `invocation_count: number`

    Number of plugin invocations on the requested day

  - `organization_plugin_id: string or null`

    ID of the organization's own plugin that matches this row, or null if there's no match or the ID is unknown. The Plugins API uses the same ID. Usage reported for this ID may include other plugins with the same name. A future API version will move this ID to `plugin_id`.

  - `plugin_id: string or null`

    Same as `qualified_plugin_name`. A future API version will return the plugin's ID here instead.

  - `plugin_name: string`

    Name of the plugin

  - `qualified_plugin_name: string or null`

    Plugin and marketplace name (e.g. `serena@claude-plugins-official`). Null if it isn't known.

  - `chat_cowork_unified_metrics: optional AnalyticsPluginChatCoworkUnifiedMetrics or null`

    Plugin use recorded while members had Chat and Cowork unified (Cowork's features inside claude.ai chat) turned on. A count is null in date-range mode where it cannot be computed. Omitted from the response where Chat and Cowork unified is not available.

    - `distinct_session_plugin_used_count: number or null`

      Same measure as `cowork_metrics.distinct_session_plugin_used_count`, for activity recorded while members had Chat and Cowork unified turned on. Null on aggregated rows where a distinct count cannot be computed.

  - `product: optional string or null`

    Product that produced this row's activity: one of `chat`, `claude_code`, `cowork`, `office_agent`, or `chat_cowork_unified` (Chat and Cowork unified). These are the canonical Cost & Usage product names; an `office_agent` row's per-surface breakdown is in its `office_metrics`. On `/plugins` only `cowork`, `claude_code` and `chat_cowork_unified` occur (the only surfaces with plugin attribution); on `/artifacts` only `chat`, `claude_code`, `cowork` and `chat_cowork_unified` occur (the surfaces that create artifacts); `/apps/chat/projects` does not support the product dimension (a `product` entry in `group_by[]` or `filter[]` there is rejected). Present only when the request grouped by `product`.

  - `rbac_group_id: optional string or null`

    Tagged RBAC group identifier (`rbac_group_...`), matching the spend-limits API spelling. Present only when the request grouped by `rbac_group_id`.

  - `rbac_group_name: optional string or null`

    Resolved RBAC group display name, alongside `rbac_group_id` when name resolution is available. Null if the group has been deleted or its name could not be resolved; `rbac_group_id` remains the stable key.

  - `user_id: optional string or null`

    Tagged user identifier (e.g. `user_...`). Present only when the request grouped by `user_id`.

- `next_page: string or null`

  Opaque cursor for the next page, or null if no more results

### Example

```bash
curl https://api.anthropic.com/v1/organizations/analytics/plugins \
    -H 'anthropic-version: 2026-10-21' \
    -H "Authorization: Bearer $ANTHROPIC_API_KEY"
```

#### Response (200)

```json
{
  "data": [
    {
      "claude_code_metrics": {
        "distinct_session_plugin_used_count": 0
      },
      "cowork_metrics": {
        "distinct_session_plugin_used_count": 0
      },
      "distinct_user_count": 0,
      "install_count": 0,
      "invocation_count": 0,
      "organization_plugin_id": "organization_plugin_id",
      "plugin_id": "plugin_id",
      "plugin_name": "plugin_name",
      "qualified_plugin_name": "qualified_plugin_name",
      "chat_cowork_unified_metrics": {
        "distinct_session_plugin_used_count": 0
      },
      "product": "product",
      "rbac_group_id": "rbac_group_id",
      "rbac_group_name": "rbac_group_name",
      "user_id": "user_id"
    }
  ],
  "next_page": "next_page"
}
```