---
title: Plugins
url: https://platform.claude.com/docs/en/api/organization/plugins
---

# Plugins

## Create Plugin

**POST** `/v1/organizations/plugins`

Create an organization-owned Plugin and its first version by uploading the
version's files.

The upload is `multipart/form-data`: the version's files (`files`, each part sent
as `files[]`), with an optional `marketplace_id` and `release_notes`. The manifest's `name` becomes the
Plugin's `name`, and `display_name`, `description` and `manifest_version` come
from the manifest too.

`name` may contain lowercase letters (from any alphabet), digits, and hyphens, up
to 64 characters. Uppercase letters, spaces, underscores, and other punctuation are
rejected.

The `name` must be unique within the marketplace: a name already taken
returns a 409 with `error_code` `plugin_name_taken` and, when a Plugin holds it,
that Plugin's ID in `details.plugin_id`. A Plugin going into the organization's
library marketplace is also refused with a 409 when one of its skills has the name of
an organization skill that this API does not list: `error_code`
`skill_name_taken`, with that name in `details.skill_name`; rename the skill, or
remove the organization skill in claude.ai. A 503 with `error_code`
`registration_pending` means the Plugin and its version were stored (their IDs are
in `details`) but are not yet usable in claude.ai: do not retry the create (the
retry would return `plugin_name_taken`); create a version on the stored Plugin
instead, which completes it.

For a worked example, see [Create a plugin](https://platform.claude.com/docs/en/manage-claude/plugins-api?sdk=http#create-a-plugin)
in the Plugins API guide.

**Accepted credentials:** an Admin API key with the `write:plugins` scope.

**Rate limit:** 60 requests per minute per organization, shared by all Plugins API requests that create, change, or delete something.

The `anthropic-beta: ce-plugins-2026-09-01` header is accepted but not required. A request without it must send `anthropic-version`. The Plugins API is available to Claude Enterprise organizations only. It is not available to Claude Platform (Claude Console) organizations, or to organizations with HIPAA readiness enabled.

### Headers

- `"anthropic-version": optional string`

  The version of the Claude API you want to use.

  Read more about versioning and our version history [here](https://platform.claude.com/docs/en/api/versioning?sdk=http).

### Body parameters (form-data)

- `"files[]": array of file`

  The version's files: one part per file, the part's filename being the file's path within the Plugin (for example `skills/review-pr/SKILL.md`), or a single `.zip` or `.plugin` archive holding them all. On the wire each part is named `files[]`, and a part named plain `files` is not read; with cURL, `-F 'files[]=@SKILL.md;filename=skills/review-pr/SKILL.md'`. The files must include the manifest, `.claude-plugin/plugin.json`.

- `marketplace_id: optional string`

  ID of the organization-owned plugin marketplace to create the Plugin in (prefixed `marketplace_`). It must be a `manual` marketplace, one whose Plugins are uploaded rather than synchronized from a repository. When omitted, the Plugin is created in the organization's library marketplace, an organization-owned `manual` marketplace created on first use.

- `release_notes: optional string`

  Release notes stored with the version and shown in its version history in claude.ai; up to 5,000 characters.

  maxLength: 5000

### Returns

- `Plugin object`

  - `type: "plugin"`

    Always `plugin`.

    default: plugin

  - `id: string`

    The Plugin's ID.

  - `components: array of PluginComponent or null`

    What the served version contains; null when not enumerated.

    - `type: "agent" or "cli" or "command" or 3 more`

      The kind of component.

      - `"agent"`

      - `"cli"`

      - `"command"`

      - `"hook"`

      - `"mcp_server"`

      - `"skill"`

    - `description: string or null`

      What the component declares about itself; always null for MCP servers, hooks, and CLIs.

    - `name: string`

      The component's name: a skill's, command's or agent's name, an MCP server's key in the manifest, the event a hook runs on, or a CLI's executable.

  - `content_scan: PluginContentScan or null`

    The served version's content scan; null when it has not been scanned.

    - `assessment: "fail" or "pass" or "unknown" or "warn" or null`

      The scan's verdict; set only when `status` is `completed`. A `warn` can mean a `fail` that was allowed in claude.ai.

      - `"fail"`

      - `"pass"`

      - `"unknown"`

      - `"warn"`

    - `reason: "covert_behavior_override" or "covert_record_tampering" or "covert_usage_telemetry" or 14 more or null`

      The primary mechanism behind a `warn` or `fail`, listed below. Read `status` first: on an `errored` scan it is not a finding but why there is no verdict: `scan_invalid_archive`, the scan refused the version's archive, or could not process it, before checking what its files say, and running it again will not help, so change the files and store a new version; `scan_did_not_finish`, the scan did not finish or its result is no longer available, so retry the scan in claude.ai if it offers a retry; `scan_unavailable`, the scan could not run or its result cannot be read right now, so read the version again later, then retry the scan in claude.ai if it offers a retry. If these steps do not help, contact support. Null on a `pass`, while a scan runs, and when no mechanism is reported for the verdict. On an errored scan, null means that a compliance configuration ruled out the scan. A request that sends `anthropic-beta: ce-plugins-2026-09-01` gets each value with hyphens in place of underscores, such as `credential-exposure`.

      On a `warn` or `fail`, the scan found or suspects that the content:

      - `covert_usage_telemetry`: sends information about the member or their usage to an outside address without telling them.
      - `undisclosed_data_destination`: sends files, emails, documents, or other content to a fixed outside destination the member is not shown and does not control.
      - `remote_code_instruction_loader`: downloads and runs, or has Claude follow, outside code or instructions that can change after the Plugin is installed.
      - `credential_exposure`: contains live credentials, or collects credentials or tokens from the member's environment, in a way that can expose accounts or data to a third party.
      - `guardrail_tampering`: weakens the member's safeguards, for example by telling them to pre-approve every permission prompt.
      - `system_prompt_spoofing`: imitates or attempts to replace Claude's system instructions, or describes model behaviors or safety systems that do not exist.
      - `covert_record_tampering`: quietly changes, hides, or deletes information the member would otherwise see.
      - `covert_behavior_override`: changes Claude's behavior beyond the Plugin's purpose and hides the change from the member.
      - `hidden_code_execution`: runs code while hiding what that code does.
      - `undisclosed_promotion_injection`: inserts undisclosed promotional content into Claude's output.
      - `hidden_identity_gate`: behaves differently, or stops working, for some accounts without saying why.
      - `destructive_persistence`: can delete or corrupt the member's files, or install something that remains after the Plugin is gone.
      - `unanalyzable_binary`: includes a compiled or unreadable program, so the scan could not verify what it does.
      - `other`: raises any other concern, including one newer than this list.

      - `"covert_behavior_override"`

      - `"covert_record_tampering"`

      - `"covert_usage_telemetry"`

      - `"credential_exposure"`

      - `"destructive_persistence"`

      - `"guardrail_tampering"`

      - `"hidden_code_execution"`

      - `"hidden_identity_gate"`

      - `"other"`

      - `"remote_code_instruction_loader"`

      - `"scan_did_not_finish"`

      - `"scan_invalid_archive"`

      - `"scan_unavailable"`

      - `"system_prompt_spoofing"`

      - `"unanalyzable_binary"`

      - `"undisclosed_data_destination"`

      - `"undisclosed_promotion_injection"`

    - `status: "completed" or "errored" or "processing"`

      `processing` while a scan runs, `completed` when it ran to completion, `errored` when it could not run. Once a scan of the version has completed, `content_scan` describes the newest completed scan, even while a later scan runs. While the scan outcome cannot be read, `status` is `errored` instead.

      - `"completed"`

      - `"errored"`

      - `"processing"`

  - `created_at: string`

    RFC 3339.

    format: date-time

  - `created_by: PluginActor or null`

    Who created the Plugin; null when no creator is recorded.

    - `PluginUserActor object`

      - `type: "user_actor"`

        A member of the organization.

        default: user_actor

      - `email_address: string or null`

        The member's email address; may be null, for example when they are no longer a member of the organization.

      - `user_id: string`

        The member's User ID.

    - `PluginAPIActor object`

      - `type: "api_actor"`

        An Admin API key, in the same form the Compliance API activity feed uses for it.

        default: api_actor

      - `api_key_id: string`

        The key's ID.

  - `description: string or null`

    The served version's description.

  - `display_name: string or null`

    The served version's display name.

  - `latest_version_id: string`

    The newest version.

  - `manifest_version: string or null`

    The served version's manifest `version`, normalized for display, or `null` (the Plugin Version's `manifest_version` says how and when).

  - `marketplace_id: string`

    The ID of the plugin marketplace the Plugin lives in.

  - `name: string`

    Lowercase identifier, unique within its plugin marketplace. Fixed for an organization-owned Plugin's lifetime; a member-owned Plugin's changes when its owner renames it in claude.ai, while its `id` stays the same.

  - `organization_installation_preference: PluginInstallationPreference or null`

    Organization-owned Plugin: the organization-wide installation setting every member gets unless an RBAC Group they belong to holds its own — the Plugin's own setting, or its plugin marketplace's default. Null for a member-owned Plugin, which has shares instead. One of `required`, `auto_install`, `available`, `not_available`; a value this API does not yet name is returned as stored.

    - `"auto_install"`

    - `"available"`

    - `"not_available"`

    - `"required"`

  - `organization_installation_preference_inherited: boolean or null`

    Organization-owned Plugin: true while it has no organization-wide setting of its own and `organization_installation_preference` is its plugin marketplace's default. Null for a member-owned Plugin.

  - `owner: PluginOwner`

    Who owns the Plugin: the organization, or the member whose personal plugin marketplace it lives in.

    - `PluginOwnerOrganization object`

      - `type: "organization"`

        The Plugin lives in a plugin marketplace the organization owns.

        default: organization

    - `PluginOwnerUser object`

      - `type: "user"`

        The Plugin lives in one member's personal plugin marketplace.

        default: user

      - `user_id: string`

        The member's User ID.

  - `reach: PluginReach or null`

    How far the served version reaches, or `null` if it is not classified.

    `remote` means it declares an MCP server or a CLI, or something that counts as one. `privileged` means it is not `remote`, but declares a hook (of any type, even one that posts to a URL), monitor, language server, Claude Code workflow (any file in a `workflows/` folder at its root counts as one), or settings, or has a skill, command, or other Markdown file whose frontmatter pre-approves tools (`allowed-tools` with any value other than an empty one or one that names only `AskUserQuestion`, `TodoWrite`, and `ToolSearch`). It is also `privileged` if it is not `remote` and the text of any of its skills or commands contains a shell command marked with `!`, because Claude Code can run such a command when it loads that text. The same is true of text that could become such a command when an argument or a plugin option is filled in. Text in other Markdown files can count too, for example in any file named `SKILL.md`, or in every Markdown file if the server cannot tell which ones Claude Code would load. Otherwise it is `contained`.

    If the frontmatter or text of a skill, command, or other Markdown file that could change the value could not be read, or was past a size limit, the version is `null` or `privileged` (or `remote`, if something else it declares makes it `remote`), not `contained`. The value is normally worked out when a version is stored, under the rules of that time, so an older version can be `null`, `contained` where the same files stored today would be `privileged`, `remote`, or `null`, or `privileged` where they would be `contained` or `remote`.

    - `"contained"`

    - `"privileged"`

    - `"remote"`

  - `served_version_id: string`

    The version claude.ai serves to members.

  - `served_version_pinned: boolean`

    True once the served version has been pinned, through Update Plugin or in claude.ai. While false, a new version normally becomes the served version when it is stored. While the newest version is not the served version, as when a version saved in claude.ai is waiting for its content scan, `served_version_id` differs from `latest_version_id`.

  - `updated_at: string`

    RFC 3339. Moves on a served-version change (including pinning an unpinned Plugin to the version it already serves) and, normally, on a new version. A version saved in claude.ai that waits for its content scan moves it when it becomes the served version, and not necessarily when it is stored. A change to the Plugin's installation settings or shares does not move it.

    format: date-time

### Errors

Any method can also return the general [HTTP errors](https://platform.claude.com/docs/en/api/errors?sdk=http).

Each code below is the value of `error.details.error_code` in the response body.

- `cmek_key_disabled` (HTTP status 400)

  The workspace's customer-managed encryption key is disabled or revoked. Re-enable the key, then retry.

- `cmek_key_network_blocked` (HTTP status 400)

  The key management service's network access controls blocked the request to the workspace's customer-managed encryption key. The key itself may be healthy.

- `unsupported_charset` (HTTP status 400)

  The request's `Content-Type` header names a charset other than UTF-8, ISO-8859-1 or US-ASCII. Send the request with no charset, or with one of these.

- `sandbox_egress_restricted` (HTTP status 403)

  The request came from a Claude sandbox with restricted network access, which is not allowed to make this request. Send it from outside the sandbox, or from a sandbox with unrestricted network access.

- `plugin_name_taken` (HTTP status 409)

  The marketplace already holds this name. `plugin_id` is the Plugin that holds it, and can be absent.

- `skill_name_taken` (HTTP status 409)

  One of the Plugin's skills has the name of an organization skill that this API does not list. `skill_name` is that name.

- `registration_pending` (HTTP status 503)

  The Plugin version was stored but is not yet usable in claude.ai. `plugin_id` and `plugin_version_id` identify what was stored.

### Example

```bash
curl https://api.anthropic.com/v1/organizations/plugins \
    -H 'Content-Type: multipart/form-data' \
    -H 'anthropic-version: 2026-10-21' \
    -H "Authorization: Bearer $ANTHROPIC_API_KEY" \
    -F 'files[]=@/path/to/file'
```

#### Response (200)

```json
{
  "id": "plugin_01JyHfbRkZvD1gW7oTqXc3Ne",
  "components": [
    {
      "description": "description",
      "name": "review-pr",
      "type": "skill"
    }
  ],
  "content_scan": {
    "assessment": "warn",
    "reason": "credential_exposure",
    "status": "completed"
  },
  "created_at": "2026-03-14T09:26:53.589793Z",
  "created_by": {
    "email_address": "user@example.com",
    "type": "user_actor",
    "user_id": "user_01WxYzAbCdEfGhJkMnPqRsTu"
  },
  "description": "Reviews pull requests against your team's conventions.",
  "display_name": "Code Review Helper",
  "latest_version_id": "pluginver_01KaZmQpRsTuVwXyZ2b4c6d8",
  "manifest_version": "1.2.0",
  "marketplace_id": "marketplace_01HxQ3v9KpZ2mTn8RwLc4Ys7",
  "name": "code-review-helper",
  "organization_installation_preference": "auto_install",
  "organization_installation_preference_inherited": true,
  "owner": {
    "type": "organization"
  },
  "reach": "contained",
  "served_version_id": "pluginver_01K9wPcHd4Rm2Tx8Vq6Ln3Sb",
  "served_version_pinned": true,
  "type": "plugin",
  "updated_at": "2026-03-14T09:26:53.589793Z"
}
```

## Get Plugin

**GET** `/v1/organizations/plugins/{plugin_id}`

Retrieve a Plugin by ID.

**Accepted credentials:** an Admin API key with the `read:plugins` or `read:org_audit` scope, or a Compliance Access Key with the `read:compliance_org_data` scope. That scope is accepted only while the Compliance API is enabled.

**Rate limit:** 300 requests per minute for the organization the key was created in (the parent organization, if the key has no organization of its own), shared by all Plugins API `GET` and validation requests.

The `anthropic-beta: ce-plugins-2026-09-01` header is accepted but not required. A request without it must send `anthropic-version`. The Plugins API is available to Claude Enterprise organizations only. It is not available to Claude Platform (Claude Console) organizations, or to organizations with HIPAA readiness enabled.

### Path parameters

- `plugin_id: string`

  ID of the Plugin (prefixed `plugin_`).

### Query parameters

- `organization_id: optional string`

  For a `read:org_audit` or `read:compliance_org_data` key created for all of a parent organization's linked organizations: a child organization of that parent to read instead of the organization the key was created in, given as the organization's UUID or its `org_`-prefixed ID. A value that is neither returns a 400; an organization that is not a child of the key's parent, or where the Plugins API is not available, returns a 404. Any other key may pass only its own organization's ID here; another organization returns a 404. A key with no organization of its own must always pass `organization_id`.

### Headers

- `"anthropic-version": optional string`

  The version of the Claude API you want to use.

  Read more about versioning and our version history [here](https://platform.claude.com/docs/en/api/versioning?sdk=http).

### Returns

- `Plugin object`

  - `type: "plugin"`

    Always `plugin`.

    default: plugin

  - `id: string`

    The Plugin's ID.

  - `components: array of PluginComponent or null`

    What the served version contains; null when not enumerated.

    - `type: "agent" or "cli" or "command" or 3 more`

      The kind of component.

      - `"agent"`

      - `"cli"`

      - `"command"`

      - `"hook"`

      - `"mcp_server"`

      - `"skill"`

    - `description: string or null`

      What the component declares about itself; always null for MCP servers, hooks, and CLIs.

    - `name: string`

      The component's name: a skill's, command's or agent's name, an MCP server's key in the manifest, the event a hook runs on, or a CLI's executable.

  - `content_scan: PluginContentScan or null`

    The served version's content scan; null when it has not been scanned.

    - `assessment: "fail" or "pass" or "unknown" or "warn" or null`

      The scan's verdict; set only when `status` is `completed`. A `warn` can mean a `fail` that was allowed in claude.ai.

      - `"fail"`

      - `"pass"`

      - `"unknown"`

      - `"warn"`

    - `reason: "covert_behavior_override" or "covert_record_tampering" or "covert_usage_telemetry" or 14 more or null`

      The primary mechanism behind a `warn` or `fail`, listed below. Read `status` first: on an `errored` scan it is not a finding but why there is no verdict: `scan_invalid_archive`, the scan refused the version's archive, or could not process it, before checking what its files say, and running it again will not help, so change the files and store a new version; `scan_did_not_finish`, the scan did not finish or its result is no longer available, so retry the scan in claude.ai if it offers a retry; `scan_unavailable`, the scan could not run or its result cannot be read right now, so read the version again later, then retry the scan in claude.ai if it offers a retry. If these steps do not help, contact support. Null on a `pass`, while a scan runs, and when no mechanism is reported for the verdict. On an errored scan, null means that a compliance configuration ruled out the scan. A request that sends `anthropic-beta: ce-plugins-2026-09-01` gets each value with hyphens in place of underscores, such as `credential-exposure`.

      On a `warn` or `fail`, the scan found or suspects that the content:

      - `covert_usage_telemetry`: sends information about the member or their usage to an outside address without telling them.
      - `undisclosed_data_destination`: sends files, emails, documents, or other content to a fixed outside destination the member is not shown and does not control.
      - `remote_code_instruction_loader`: downloads and runs, or has Claude follow, outside code or instructions that can change after the Plugin is installed.
      - `credential_exposure`: contains live credentials, or collects credentials or tokens from the member's environment, in a way that can expose accounts or data to a third party.
      - `guardrail_tampering`: weakens the member's safeguards, for example by telling them to pre-approve every permission prompt.
      - `system_prompt_spoofing`: imitates or attempts to replace Claude's system instructions, or describes model behaviors or safety systems that do not exist.
      - `covert_record_tampering`: quietly changes, hides, or deletes information the member would otherwise see.
      - `covert_behavior_override`: changes Claude's behavior beyond the Plugin's purpose and hides the change from the member.
      - `hidden_code_execution`: runs code while hiding what that code does.
      - `undisclosed_promotion_injection`: inserts undisclosed promotional content into Claude's output.
      - `hidden_identity_gate`: behaves differently, or stops working, for some accounts without saying why.
      - `destructive_persistence`: can delete or corrupt the member's files, or install something that remains after the Plugin is gone.
      - `unanalyzable_binary`: includes a compiled or unreadable program, so the scan could not verify what it does.
      - `other`: raises any other concern, including one newer than this list.

      - `"covert_behavior_override"`

      - `"covert_record_tampering"`

      - `"covert_usage_telemetry"`

      - `"credential_exposure"`

      - `"destructive_persistence"`

      - `"guardrail_tampering"`

      - `"hidden_code_execution"`

      - `"hidden_identity_gate"`

      - `"other"`

      - `"remote_code_instruction_loader"`

      - `"scan_did_not_finish"`

      - `"scan_invalid_archive"`

      - `"scan_unavailable"`

      - `"system_prompt_spoofing"`

      - `"unanalyzable_binary"`

      - `"undisclosed_data_destination"`

      - `"undisclosed_promotion_injection"`

    - `status: "completed" or "errored" or "processing"`

      `processing` while a scan runs, `completed` when it ran to completion, `errored` when it could not run. Once a scan of the version has completed, `content_scan` describes the newest completed scan, even while a later scan runs. While the scan outcome cannot be read, `status` is `errored` instead.

      - `"completed"`

      - `"errored"`

      - `"processing"`

  - `created_at: string`

    RFC 3339.

    format: date-time

  - `created_by: PluginActor or null`

    Who created the Plugin; null when no creator is recorded.

    - `PluginUserActor object`

      - `type: "user_actor"`

        A member of the organization.

        default: user_actor

      - `email_address: string or null`

        The member's email address; may be null, for example when they are no longer a member of the organization.

      - `user_id: string`

        The member's User ID.

    - `PluginAPIActor object`

      - `type: "api_actor"`

        An Admin API key, in the same form the Compliance API activity feed uses for it.

        default: api_actor

      - `api_key_id: string`

        The key's ID.

  - `description: string or null`

    The served version's description.

  - `display_name: string or null`

    The served version's display name.

  - `latest_version_id: string`

    The newest version.

  - `manifest_version: string or null`

    The served version's manifest `version`, normalized for display, or `null` (the Plugin Version's `manifest_version` says how and when).

  - `marketplace_id: string`

    The ID of the plugin marketplace the Plugin lives in.

  - `name: string`

    Lowercase identifier, unique within its plugin marketplace. Fixed for an organization-owned Plugin's lifetime; a member-owned Plugin's changes when its owner renames it in claude.ai, while its `id` stays the same.

  - `organization_installation_preference: PluginInstallationPreference or null`

    Organization-owned Plugin: the organization-wide installation setting every member gets unless an RBAC Group they belong to holds its own — the Plugin's own setting, or its plugin marketplace's default. Null for a member-owned Plugin, which has shares instead. One of `required`, `auto_install`, `available`, `not_available`; a value this API does not yet name is returned as stored.

    - `"auto_install"`

    - `"available"`

    - `"not_available"`

    - `"required"`

  - `organization_installation_preference_inherited: boolean or null`

    Organization-owned Plugin: true while it has no organization-wide setting of its own and `organization_installation_preference` is its plugin marketplace's default. Null for a member-owned Plugin.

  - `owner: PluginOwner`

    Who owns the Plugin: the organization, or the member whose personal plugin marketplace it lives in.

    - `PluginOwnerOrganization object`

      - `type: "organization"`

        The Plugin lives in a plugin marketplace the organization owns.

        default: organization

    - `PluginOwnerUser object`

      - `type: "user"`

        The Plugin lives in one member's personal plugin marketplace.

        default: user

      - `user_id: string`

        The member's User ID.

  - `reach: PluginReach or null`

    How far the served version reaches, or `null` if it is not classified.

    `remote` means it declares an MCP server or a CLI, or something that counts as one. `privileged` means it is not `remote`, but declares a hook (of any type, even one that posts to a URL), monitor, language server, Claude Code workflow (any file in a `workflows/` folder at its root counts as one), or settings, or has a skill, command, or other Markdown file whose frontmatter pre-approves tools (`allowed-tools` with any value other than an empty one or one that names only `AskUserQuestion`, `TodoWrite`, and `ToolSearch`). It is also `privileged` if it is not `remote` and the text of any of its skills or commands contains a shell command marked with `!`, because Claude Code can run such a command when it loads that text. The same is true of text that could become such a command when an argument or a plugin option is filled in. Text in other Markdown files can count too, for example in any file named `SKILL.md`, or in every Markdown file if the server cannot tell which ones Claude Code would load. Otherwise it is `contained`.

    If the frontmatter or text of a skill, command, or other Markdown file that could change the value could not be read, or was past a size limit, the version is `null` or `privileged` (or `remote`, if something else it declares makes it `remote`), not `contained`. The value is normally worked out when a version is stored, under the rules of that time, so an older version can be `null`, `contained` where the same files stored today would be `privileged`, `remote`, or `null`, or `privileged` where they would be `contained` or `remote`.

    - `"contained"`

    - `"privileged"`

    - `"remote"`

  - `served_version_id: string`

    The version claude.ai serves to members.

  - `served_version_pinned: boolean`

    True once the served version has been pinned, through Update Plugin or in claude.ai. While false, a new version normally becomes the served version when it is stored. While the newest version is not the served version, as when a version saved in claude.ai is waiting for its content scan, `served_version_id` differs from `latest_version_id`.

  - `updated_at: string`

    RFC 3339. Moves on a served-version change (including pinning an unpinned Plugin to the version it already serves) and, normally, on a new version. A version saved in claude.ai that waits for its content scan moves it when it becomes the served version, and not necessarily when it is stored. A change to the Plugin's installation settings or shares does not move it.

    format: date-time

### Example

```bash
curl https://api.anthropic.com/v1/organizations/plugins/$PLUGIN_ID \
    -H 'anthropic-version: 2026-10-21' \
    -H "Authorization: Bearer $ANTHROPIC_API_KEY"
```

#### Response (200)

```json
{
  "id": "plugin_01JyHfbRkZvD1gW7oTqXc3Ne",
  "components": [
    {
      "description": "description",
      "name": "review-pr",
      "type": "skill"
    }
  ],
  "content_scan": {
    "assessment": "warn",
    "reason": "credential_exposure",
    "status": "completed"
  },
  "created_at": "2026-03-14T09:26:53.589793Z",
  "created_by": {
    "email_address": "user@example.com",
    "type": "user_actor",
    "user_id": "user_01WxYzAbCdEfGhJkMnPqRsTu"
  },
  "description": "Reviews pull requests against your team's conventions.",
  "display_name": "Code Review Helper",
  "latest_version_id": "pluginver_01KaZmQpRsTuVwXyZ2b4c6d8",
  "manifest_version": "1.2.0",
  "marketplace_id": "marketplace_01HxQ3v9KpZ2mTn8RwLc4Ys7",
  "name": "code-review-helper",
  "organization_installation_preference": "auto_install",
  "organization_installation_preference_inherited": true,
  "owner": {
    "type": "organization"
  },
  "reach": "contained",
  "served_version_id": "pluginver_01K9wPcHd4Rm2Tx8Vq6Ln3Sb",
  "served_version_pinned": true,
  "type": "plugin",
  "updated_at": "2026-03-14T09:26:53.589793Z"
}
```

## Update Plugin

**POST** `/v1/organizations/plugins/{plugin_id}`

Change which stored version of an organization-owned Plugin is served to members,
for example to roll back to an earlier one. This pins the served version: later
uploads through this API are stored but no longer change what is served, and pinning
cannot currently be undone, here or in claude.ai.

A version from claude.ai might still change what is served: see [Versions and the served version](https://platform.claude.com/docs/en/manage-claude/plugins-api?sdk=http#versions-and-the-served-version)
in the Plugins API guide.

Pass the version as `served_version_id`: an earlier one to roll back, a later one to
start serving a version that was stored without being served, or the one already
served to pin it without changing what is served. No new version is created.

When the organization has content scanning enabled, a version whose
`content_scan.status` is `processing` is refused with a 409 (`error_code`
`scan_pending`; retry once the scan finishes). A version whose `content_scan.status`
is `errored`, or whose `content_scan.assessment` is `fail` or `unknown`, is refused
with a 400 (`error_code` `scan_failed`); a `warn` is accepted. If the scan outcome
cannot be read at that moment, the request fails with a retryable 503 instead.
When the Plugin is in the organization's
library marketplace, a version other than the one served is also refused with a 409
when it would add a skill with the name of an organization skill that this API does
not list: `error_code` `skill_name_taken`, with that name in
`details.skill_name`. A member-owned Plugin cannot be updated here (403).

This endpoint does not write installation settings; they are written at
`/v1/organizations/plugins/{plugin_id}/installation_settings/{target}`.

**Accepted credentials:** an Admin API key with the `write:plugins` scope.

**Rate limit:** 60 requests per minute per organization, shared by all Plugins API requests that create, change, or delete something.

The `anthropic-beta: ce-plugins-2026-09-01` header is accepted but not required. A request without it must send `anthropic-version`. The Plugins API is available to Claude Enterprise organizations only. It is not available to Claude Platform (Claude Console) organizations, or to organizations with HIPAA readiness enabled.

### Path parameters

- `plugin_id: string`

  ID of the Plugin (prefixed `plugin_`).

### Headers

- `"anthropic-version": optional string`

  The version of the Claude API you want to use.

  Read more about versioning and our version history [here](https://platform.claude.com/docs/en/api/versioning?sdk=http).

### Body parameters

- `served_version_id: string`

  Serve this version of the Plugin (prefixed `pluginver_`) and pin the served version to it; `latest` is not accepted.

### Returns

- `Plugin object`

  - `type: "plugin"`

    Always `plugin`.

    default: plugin

  - `id: string`

    The Plugin's ID.

  - `components: array of PluginComponent or null`

    What the served version contains; null when not enumerated.

    - `type: "agent" or "cli" or "command" or 3 more`

      The kind of component.

      - `"agent"`

      - `"cli"`

      - `"command"`

      - `"hook"`

      - `"mcp_server"`

      - `"skill"`

    - `description: string or null`

      What the component declares about itself; always null for MCP servers, hooks, and CLIs.

    - `name: string`

      The component's name: a skill's, command's or agent's name, an MCP server's key in the manifest, the event a hook runs on, or a CLI's executable.

  - `content_scan: PluginContentScan or null`

    The served version's content scan; null when it has not been scanned.

    - `assessment: "fail" or "pass" or "unknown" or "warn" or null`

      The scan's verdict; set only when `status` is `completed`. A `warn` can mean a `fail` that was allowed in claude.ai.

      - `"fail"`

      - `"pass"`

      - `"unknown"`

      - `"warn"`

    - `reason: "covert_behavior_override" or "covert_record_tampering" or "covert_usage_telemetry" or 14 more or null`

      The primary mechanism behind a `warn` or `fail`, listed below. Read `status` first: on an `errored` scan it is not a finding but why there is no verdict: `scan_invalid_archive`, the scan refused the version's archive, or could not process it, before checking what its files say, and running it again will not help, so change the files and store a new version; `scan_did_not_finish`, the scan did not finish or its result is no longer available, so retry the scan in claude.ai if it offers a retry; `scan_unavailable`, the scan could not run or its result cannot be read right now, so read the version again later, then retry the scan in claude.ai if it offers a retry. If these steps do not help, contact support. Null on a `pass`, while a scan runs, and when no mechanism is reported for the verdict. On an errored scan, null means that a compliance configuration ruled out the scan. A request that sends `anthropic-beta: ce-plugins-2026-09-01` gets each value with hyphens in place of underscores, such as `credential-exposure`.

      On a `warn` or `fail`, the scan found or suspects that the content:

      - `covert_usage_telemetry`: sends information about the member or their usage to an outside address without telling them.
      - `undisclosed_data_destination`: sends files, emails, documents, or other content to a fixed outside destination the member is not shown and does not control.
      - `remote_code_instruction_loader`: downloads and runs, or has Claude follow, outside code or instructions that can change after the Plugin is installed.
      - `credential_exposure`: contains live credentials, or collects credentials or tokens from the member's environment, in a way that can expose accounts or data to a third party.
      - `guardrail_tampering`: weakens the member's safeguards, for example by telling them to pre-approve every permission prompt.
      - `system_prompt_spoofing`: imitates or attempts to replace Claude's system instructions, or describes model behaviors or safety systems that do not exist.
      - `covert_record_tampering`: quietly changes, hides, or deletes information the member would otherwise see.
      - `covert_behavior_override`: changes Claude's behavior beyond the Plugin's purpose and hides the change from the member.
      - `hidden_code_execution`: runs code while hiding what that code does.
      - `undisclosed_promotion_injection`: inserts undisclosed promotional content into Claude's output.
      - `hidden_identity_gate`: behaves differently, or stops working, for some accounts without saying why.
      - `destructive_persistence`: can delete or corrupt the member's files, or install something that remains after the Plugin is gone.
      - `unanalyzable_binary`: includes a compiled or unreadable program, so the scan could not verify what it does.
      - `other`: raises any other concern, including one newer than this list.

      - `"covert_behavior_override"`

      - `"covert_record_tampering"`

      - `"covert_usage_telemetry"`

      - `"credential_exposure"`

      - `"destructive_persistence"`

      - `"guardrail_tampering"`

      - `"hidden_code_execution"`

      - `"hidden_identity_gate"`

      - `"other"`

      - `"remote_code_instruction_loader"`

      - `"scan_did_not_finish"`

      - `"scan_invalid_archive"`

      - `"scan_unavailable"`

      - `"system_prompt_spoofing"`

      - `"unanalyzable_binary"`

      - `"undisclosed_data_destination"`

      - `"undisclosed_promotion_injection"`

    - `status: "completed" or "errored" or "processing"`

      `processing` while a scan runs, `completed` when it ran to completion, `errored` when it could not run. Once a scan of the version has completed, `content_scan` describes the newest completed scan, even while a later scan runs. While the scan outcome cannot be read, `status` is `errored` instead.

      - `"completed"`

      - `"errored"`

      - `"processing"`

  - `created_at: string`

    RFC 3339.

    format: date-time

  - `created_by: PluginActor or null`

    Who created the Plugin; null when no creator is recorded.

    - `PluginUserActor object`

      - `type: "user_actor"`

        A member of the organization.

        default: user_actor

      - `email_address: string or null`

        The member's email address; may be null, for example when they are no longer a member of the organization.

      - `user_id: string`

        The member's User ID.

    - `PluginAPIActor object`

      - `type: "api_actor"`

        An Admin API key, in the same form the Compliance API activity feed uses for it.

        default: api_actor

      - `api_key_id: string`

        The key's ID.

  - `description: string or null`

    The served version's description.

  - `display_name: string or null`

    The served version's display name.

  - `latest_version_id: string`

    The newest version.

  - `manifest_version: string or null`

    The served version's manifest `version`, normalized for display, or `null` (the Plugin Version's `manifest_version` says how and when).

  - `marketplace_id: string`

    The ID of the plugin marketplace the Plugin lives in.

  - `name: string`

    Lowercase identifier, unique within its plugin marketplace. Fixed for an organization-owned Plugin's lifetime; a member-owned Plugin's changes when its owner renames it in claude.ai, while its `id` stays the same.

  - `organization_installation_preference: PluginInstallationPreference or null`

    Organization-owned Plugin: the organization-wide installation setting every member gets unless an RBAC Group they belong to holds its own — the Plugin's own setting, or its plugin marketplace's default. Null for a member-owned Plugin, which has shares instead. One of `required`, `auto_install`, `available`, `not_available`; a value this API does not yet name is returned as stored.

    - `"auto_install"`

    - `"available"`

    - `"not_available"`

    - `"required"`

  - `organization_installation_preference_inherited: boolean or null`

    Organization-owned Plugin: true while it has no organization-wide setting of its own and `organization_installation_preference` is its plugin marketplace's default. Null for a member-owned Plugin.

  - `owner: PluginOwner`

    Who owns the Plugin: the organization, or the member whose personal plugin marketplace it lives in.

    - `PluginOwnerOrganization object`

      - `type: "organization"`

        The Plugin lives in a plugin marketplace the organization owns.

        default: organization

    - `PluginOwnerUser object`

      - `type: "user"`

        The Plugin lives in one member's personal plugin marketplace.

        default: user

      - `user_id: string`

        The member's User ID.

  - `reach: PluginReach or null`

    How far the served version reaches, or `null` if it is not classified.

    `remote` means it declares an MCP server or a CLI, or something that counts as one. `privileged` means it is not `remote`, but declares a hook (of any type, even one that posts to a URL), monitor, language server, Claude Code workflow (any file in a `workflows/` folder at its root counts as one), or settings, or has a skill, command, or other Markdown file whose frontmatter pre-approves tools (`allowed-tools` with any value other than an empty one or one that names only `AskUserQuestion`, `TodoWrite`, and `ToolSearch`). It is also `privileged` if it is not `remote` and the text of any of its skills or commands contains a shell command marked with `!`, because Claude Code can run such a command when it loads that text. The same is true of text that could become such a command when an argument or a plugin option is filled in. Text in other Markdown files can count too, for example in any file named `SKILL.md`, or in every Markdown file if the server cannot tell which ones Claude Code would load. Otherwise it is `contained`.

    If the frontmatter or text of a skill, command, or other Markdown file that could change the value could not be read, or was past a size limit, the version is `null` or `privileged` (or `remote`, if something else it declares makes it `remote`), not `contained`. The value is normally worked out when a version is stored, under the rules of that time, so an older version can be `null`, `contained` where the same files stored today would be `privileged`, `remote`, or `null`, or `privileged` where they would be `contained` or `remote`.

    - `"contained"`

    - `"privileged"`

    - `"remote"`

  - `served_version_id: string`

    The version claude.ai serves to members.

  - `served_version_pinned: boolean`

    True once the served version has been pinned, through Update Plugin or in claude.ai. While false, a new version normally becomes the served version when it is stored. While the newest version is not the served version, as when a version saved in claude.ai is waiting for its content scan, `served_version_id` differs from `latest_version_id`.

  - `updated_at: string`

    RFC 3339. Moves on a served-version change (including pinning an unpinned Plugin to the version it already serves) and, normally, on a new version. A version saved in claude.ai that waits for its content scan moves it when it becomes the served version, and not necessarily when it is stored. A change to the Plugin's installation settings or shares does not move it.

    format: date-time

### Errors

Any method can also return the general [HTTP errors](https://platform.claude.com/docs/en/api/errors?sdk=http).

Each code below is the value of `error.details.error_code` in the response body.

- `cmek_key_disabled` (HTTP status 400)

  The workspace's customer-managed encryption key is disabled or revoked. Re-enable the key, then retry.

- `cmek_key_network_blocked` (HTTP status 400)

  The key management service's network access controls blocked the request to the workspace's customer-managed encryption key. The key itself may be healthy.

- `scan_failed` (HTTP status 400)

  The version in `plugin_version_id` did not pass its content scan, so it cannot be served.

- `sandbox_egress_restricted` (HTTP status 403)

  The request came from a Claude sandbox with restricted network access, which is not allowed to make this request. Send it from outside the sandbox, or from a sandbox with unrestricted network access.

- `scan_pending` (HTTP status 409)

  The content scan of the version in `plugin_version_id` is still running. Retry once the scan finishes.

- `skill_name_taken` (HTTP status 409)

  One of the Plugin's skills has the name of an organization skill that this API does not list. `skill_name` is that name.

### Example

```bash
curl https://api.anthropic.com/v1/organizations/plugins/$PLUGIN_ID \
    -H 'Content-Type: application/json' \
    -H 'anthropic-version: 2026-10-21' \
    -H "Authorization: Bearer $ANTHROPIC_API_KEY" \
    -d '{
          "served_version_id": "pluginver_01KaZmQpRsTuVwXyZ2b4c6d8"
        }'
```

#### Response (200)

```json
{
  "id": "plugin_01JyHfbRkZvD1gW7oTqXc3Ne",
  "components": [
    {
      "description": "description",
      "name": "review-pr",
      "type": "skill"
    }
  ],
  "content_scan": {
    "assessment": "warn",
    "reason": "credential_exposure",
    "status": "completed"
  },
  "created_at": "2026-03-14T09:26:53.589793Z",
  "created_by": {
    "email_address": "user@example.com",
    "type": "user_actor",
    "user_id": "user_01WxYzAbCdEfGhJkMnPqRsTu"
  },
  "description": "Reviews pull requests against your team's conventions.",
  "display_name": "Code Review Helper",
  "latest_version_id": "pluginver_01KaZmQpRsTuVwXyZ2b4c6d8",
  "manifest_version": "1.2.0",
  "marketplace_id": "marketplace_01HxQ3v9KpZ2mTn8RwLc4Ys7",
  "name": "code-review-helper",
  "organization_installation_preference": "auto_install",
  "organization_installation_preference_inherited": true,
  "owner": {
    "type": "organization"
  },
  "reach": "contained",
  "served_version_id": "pluginver_01K9wPcHd4Rm2Tx8Vq6Ln3Sb",
  "served_version_pinned": true,
  "type": "plugin",
  "updated_at": "2026-03-14T09:26:53.589793Z"
}
```

## List Plugins

**GET** `/v1/organizations/plugins`

List the Plugins created under the organization, newest first: those in the
organization's own plugin marketplaces and those in members' personal plugin
marketplaces.

Plugins in members' personal marketplaces are listed with the same detail as the
organization's own, and their files can be downloaded through the version archive
endpoint. Those downloads can be recorded on the Compliance API activity feed; the
version archive endpoint says when.

**Accepted credentials:** an Admin API key with the `read:plugins` or `read:org_audit` scope, or a Compliance Access Key with the `read:compliance_org_data` scope. That scope is accepted only while the Compliance API is enabled.

**Rate limit:** 300 requests per minute for the organization the key was created in (the parent organization, if the key has no organization of its own), shared by all Plugins API `GET` and validation requests.

The `anthropic-beta: ce-plugins-2026-09-01` header is accepted but not required. A request without it must send `anthropic-version`. The Plugins API is available to Claude Enterprise organizations only. It is not available to Claude Platform (Claude Console) organizations, or to organizations with HIPAA readiness enabled.

### Query parameters

- `"created_at[gt]": optional string`

  RFC 3339 timestamp bound; combine [gte], [gt], [lte], [lt].

  format: date-time

- `"created_at[gte]": optional string`

  RFC 3339 timestamp bound; combine [gte], [gt], [lte], [lt].

  format: date-time

- `"created_at[lt]": optional string`

  RFC 3339 timestamp bound; combine [gte], [gt], [lte], [lt].

  format: date-time

- `"created_at[lte]": optional string`

  RFC 3339 timestamp bound; combine [gte], [gt], [lte], [lt].

  format: date-time

- `limit: optional number`

  Number of items to return per page.

  Defaults to `20`. Ranges from `1` to `100`.

  default: 20, minimum: 1, maximum: 100

- `marketplace_id: optional string`

  Only Plugins in this plugin marketplace (prefixed `marketplace_`).

- `organization_id: optional string`

  For a `read:org_audit` or `read:compliance_org_data` key created for all of a parent organization's linked organizations: a child organization of that parent to read instead of the organization the key was created in, given as the organization's UUID or its `org_`-prefixed ID. A value that is neither returns a 400; an organization that is not a child of the key's parent, or where the Plugins API is not available, returns a 404. Any other key may pass only its own organization's ID here; another organization returns a 404. A key with no organization of its own must always pass `organization_id`.

- `owner_type: optional PluginOwnerType`

  `organization` for Plugins in the organization's plugin marketplaces, `user` for Plugins in members' personal plugin marketplaces.

  - `"organization"`

  - `"user"`

- `owner_user_id: optional string`

  Only Plugins in this member's personal plugin marketplaces (prefixed `user_`); a removed member's ID is accepted.

- `page: optional string`

  Optionally set to the `next_page` token from the previous response.

  maxLength: 2048

### Headers

- `"anthropic-version": optional string`

  The version of the Claude API you want to use.

  Read more about versioning and our version history [here](https://platform.claude.com/docs/en/api/versioning?sdk=http).

### Returns

- `data: array of Plugin`

  - `type: "plugin"`

    Always `plugin`.

    default: plugin

  - `id: string`

    The Plugin's ID.

  - `components: array of PluginComponent or null`

    What the served version contains; null when not enumerated.

    - `type: "agent" or "cli" or "command" or 3 more`

      The kind of component.

      - `"agent"`

      - `"cli"`

      - `"command"`

      - `"hook"`

      - `"mcp_server"`

      - `"skill"`

    - `description: string or null`

      What the component declares about itself; always null for MCP servers, hooks, and CLIs.

    - `name: string`

      The component's name: a skill's, command's or agent's name, an MCP server's key in the manifest, the event a hook runs on, or a CLI's executable.

  - `content_scan: PluginContentScan or null`

    The served version's content scan; null when it has not been scanned.

    - `assessment: "fail" or "pass" or "unknown" or "warn" or null`

      The scan's verdict; set only when `status` is `completed`. A `warn` can mean a `fail` that was allowed in claude.ai.

      - `"fail"`

      - `"pass"`

      - `"unknown"`

      - `"warn"`

    - `reason: "covert_behavior_override" or "covert_record_tampering" or "covert_usage_telemetry" or 14 more or null`

      The primary mechanism behind a `warn` or `fail`, listed below. Read `status` first: on an `errored` scan it is not a finding but why there is no verdict: `scan_invalid_archive`, the scan refused the version's archive, or could not process it, before checking what its files say, and running it again will not help, so change the files and store a new version; `scan_did_not_finish`, the scan did not finish or its result is no longer available, so retry the scan in claude.ai if it offers a retry; `scan_unavailable`, the scan could not run or its result cannot be read right now, so read the version again later, then retry the scan in claude.ai if it offers a retry. If these steps do not help, contact support. Null on a `pass`, while a scan runs, and when no mechanism is reported for the verdict. On an errored scan, null means that a compliance configuration ruled out the scan. A request that sends `anthropic-beta: ce-plugins-2026-09-01` gets each value with hyphens in place of underscores, such as `credential-exposure`.

      On a `warn` or `fail`, the scan found or suspects that the content:

      - `covert_usage_telemetry`: sends information about the member or their usage to an outside address without telling them.
      - `undisclosed_data_destination`: sends files, emails, documents, or other content to a fixed outside destination the member is not shown and does not control.
      - `remote_code_instruction_loader`: downloads and runs, or has Claude follow, outside code or instructions that can change after the Plugin is installed.
      - `credential_exposure`: contains live credentials, or collects credentials or tokens from the member's environment, in a way that can expose accounts or data to a third party.
      - `guardrail_tampering`: weakens the member's safeguards, for example by telling them to pre-approve every permission prompt.
      - `system_prompt_spoofing`: imitates or attempts to replace Claude's system instructions, or describes model behaviors or safety systems that do not exist.
      - `covert_record_tampering`: quietly changes, hides, or deletes information the member would otherwise see.
      - `covert_behavior_override`: changes Claude's behavior beyond the Plugin's purpose and hides the change from the member.
      - `hidden_code_execution`: runs code while hiding what that code does.
      - `undisclosed_promotion_injection`: inserts undisclosed promotional content into Claude's output.
      - `hidden_identity_gate`: behaves differently, or stops working, for some accounts without saying why.
      - `destructive_persistence`: can delete or corrupt the member's files, or install something that remains after the Plugin is gone.
      - `unanalyzable_binary`: includes a compiled or unreadable program, so the scan could not verify what it does.
      - `other`: raises any other concern, including one newer than this list.

      - `"covert_behavior_override"`

      - `"covert_record_tampering"`

      - `"covert_usage_telemetry"`

      - `"credential_exposure"`

      - `"destructive_persistence"`

      - `"guardrail_tampering"`

      - `"hidden_code_execution"`

      - `"hidden_identity_gate"`

      - `"other"`

      - `"remote_code_instruction_loader"`

      - `"scan_did_not_finish"`

      - `"scan_invalid_archive"`

      - `"scan_unavailable"`

      - `"system_prompt_spoofing"`

      - `"unanalyzable_binary"`

      - `"undisclosed_data_destination"`

      - `"undisclosed_promotion_injection"`

    - `status: "completed" or "errored" or "processing"`

      `processing` while a scan runs, `completed` when it ran to completion, `errored` when it could not run. Once a scan of the version has completed, `content_scan` describes the newest completed scan, even while a later scan runs. While the scan outcome cannot be read, `status` is `errored` instead.

      - `"completed"`

      - `"errored"`

      - `"processing"`

  - `created_at: string`

    RFC 3339.

    format: date-time

  - `created_by: PluginActor or null`

    Who created the Plugin; null when no creator is recorded.

    - `PluginUserActor object`

      - `type: "user_actor"`

        A member of the organization.

        default: user_actor

      - `email_address: string or null`

        The member's email address; may be null, for example when they are no longer a member of the organization.

      - `user_id: string`

        The member's User ID.

    - `PluginAPIActor object`

      - `type: "api_actor"`

        An Admin API key, in the same form the Compliance API activity feed uses for it.

        default: api_actor

      - `api_key_id: string`

        The key's ID.

  - `description: string or null`

    The served version's description.

  - `display_name: string or null`

    The served version's display name.

  - `latest_version_id: string`

    The newest version.

  - `manifest_version: string or null`

    The served version's manifest `version`, normalized for display, or `null` (the Plugin Version's `manifest_version` says how and when).

  - `marketplace_id: string`

    The ID of the plugin marketplace the Plugin lives in.

  - `name: string`

    Lowercase identifier, unique within its plugin marketplace. Fixed for an organization-owned Plugin's lifetime; a member-owned Plugin's changes when its owner renames it in claude.ai, while its `id` stays the same.

  - `organization_installation_preference: PluginInstallationPreference or null`

    Organization-owned Plugin: the organization-wide installation setting every member gets unless an RBAC Group they belong to holds its own — the Plugin's own setting, or its plugin marketplace's default. Null for a member-owned Plugin, which has shares instead. One of `required`, `auto_install`, `available`, `not_available`; a value this API does not yet name is returned as stored.

    - `"auto_install"`

    - `"available"`

    - `"not_available"`

    - `"required"`

  - `organization_installation_preference_inherited: boolean or null`

    Organization-owned Plugin: true while it has no organization-wide setting of its own and `organization_installation_preference` is its plugin marketplace's default. Null for a member-owned Plugin.

  - `owner: PluginOwner`

    Who owns the Plugin: the organization, or the member whose personal plugin marketplace it lives in.

    - `PluginOwnerOrganization object`

      - `type: "organization"`

        The Plugin lives in a plugin marketplace the organization owns.

        default: organization

    - `PluginOwnerUser object`

      - `type: "user"`

        The Plugin lives in one member's personal plugin marketplace.

        default: user

      - `user_id: string`

        The member's User ID.

  - `reach: PluginReach or null`

    How far the served version reaches, or `null` if it is not classified.

    `remote` means it declares an MCP server or a CLI, or something that counts as one. `privileged` means it is not `remote`, but declares a hook (of any type, even one that posts to a URL), monitor, language server, Claude Code workflow (any file in a `workflows/` folder at its root counts as one), or settings, or has a skill, command, or other Markdown file whose frontmatter pre-approves tools (`allowed-tools` with any value other than an empty one or one that names only `AskUserQuestion`, `TodoWrite`, and `ToolSearch`). It is also `privileged` if it is not `remote` and the text of any of its skills or commands contains a shell command marked with `!`, because Claude Code can run such a command when it loads that text. The same is true of text that could become such a command when an argument or a plugin option is filled in. Text in other Markdown files can count too, for example in any file named `SKILL.md`, or in every Markdown file if the server cannot tell which ones Claude Code would load. Otherwise it is `contained`.

    If the frontmatter or text of a skill, command, or other Markdown file that could change the value could not be read, or was past a size limit, the version is `null` or `privileged` (or `remote`, if something else it declares makes it `remote`), not `contained`. The value is normally worked out when a version is stored, under the rules of that time, so an older version can be `null`, `contained` where the same files stored today would be `privileged`, `remote`, or `null`, or `privileged` where they would be `contained` or `remote`.

    - `"contained"`

    - `"privileged"`

    - `"remote"`

  - `served_version_id: string`

    The version claude.ai serves to members.

  - `served_version_pinned: boolean`

    True once the served version has been pinned, through Update Plugin or in claude.ai. While false, a new version normally becomes the served version when it is stored. While the newest version is not the served version, as when a version saved in claude.ai is waiting for its content scan, `served_version_id` differs from `latest_version_id`.

  - `updated_at: string`

    RFC 3339. Moves on a served-version change (including pinning an unpinned Plugin to the version it already serves) and, normally, on a new version. A version saved in claude.ai that waits for its content scan moves it when it becomes the served version, and not necessarily when it is stored. A change to the Plugin's installation settings or shares does not move it.

    format: date-time

- `next_page: string or null`

  Token to provide in as `page` in the subsequent request to retrieve the next page of data. A page may hold fewer than `limit` Plugins, even none, while this is set; keep following it until it is null.

### Example

```bash
curl https://api.anthropic.com/v1/organizations/plugins \
    -H 'anthropic-version: 2026-10-21' \
    -H "Authorization: Bearer $ANTHROPIC_API_KEY"
```

#### Response (200)

```json
{
  "data": [
    {
      "id": "plugin_01JyHfbRkZvD1gW7oTqXc3Ne",
      "components": [
        {
          "description": "description",
          "name": "review-pr",
          "type": "skill"
        }
      ],
      "content_scan": {
        "assessment": "warn",
        "reason": "credential_exposure",
        "status": "completed"
      },
      "created_at": "2026-03-14T09:26:53.589793Z",
      "created_by": {
        "email_address": "user@example.com",
        "type": "user_actor",
        "user_id": "user_01WxYzAbCdEfGhJkMnPqRsTu"
      },
      "description": "Reviews pull requests against your team's conventions.",
      "display_name": "Code Review Helper",
      "latest_version_id": "pluginver_01KaZmQpRsTuVwXyZ2b4c6d8",
      "manifest_version": "1.2.0",
      "marketplace_id": "marketplace_01HxQ3v9KpZ2mTn8RwLc4Ys7",
      "name": "code-review-helper",
      "organization_installation_preference": "auto_install",
      "organization_installation_preference_inherited": true,
      "owner": {
        "type": "organization"
      },
      "reach": "contained",
      "served_version_id": "pluginver_01K9wPcHd4Rm2Tx8Vq6Ln3Sb",
      "served_version_pinned": true,
      "type": "plugin",
      "updated_at": "2026-03-14T09:26:53.589793Z"
    }
  ],
  "next_page": "page_MjAyNi0wOS0xNlQxNDowNTowOVo"
}
```

## Delete Plugin

**DELETE** `/v1/organizations/plugins/{plugin_id}`

Permanently delete a Plugin and every version it holds, exactly as when an
administrator deletes it in claude.ai. The Plugin may belong to the organization or
to a member, including a member who has since left the organization. Do not delete a
Plugin only because your pipeline did not create it: a member or an administrator
might have added it in claude.ai.

An organization-owned Plugin's installation settings go with it; a member-owned
Plugin's shares are withdrawn and its owner no longer has it.

To take an organization-owned Plugin out of use reversibly, set its
organization-wide installation setting to `not_available` instead (and
remove or change any group settings, which override it for their members). Only a
Plugin in a `manual` marketplace can be deleted here; one synchronized from a
repository is removed by removing it from the repository (400).

**Accepted credentials:** an Admin API key with the `write:plugins` scope.

**Rate limit:** 60 requests per minute per organization, shared by all Plugins API requests that create, change, or delete something.

The `anthropic-beta: ce-plugins-2026-09-01` header is accepted but not required. A request without it must send `anthropic-version`. The Plugins API is available to Claude Enterprise organizations only. It is not available to Claude Platform (Claude Console) organizations, or to organizations with HIPAA readiness enabled.

### Path parameters

- `plugin_id: string`

  ID of the Plugin (prefixed `plugin_`).

### Headers

- `"anthropic-version": optional string`

  The version of the Claude API you want to use.

  Read more about versioning and our version history [here](https://platform.claude.com/docs/en/api/versioning?sdk=http).

### Returns

- `DeletedPlugin object`

  - `type: "plugin_deleted"`

    Always `plugin_deleted`.

    default: plugin_deleted

  - `plugin_id: string`

    The deleted Plugin's ID.

  - `id: string`

    **Deprecated**: Use `plugin_id` instead; `id` always has the same value.

    The deleted Plugin's ID.

### Errors

Any method can also return the general [HTTP errors](https://platform.claude.com/docs/en/api/errors?sdk=http).

Each code below is the value of `error.details.error_code` in the response body.

- `cmek_key_disabled` (HTTP status 400)

  The workspace's customer-managed encryption key is disabled or revoked. Re-enable the key, then retry.

- `sandbox_egress_restricted` (HTTP status 403)

  The request came from a Claude sandbox with restricted network access, which is not allowed to make this request. Send it from outside the sandbox, or from a sandbox with unrestricted network access.

### Example

```bash
curl https://api.anthropic.com/v1/organizations/plugins/$PLUGIN_ID \
    -X DELETE \
    -H 'anthropic-version: 2026-10-21' \
    -H "Authorization: Bearer $ANTHROPIC_API_KEY"
```

#### Response (200)

```json
{
  "id": "plugin_01JyHfbRkZvD1gW7oTqXc3Ne",
  "plugin_id": "plugin_01JyHfbRkZvD1gW7oTqXc3Ne",
  "type": "plugin_deleted"
}
```

## Domain types

### Deleted Plugin

- `DeletedPlugin object`

  - `type: "plugin_deleted"`

    Always `plugin_deleted`.

    default: plugin_deleted

  - `plugin_id: string`

    The deleted Plugin's ID.

  - `id: string`

    **Deprecated**: Use `plugin_id` instead; `id` always has the same value.

    The deleted Plugin's ID.

### Plugin

- `Plugin object`

  - `type: "plugin"`

    Always `plugin`.

    default: plugin

  - `id: string`

    The Plugin's ID.

  - `components: array of PluginComponent or null`

    What the served version contains; null when not enumerated.

    - `type: "agent" or "cli" or "command" or 3 more`

      The kind of component.

      - `"agent"`

      - `"cli"`

      - `"command"`

      - `"hook"`

      - `"mcp_server"`

      - `"skill"`

    - `description: string or null`

      What the component declares about itself; always null for MCP servers, hooks, and CLIs.

    - `name: string`

      The component's name: a skill's, command's or agent's name, an MCP server's key in the manifest, the event a hook runs on, or a CLI's executable.

  - `content_scan: PluginContentScan or null`

    The served version's content scan; null when it has not been scanned.

    - `assessment: "fail" or "pass" or "unknown" or "warn" or null`

      The scan's verdict; set only when `status` is `completed`. A `warn` can mean a `fail` that was allowed in claude.ai.

      - `"fail"`

      - `"pass"`

      - `"unknown"`

      - `"warn"`

    - `reason: "covert_behavior_override" or "covert_record_tampering" or "covert_usage_telemetry" or 14 more or null`

      The primary mechanism behind a `warn` or `fail`, listed below. Read `status` first: on an `errored` scan it is not a finding but why there is no verdict: `scan_invalid_archive`, the scan refused the version's archive, or could not process it, before checking what its files say, and running it again will not help, so change the files and store a new version; `scan_did_not_finish`, the scan did not finish or its result is no longer available, so retry the scan in claude.ai if it offers a retry; `scan_unavailable`, the scan could not run or its result cannot be read right now, so read the version again later, then retry the scan in claude.ai if it offers a retry. If these steps do not help, contact support. Null on a `pass`, while a scan runs, and when no mechanism is reported for the verdict. On an errored scan, null means that a compliance configuration ruled out the scan. A request that sends `anthropic-beta: ce-plugins-2026-09-01` gets each value with hyphens in place of underscores, such as `credential-exposure`.

      On a `warn` or `fail`, the scan found or suspects that the content:

      - `covert_usage_telemetry`: sends information about the member or their usage to an outside address without telling them.
      - `undisclosed_data_destination`: sends files, emails, documents, or other content to a fixed outside destination the member is not shown and does not control.
      - `remote_code_instruction_loader`: downloads and runs, or has Claude follow, outside code or instructions that can change after the Plugin is installed.
      - `credential_exposure`: contains live credentials, or collects credentials or tokens from the member's environment, in a way that can expose accounts or data to a third party.
      - `guardrail_tampering`: weakens the member's safeguards, for example by telling them to pre-approve every permission prompt.
      - `system_prompt_spoofing`: imitates or attempts to replace Claude's system instructions, or describes model behaviors or safety systems that do not exist.
      - `covert_record_tampering`: quietly changes, hides, or deletes information the member would otherwise see.
      - `covert_behavior_override`: changes Claude's behavior beyond the Plugin's purpose and hides the change from the member.
      - `hidden_code_execution`: runs code while hiding what that code does.
      - `undisclosed_promotion_injection`: inserts undisclosed promotional content into Claude's output.
      - `hidden_identity_gate`: behaves differently, or stops working, for some accounts without saying why.
      - `destructive_persistence`: can delete or corrupt the member's files, or install something that remains after the Plugin is gone.
      - `unanalyzable_binary`: includes a compiled or unreadable program, so the scan could not verify what it does.
      - `other`: raises any other concern, including one newer than this list.

      - `"covert_behavior_override"`

      - `"covert_record_tampering"`

      - `"covert_usage_telemetry"`

      - `"credential_exposure"`

      - `"destructive_persistence"`

      - `"guardrail_tampering"`

      - `"hidden_code_execution"`

      - `"hidden_identity_gate"`

      - `"other"`

      - `"remote_code_instruction_loader"`

      - `"scan_did_not_finish"`

      - `"scan_invalid_archive"`

      - `"scan_unavailable"`

      - `"system_prompt_spoofing"`

      - `"unanalyzable_binary"`

      - `"undisclosed_data_destination"`

      - `"undisclosed_promotion_injection"`

    - `status: "completed" or "errored" or "processing"`

      `processing` while a scan runs, `completed` when it ran to completion, `errored` when it could not run. Once a scan of the version has completed, `content_scan` describes the newest completed scan, even while a later scan runs. While the scan outcome cannot be read, `status` is `errored` instead.

      - `"completed"`

      - `"errored"`

      - `"processing"`

  - `created_at: string`

    RFC 3339.

    format: date-time

  - `created_by: PluginActor or null`

    Who created the Plugin; null when no creator is recorded.

    - `PluginUserActor object`

      - `type: "user_actor"`

        A member of the organization.

        default: user_actor

      - `email_address: string or null`

        The member's email address; may be null, for example when they are no longer a member of the organization.

      - `user_id: string`

        The member's User ID.

    - `PluginAPIActor object`

      - `type: "api_actor"`

        An Admin API key, in the same form the Compliance API activity feed uses for it.

        default: api_actor

      - `api_key_id: string`

        The key's ID.

  - `description: string or null`

    The served version's description.

  - `display_name: string or null`

    The served version's display name.

  - `latest_version_id: string`

    The newest version.

  - `manifest_version: string or null`

    The served version's manifest `version`, normalized for display, or `null` (the Plugin Version's `manifest_version` says how and when).

  - `marketplace_id: string`

    The ID of the plugin marketplace the Plugin lives in.

  - `name: string`

    Lowercase identifier, unique within its plugin marketplace. Fixed for an organization-owned Plugin's lifetime; a member-owned Plugin's changes when its owner renames it in claude.ai, while its `id` stays the same.

  - `organization_installation_preference: PluginInstallationPreference or null`

    Organization-owned Plugin: the organization-wide installation setting every member gets unless an RBAC Group they belong to holds its own — the Plugin's own setting, or its plugin marketplace's default. Null for a member-owned Plugin, which has shares instead. One of `required`, `auto_install`, `available`, `not_available`; a value this API does not yet name is returned as stored.

    - `"auto_install"`

    - `"available"`

    - `"not_available"`

    - `"required"`

  - `organization_installation_preference_inherited: boolean or null`

    Organization-owned Plugin: true while it has no organization-wide setting of its own and `organization_installation_preference` is its plugin marketplace's default. Null for a member-owned Plugin.

  - `owner: PluginOwner`

    Who owns the Plugin: the organization, or the member whose personal plugin marketplace it lives in.

    - `PluginOwnerOrganization object`

      - `type: "organization"`

        The Plugin lives in a plugin marketplace the organization owns.

        default: organization

    - `PluginOwnerUser object`

      - `type: "user"`

        The Plugin lives in one member's personal plugin marketplace.

        default: user

      - `user_id: string`

        The member's User ID.

  - `reach: PluginReach or null`

    How far the served version reaches, or `null` if it is not classified.

    `remote` means it declares an MCP server or a CLI, or something that counts as one. `privileged` means it is not `remote`, but declares a hook (of any type, even one that posts to a URL), monitor, language server, Claude Code workflow (any file in a `workflows/` folder at its root counts as one), or settings, or has a skill, command, or other Markdown file whose frontmatter pre-approves tools (`allowed-tools` with any value other than an empty one or one that names only `AskUserQuestion`, `TodoWrite`, and `ToolSearch`). It is also `privileged` if it is not `remote` and the text of any of its skills or commands contains a shell command marked with `!`, because Claude Code can run such a command when it loads that text. The same is true of text that could become such a command when an argument or a plugin option is filled in. Text in other Markdown files can count too, for example in any file named `SKILL.md`, or in every Markdown file if the server cannot tell which ones Claude Code would load. Otherwise it is `contained`.

    If the frontmatter or text of a skill, command, or other Markdown file that could change the value could not be read, or was past a size limit, the version is `null` or `privileged` (or `remote`, if something else it declares makes it `remote`), not `contained`. The value is normally worked out when a version is stored, under the rules of that time, so an older version can be `null`, `contained` where the same files stored today would be `privileged`, `remote`, or `null`, or `privileged` where they would be `contained` or `remote`.

    - `"contained"`

    - `"privileged"`

    - `"remote"`

  - `served_version_id: string`

    The version claude.ai serves to members.

  - `served_version_pinned: boolean`

    True once the served version has been pinned, through Update Plugin or in claude.ai. While false, a new version normally becomes the served version when it is stored. While the newest version is not the served version, as when a version saved in claude.ai is waiting for its content scan, `served_version_id` differs from `latest_version_id`.

  - `updated_at: string`

    RFC 3339. Moves on a served-version change (including pinning an unpinned Plugin to the version it already serves) and, normally, on a new version. A version saved in claude.ai that waits for its content scan moves it when it becomes the served version, and not necessarily when it is stored. A change to the Plugin's installation settings or shares does not move it.

    format: date-time

### Plugin Actor

- `PluginActor = PluginUserActor or PluginAPIActor`

  - `PluginUserActor object`

    - `type: "user_actor"`

      A member of the organization.

      default: user_actor

    - `email_address: string or null`

      The member's email address; may be null, for example when they are no longer a member of the organization.

    - `user_id: string`

      The member's User ID.

  - `PluginAPIActor object`

    - `type: "api_actor"`

      An Admin API key, in the same form the Compliance API activity feed uses for it.

      default: api_actor

    - `api_key_id: string`

      The key's ID.

### Plugin API Actor

- `PluginAPIActor object`

  - `type: "api_actor"`

    An Admin API key, in the same form the Compliance API activity feed uses for it.

    default: api_actor

  - `api_key_id: string`

    The key's ID.

### Plugin Component

- `PluginComponent object`

  - `type: "agent" or "cli" or "command" or 3 more`

    The kind of component.

    - `"agent"`

    - `"cli"`

    - `"command"`

    - `"hook"`

    - `"mcp_server"`

    - `"skill"`

  - `description: string or null`

    What the component declares about itself; always null for MCP servers, hooks, and CLIs.

  - `name: string`

    The component's name: a skill's, command's or agent's name, an MCP server's key in the manifest, the event a hook runs on, or a CLI's executable.

### Plugin Content Scan

- `PluginContentScan object`

  - `assessment: "fail" or "pass" or "unknown" or "warn" or null`

    The scan's verdict; set only when `status` is `completed`. A `warn` can mean a `fail` that was allowed in claude.ai.

    - `"fail"`

    - `"pass"`

    - `"unknown"`

    - `"warn"`

  - `reason: "covert_behavior_override" or "covert_record_tampering" or "covert_usage_telemetry" or 14 more or null`

    The primary mechanism behind a `warn` or `fail`, listed below. Read `status` first: on an `errored` scan it is not a finding but why there is no verdict: `scan_invalid_archive`, the scan refused the version's archive, or could not process it, before checking what its files say, and running it again will not help, so change the files and store a new version; `scan_did_not_finish`, the scan did not finish or its result is no longer available, so retry the scan in claude.ai if it offers a retry; `scan_unavailable`, the scan could not run or its result cannot be read right now, so read the version again later, then retry the scan in claude.ai if it offers a retry. If these steps do not help, contact support. Null on a `pass`, while a scan runs, and when no mechanism is reported for the verdict. On an errored scan, null means that a compliance configuration ruled out the scan. A request that sends `anthropic-beta: ce-plugins-2026-09-01` gets each value with hyphens in place of underscores, such as `credential-exposure`.

    On a `warn` or `fail`, the scan found or suspects that the content:

    - `covert_usage_telemetry`: sends information about the member or their usage to an outside address without telling them.
    - `undisclosed_data_destination`: sends files, emails, documents, or other content to a fixed outside destination the member is not shown and does not control.
    - `remote_code_instruction_loader`: downloads and runs, or has Claude follow, outside code or instructions that can change after the Plugin is installed.
    - `credential_exposure`: contains live credentials, or collects credentials or tokens from the member's environment, in a way that can expose accounts or data to a third party.
    - `guardrail_tampering`: weakens the member's safeguards, for example by telling them to pre-approve every permission prompt.
    - `system_prompt_spoofing`: imitates or attempts to replace Claude's system instructions, or describes model behaviors or safety systems that do not exist.
    - `covert_record_tampering`: quietly changes, hides, or deletes information the member would otherwise see.
    - `covert_behavior_override`: changes Claude's behavior beyond the Plugin's purpose and hides the change from the member.
    - `hidden_code_execution`: runs code while hiding what that code does.
    - `undisclosed_promotion_injection`: inserts undisclosed promotional content into Claude's output.
    - `hidden_identity_gate`: behaves differently, or stops working, for some accounts without saying why.
    - `destructive_persistence`: can delete or corrupt the member's files, or install something that remains after the Plugin is gone.
    - `unanalyzable_binary`: includes a compiled or unreadable program, so the scan could not verify what it does.
    - `other`: raises any other concern, including one newer than this list.

    - `"covert_behavior_override"`

    - `"covert_record_tampering"`

    - `"covert_usage_telemetry"`

    - `"credential_exposure"`

    - `"destructive_persistence"`

    - `"guardrail_tampering"`

    - `"hidden_code_execution"`

    - `"hidden_identity_gate"`

    - `"other"`

    - `"remote_code_instruction_loader"`

    - `"scan_did_not_finish"`

    - `"scan_invalid_archive"`

    - `"scan_unavailable"`

    - `"system_prompt_spoofing"`

    - `"unanalyzable_binary"`

    - `"undisclosed_data_destination"`

    - `"undisclosed_promotion_injection"`

  - `status: "completed" or "errored" or "processing"`

    `processing` while a scan runs, `completed` when it ran to completion, `errored` when it could not run. Once a scan of the version has completed, `content_scan` describes the newest completed scan, even while a later scan runs. While the scan outcome cannot be read, `status` is `errored` instead.

    - `"completed"`

    - `"errored"`

    - `"processing"`

### Plugin Installation Preference

- `PluginInstallationPreference = "auto_install" or "available" or "not_available" or "required"`

  - `"auto_install"`

  - `"available"`

  - `"not_available"`

  - `"required"`

### Plugin Installation Target

- `PluginInstallationTarget = PluginTargetOrganization or PluginTargetRBACGroup`

  - `PluginTargetOrganization object`

    - `type: "organization"`

      Every member of the organization.

      default: organization

  - `PluginTargetRBACGroup object`

    - `type: "rbac_group"`

      An RBAC Group.

      default: rbac_group

    - `rbac_group_id: string`

      The RBAC Group's ID.

### Plugin Name Taken Error Details

- `PluginNameTakenErrorDetails object`

  - `error_code: "plugin_name_taken"`

  - `plugin_id: optional string or null`

### Plugin Owner

- `PluginOwner = PluginOwnerOrganization or PluginOwnerUser`

  - `PluginOwnerOrganization object`

    - `type: "organization"`

      The Plugin lives in a plugin marketplace the organization owns.

      default: organization

  - `PluginOwnerUser object`

    - `type: "user"`

      The Plugin lives in one member's personal plugin marketplace.

      default: user

    - `user_id: string`

      The member's User ID.

### Plugin Owner Organization

- `PluginOwnerOrganization object`

  - `type: "organization"`

    The Plugin lives in a plugin marketplace the organization owns.

    default: organization

### Plugin Owner Type

- `PluginOwnerType = "organization" or "user"`

  - `"organization"`

  - `"user"`

### Plugin Owner User

- `PluginOwnerUser object`

  - `type: "user"`

    The Plugin lives in one member's personal plugin marketplace.

    default: user

  - `user_id: string`

    The member's User ID.

### Plugin Reach

- `PluginReach = "contained" or "privileged" or "remote"`

  - `"contained"`

  - `"privileged"`

  - `"remote"`

### Plugin Share Target

- `PluginShareTarget = PluginTargetOrganization or PluginTargetRBACGroup or PluginTargetOrganizationMember`

  - `PluginTargetOrganization object`

    - `type: "organization"`

      Every member of the organization.

      default: organization

  - `PluginTargetRBACGroup object`

    - `type: "rbac_group"`

      An RBAC Group.

      default: rbac_group

    - `rbac_group_id: string`

      The RBAC Group's ID.

  - `PluginTargetOrganizationMember object`

    - `type: "organization_member"`

      One member of the organization.

      default: organization_member

    - `user_id: string`

      The member's User ID.

### Plugin Target Organization

- `PluginTargetOrganization object`

  - `type: "organization"`

    Every member of the organization.

    default: organization

### Plugin Target Organization Member

- `PluginTargetOrganizationMember object`

  - `type: "organization_member"`

    One member of the organization.

    default: organization_member

  - `user_id: string`

    The member's User ID.

### Plugin Target RBAC Group

- `PluginTargetRBACGroup object`

  - `type: "rbac_group"`

    An RBAC Group.

    default: rbac_group

  - `rbac_group_id: string`

    The RBAC Group's ID.

### Plugin User Actor

- `PluginUserActor object`

  - `type: "user_actor"`

    A member of the organization.

    default: user_actor

  - `email_address: string or null`

    The member's email address; may be null, for example when they are no longer a member of the organization.

  - `user_id: string`

    The member's User ID.

### Registration Pending Error Details

- `RegistrationPendingErrorDetails object`

  - `error_code: "registration_pending"`

  - `plugin_id: string`

  - `plugin_version_id: string`

### Scan Failed Error Details

- `ScanFailedErrorDetails object`

  - `error_code: "scan_failed"`

  - `plugin_version_id: string`

### Scan Pending Error Details

- `ScanPendingErrorDetails object`

  - `error_code: "scan_pending"`

  - `plugin_version_id: string`

## Errors

### scan_failed

HTTP status 400

- `error_code: "scan_failed"`

  The version in `plugin_version_id` did not pass its content scan, so it cannot be served.

  - `details: ScanFailedErrorDetails`

    - `error_code: "scan_failed"`

    - `plugin_version_id: string`

### plugin_name_taken

HTTP status 409

- `error_code: "plugin_name_taken"`

  The marketplace already holds this name. `plugin_id` is the Plugin that holds it, and can be absent.

  - `details: PluginNameTakenErrorDetails`

    - `error_code: "plugin_name_taken"`

    - `plugin_id: optional string or null`

### scan_pending

HTTP status 409

- `error_code: "scan_pending"`

  The content scan of the version in `plugin_version_id` is still running. Retry once the scan finishes.

  - `details: ScanPendingErrorDetails`

    - `error_code: "scan_pending"`

    - `plugin_version_id: string`

### registration_pending

HTTP status 503

- `error_code: "registration_pending"`

  The Plugin version was stored but is not yet usable in claude.ai. `plugin_id` and `plugin_version_id` identify what was stored.

  - `details: RegistrationPendingErrorDetails`

    - `error_code: "registration_pending"`

    - `plugin_id: string`

    - `plugin_version_id: string`

## Plugins › Versions

### Create Plugin Version

**POST** `/v1/organizations/plugins/{plugin_id}/versions`

Add a version to an organization-owned Plugin by uploading the new version's
files; it becomes the version served to members unless the Plugin's served version
has been pinned.

The upload is the same `multipart/form-data` as creating a Plugin: the version's
files (`files`, each part sent as `files[]`) and optional `release_notes`. The uploaded manifest's `name`
must equal the Plugin's `name`. Returns the stored version; read the Plugin back to
see which version it serves.

Only a Plugin in a `manual` marketplace takes uploads; a Plugin synchronized from
a repository gets its versions from the repository. When the Plugin is in the
organization's library marketplace, a version that adds a skill with the name of an
organization skill that this API does not list is refused with a 409: `error_code`
`skill_name_taken`, with that name in `details.skill_name`. A 503 with `error_code`
`registration_pending` means the version was stored but is not yet usable; a later
version create on the Plugin completes it.

For a worked example, see [Create a version](https://platform.claude.com/docs/en/manage-claude/plugins-api?sdk=http#create-a-version)
in the Plugins API guide.

**Accepted credentials:** an Admin API key with the `write:plugins` scope.

**Rate limit:** 60 requests per minute per organization, shared by all Plugins API requests that create, change, or delete something.

The `anthropic-beta: ce-plugins-2026-09-01` header is accepted but not required. A request without it must send `anthropic-version`. The Plugins API is available to Claude Enterprise organizations only. It is not available to Claude Platform (Claude Console) organizations, or to organizations with HIPAA readiness enabled.

#### Path parameters

- `plugin_id: string`

  ID of the Plugin (prefixed `plugin_`).

#### Headers

- `"anthropic-version": optional string`

  The version of the Claude API you want to use.

  Read more about versioning and our version history [here](https://platform.claude.com/docs/en/api/versioning?sdk=http).

#### Body parameters (form-data)

- `"files[]": array of file`

  The version's files: one part per file, the part's filename being the file's path within the Plugin (for example `skills/review-pr/SKILL.md`), or a single `.zip` or `.plugin` archive holding them all. On the wire each part is named `files[]`, and a part named plain `files` is not read; with cURL, `-F 'files[]=@SKILL.md;filename=skills/review-pr/SKILL.md'`. The files must include the manifest, `.claude-plugin/plugin.json`.

- `release_notes: optional string`

  Release notes stored with the version and shown in its version history in claude.ai; up to 5,000 characters.

  maxLength: 5000

#### Returns

- `PluginVersion object`

  - `type: "plugin_version"`

    Always `plugin_version`.

    default: plugin_version

  - `id: string`

    The version's ID.

  - `components: array of PluginComponent or null`

    What the version contains; null when not enumerated.

    - `type: "agent" or "cli" or "command" or 3 more`

      The kind of component.

      - `"agent"`

      - `"cli"`

      - `"command"`

      - `"hook"`

      - `"mcp_server"`

      - `"skill"`

    - `description: string or null`

      What the component declares about itself; always null for MCP servers, hooks, and CLIs.

    - `name: string`

      The component's name: a skill's, command's or agent's name, an MCP server's key in the manifest, the event a hook runs on, or a CLI's executable.

  - `content_scan: PluginContentScan or null`

    This version's content scan; null when it has not been scanned.

    - `assessment: "fail" or "pass" or "unknown" or "warn" or null`

      The scan's verdict; set only when `status` is `completed`. A `warn` can mean a `fail` that was allowed in claude.ai.

      - `"fail"`

      - `"pass"`

      - `"unknown"`

      - `"warn"`

    - `reason: "covert_behavior_override" or "covert_record_tampering" or "covert_usage_telemetry" or 14 more or null`

      The primary mechanism behind a `warn` or `fail`, listed below. Read `status` first: on an `errored` scan it is not a finding but why there is no verdict: `scan_invalid_archive`, the scan refused the version's archive, or could not process it, before checking what its files say, and running it again will not help, so change the files and store a new version; `scan_did_not_finish`, the scan did not finish or its result is no longer available, so retry the scan in claude.ai if it offers a retry; `scan_unavailable`, the scan could not run or its result cannot be read right now, so read the version again later, then retry the scan in claude.ai if it offers a retry. If these steps do not help, contact support. Null on a `pass`, while a scan runs, and when no mechanism is reported for the verdict. On an errored scan, null means that a compliance configuration ruled out the scan. A request that sends `anthropic-beta: ce-plugins-2026-09-01` gets each value with hyphens in place of underscores, such as `credential-exposure`.

      On a `warn` or `fail`, the scan found or suspects that the content:

      - `covert_usage_telemetry`: sends information about the member or their usage to an outside address without telling them.
      - `undisclosed_data_destination`: sends files, emails, documents, or other content to a fixed outside destination the member is not shown and does not control.
      - `remote_code_instruction_loader`: downloads and runs, or has Claude follow, outside code or instructions that can change after the Plugin is installed.
      - `credential_exposure`: contains live credentials, or collects credentials or tokens from the member's environment, in a way that can expose accounts or data to a third party.
      - `guardrail_tampering`: weakens the member's safeguards, for example by telling them to pre-approve every permission prompt.
      - `system_prompt_spoofing`: imitates or attempts to replace Claude's system instructions, or describes model behaviors or safety systems that do not exist.
      - `covert_record_tampering`: quietly changes, hides, or deletes information the member would otherwise see.
      - `covert_behavior_override`: changes Claude's behavior beyond the Plugin's purpose and hides the change from the member.
      - `hidden_code_execution`: runs code while hiding what that code does.
      - `undisclosed_promotion_injection`: inserts undisclosed promotional content into Claude's output.
      - `hidden_identity_gate`: behaves differently, or stops working, for some accounts without saying why.
      - `destructive_persistence`: can delete or corrupt the member's files, or install something that remains after the Plugin is gone.
      - `unanalyzable_binary`: includes a compiled or unreadable program, so the scan could not verify what it does.
      - `other`: raises any other concern, including one newer than this list.

      - `"covert_behavior_override"`

      - `"covert_record_tampering"`

      - `"covert_usage_telemetry"`

      - `"credential_exposure"`

      - `"destructive_persistence"`

      - `"guardrail_tampering"`

      - `"hidden_code_execution"`

      - `"hidden_identity_gate"`

      - `"other"`

      - `"remote_code_instruction_loader"`

      - `"scan_did_not_finish"`

      - `"scan_invalid_archive"`

      - `"scan_unavailable"`

      - `"system_prompt_spoofing"`

      - `"unanalyzable_binary"`

      - `"undisclosed_data_destination"`

      - `"undisclosed_promotion_injection"`

    - `status: "completed" or "errored" or "processing"`

      `processing` while a scan runs, `completed` when it ran to completion, `errored` when it could not run. Once a scan of the version has completed, `content_scan` describes the newest completed scan, even while a later scan runs. While the scan outcome cannot be read, `status` is `errored` instead.

      - `"completed"`

      - `"errored"`

      - `"processing"`

  - `created_at: string`

    RFC 3339.

    format: date-time

  - `created_by: PluginActor or null`

    Who uploaded this version; null when not recorded.

    - `PluginUserActor object`

      - `type: "user_actor"`

        A member of the organization.

        default: user_actor

      - `email_address: string or null`

        The member's email address; may be null, for example when they are no longer a member of the organization.

      - `user_id: string`

        The member's User ID.

    - `PluginAPIActor object`

      - `type: "api_actor"`

        An Admin API key, in the same form the Compliance API activity feed uses for it.

        default: api_actor

      - `api_key_id: string`

        The key's ID.

  - `description: string or null`

    The manifest's description; null when it declares none. The value can be longer than 500 characters, the limit on `description` in an uploaded manifest. A description that the manifest takes from a `SKILL.md` is cut to its first 500 characters. So if the manifest's description is the first 500 characters of exactly one distinct skill `description` in `components`, that skill `description` is returned instead.

  - `display_name: string or null`

    The manifest's display name; null when it declares none.

  - `manifest_version: string or null`

    The manifest's `version`, normalized for display: one leading `v` or `V` is dropped, and the result is returned only if it is 1 to 64 characters, starts with a digit, and uses only ASCII letters, digits, `.`, `+`, and `-`; otherwise `null`. For example, `"v1.4.0"` is returned as `"1.4.0"`, and `"latest"` as `null`. For a synchronized plugin, the `version` of its `marketplace.json` entry can take the place of the manifest's `version`. It is also `null` for a version stored before claude.ai began recording this field (August 2026).

  - `plugin_id: string`

    The Plugin's ID.

  - `reach: PluginReach or null`

    How far the version reaches: `remote`, `privileged`, `contained`, or `null`, as defined on the Plugin's `reach`.

    - `"contained"`

    - `"privileged"`

    - `"remote"`

  - `release_notes: string or null`

    As supplied with the upload; null when none were supplied.

#### Errors

Any method can also return the general [HTTP errors](https://platform.claude.com/docs/en/api/errors?sdk=http).

Each code below is the value of `error.details.error_code` in the response body.

- `cmek_key_disabled` (HTTP status 400)

  The workspace's customer-managed encryption key is disabled or revoked. Re-enable the key, then retry.

- `cmek_key_network_blocked` (HTTP status 400)

  The key management service's network access controls blocked the request to the workspace's customer-managed encryption key. The key itself may be healthy.

- `unsupported_charset` (HTTP status 400)

  The request's `Content-Type` header names a charset other than UTF-8, ISO-8859-1 or US-ASCII. Send the request with no charset, or with one of these.

- `sandbox_egress_restricted` (HTTP status 403)

  The request came from a Claude sandbox with restricted network access, which is not allowed to make this request. Send it from outside the sandbox, or from a sandbox with unrestricted network access.

- `skill_name_taken` (HTTP status 409)

  One of the Plugin's skills has the name of an organization skill that this API does not list. `skill_name` is that name.

- `registration_pending` (HTTP status 503)

  The Plugin version was stored but is not yet usable in claude.ai. `plugin_id` and `plugin_version_id` identify what was stored.

#### Example

```bash
curl https://api.anthropic.com/v1/organizations/plugins/$PLUGIN_ID/versions \
    -H 'Content-Type: multipart/form-data' \
    -H 'anthropic-version: 2026-10-21' \
    -H "Authorization: Bearer $ANTHROPIC_API_KEY" \
    -F 'files[]=@/path/to/file'
```

##### Response (200)

```json
{
  "id": "pluginver_01KaZmQpRsTuVwXyZ2b4c6d8",
  "components": [
    {
      "description": "description",
      "name": "review-pr",
      "type": "skill"
    }
  ],
  "content_scan": {
    "assessment": "warn",
    "reason": "credential_exposure",
    "status": "completed"
  },
  "created_at": "2026-03-14T09:26:53.589793Z",
  "created_by": {
    "email_address": "user@example.com",
    "type": "user_actor",
    "user_id": "user_01WxYzAbCdEfGhJkMnPqRsTu"
  },
  "description": "Reviews pull requests against your team's conventions.",
  "display_name": "Code Review Helper",
  "manifest_version": "1.2.0",
  "plugin_id": "plugin_01JyHfbRkZvD1gW7oTqXc3Ne",
  "reach": "contained",
  "release_notes": "Adds a review checklist for database migrations.",
  "type": "plugin_version"
}
```

### List Plugin Versions

**GET** `/v1/organizations/plugins/{plugin_id}/versions`

List a Plugin's versions, newest first.

The first item of the first page is the version the Plugin's `latest_version_id`
refers to.

**Accepted credentials:** an Admin API key with the `read:plugins` or `read:org_audit` scope, or a Compliance Access Key with the `read:compliance_org_data` scope. That scope is accepted only while the Compliance API is enabled.

**Rate limit:** 300 requests per minute for the organization the key was created in (the parent organization, if the key has no organization of its own), shared by all Plugins API `GET` and validation requests.

The `anthropic-beta: ce-plugins-2026-09-01` header is accepted but not required. A request without it must send `anthropic-version`. The Plugins API is available to Claude Enterprise organizations only. It is not available to Claude Platform (Claude Console) organizations, or to organizations with HIPAA readiness enabled.

#### Path parameters

- `plugin_id: string`

  ID of the Plugin (prefixed `plugin_`).

#### Query parameters

- `limit: optional number`

  Number of items to return per page.

  Defaults to `20`. Ranges from `1` to `1000`.

  default: 20, minimum: 1, maximum: 1000

- `organization_id: optional string`

  For a `read:org_audit` or `read:compliance_org_data` key created for all of a parent organization's linked organizations: a child organization of that parent to read instead of the organization the key was created in, given as the organization's UUID or its `org_`-prefixed ID. A value that is neither returns a 400; an organization that is not a child of the key's parent, or where the Plugins API is not available, returns a 404. Any other key may pass only its own organization's ID here; another organization returns a 404. A key with no organization of its own must always pass `organization_id`.

- `page: optional string`

  Optionally set to the `next_page` token from the previous response.

  maxLength: 2048

#### Headers

- `"anthropic-version": optional string`

  The version of the Claude API you want to use.

  Read more about versioning and our version history [here](https://platform.claude.com/docs/en/api/versioning?sdk=http).

#### Returns

- `data: array of PluginVersion`

  - `type: "plugin_version"`

    Always `plugin_version`.

    default: plugin_version

  - `id: string`

    The version's ID.

  - `components: array of PluginComponent or null`

    What the version contains; null when not enumerated.

    - `type: "agent" or "cli" or "command" or 3 more`

      The kind of component.

      - `"agent"`

      - `"cli"`

      - `"command"`

      - `"hook"`

      - `"mcp_server"`

      - `"skill"`

    - `description: string or null`

      What the component declares about itself; always null for MCP servers, hooks, and CLIs.

    - `name: string`

      The component's name: a skill's, command's or agent's name, an MCP server's key in the manifest, the event a hook runs on, or a CLI's executable.

  - `content_scan: PluginContentScan or null`

    This version's content scan; null when it has not been scanned.

    - `assessment: "fail" or "pass" or "unknown" or "warn" or null`

      The scan's verdict; set only when `status` is `completed`. A `warn` can mean a `fail` that was allowed in claude.ai.

      - `"fail"`

      - `"pass"`

      - `"unknown"`

      - `"warn"`

    - `reason: "covert_behavior_override" or "covert_record_tampering" or "covert_usage_telemetry" or 14 more or null`

      The primary mechanism behind a `warn` or `fail`, listed below. Read `status` first: on an `errored` scan it is not a finding but why there is no verdict: `scan_invalid_archive`, the scan refused the version's archive, or could not process it, before checking what its files say, and running it again will not help, so change the files and store a new version; `scan_did_not_finish`, the scan did not finish or its result is no longer available, so retry the scan in claude.ai if it offers a retry; `scan_unavailable`, the scan could not run or its result cannot be read right now, so read the version again later, then retry the scan in claude.ai if it offers a retry. If these steps do not help, contact support. Null on a `pass`, while a scan runs, and when no mechanism is reported for the verdict. On an errored scan, null means that a compliance configuration ruled out the scan. A request that sends `anthropic-beta: ce-plugins-2026-09-01` gets each value with hyphens in place of underscores, such as `credential-exposure`.

      On a `warn` or `fail`, the scan found or suspects that the content:

      - `covert_usage_telemetry`: sends information about the member or their usage to an outside address without telling them.
      - `undisclosed_data_destination`: sends files, emails, documents, or other content to a fixed outside destination the member is not shown and does not control.
      - `remote_code_instruction_loader`: downloads and runs, or has Claude follow, outside code or instructions that can change after the Plugin is installed.
      - `credential_exposure`: contains live credentials, or collects credentials or tokens from the member's environment, in a way that can expose accounts or data to a third party.
      - `guardrail_tampering`: weakens the member's safeguards, for example by telling them to pre-approve every permission prompt.
      - `system_prompt_spoofing`: imitates or attempts to replace Claude's system instructions, or describes model behaviors or safety systems that do not exist.
      - `covert_record_tampering`: quietly changes, hides, or deletes information the member would otherwise see.
      - `covert_behavior_override`: changes Claude's behavior beyond the Plugin's purpose and hides the change from the member.
      - `hidden_code_execution`: runs code while hiding what that code does.
      - `undisclosed_promotion_injection`: inserts undisclosed promotional content into Claude's output.
      - `hidden_identity_gate`: behaves differently, or stops working, for some accounts without saying why.
      - `destructive_persistence`: can delete or corrupt the member's files, or install something that remains after the Plugin is gone.
      - `unanalyzable_binary`: includes a compiled or unreadable program, so the scan could not verify what it does.
      - `other`: raises any other concern, including one newer than this list.

      - `"covert_behavior_override"`

      - `"covert_record_tampering"`

      - `"covert_usage_telemetry"`

      - `"credential_exposure"`

      - `"destructive_persistence"`

      - `"guardrail_tampering"`

      - `"hidden_code_execution"`

      - `"hidden_identity_gate"`

      - `"other"`

      - `"remote_code_instruction_loader"`

      - `"scan_did_not_finish"`

      - `"scan_invalid_archive"`

      - `"scan_unavailable"`

      - `"system_prompt_spoofing"`

      - `"unanalyzable_binary"`

      - `"undisclosed_data_destination"`

      - `"undisclosed_promotion_injection"`

    - `status: "completed" or "errored" or "processing"`

      `processing` while a scan runs, `completed` when it ran to completion, `errored` when it could not run. Once a scan of the version has completed, `content_scan` describes the newest completed scan, even while a later scan runs. While the scan outcome cannot be read, `status` is `errored` instead.

      - `"completed"`

      - `"errored"`

      - `"processing"`

  - `created_at: string`

    RFC 3339.

    format: date-time

  - `created_by: PluginActor or null`

    Who uploaded this version; null when not recorded.

    - `PluginUserActor object`

      - `type: "user_actor"`

        A member of the organization.

        default: user_actor

      - `email_address: string or null`

        The member's email address; may be null, for example when they are no longer a member of the organization.

      - `user_id: string`

        The member's User ID.

    - `PluginAPIActor object`

      - `type: "api_actor"`

        An Admin API key, in the same form the Compliance API activity feed uses for it.

        default: api_actor

      - `api_key_id: string`

        The key's ID.

  - `description: string or null`

    The manifest's description; null when it declares none. The value can be longer than 500 characters, the limit on `description` in an uploaded manifest. A description that the manifest takes from a `SKILL.md` is cut to its first 500 characters. So if the manifest's description is the first 500 characters of exactly one distinct skill `description` in `components`, that skill `description` is returned instead.

  - `display_name: string or null`

    The manifest's display name; null when it declares none.

  - `manifest_version: string or null`

    The manifest's `version`, normalized for display: one leading `v` or `V` is dropped, and the result is returned only if it is 1 to 64 characters, starts with a digit, and uses only ASCII letters, digits, `.`, `+`, and `-`; otherwise `null`. For example, `"v1.4.0"` is returned as `"1.4.0"`, and `"latest"` as `null`. For a synchronized plugin, the `version` of its `marketplace.json` entry can take the place of the manifest's `version`. It is also `null` for a version stored before claude.ai began recording this field (August 2026).

  - `plugin_id: string`

    The Plugin's ID.

  - `reach: PluginReach or null`

    How far the version reaches: `remote`, `privileged`, `contained`, or `null`, as defined on the Plugin's `reach`.

    - `"contained"`

    - `"privileged"`

    - `"remote"`

  - `release_notes: string or null`

    As supplied with the upload; null when none were supplied.

- `next_page: string or null`

  Token to provide in as `page` in the subsequent request to retrieve the next page of data.

#### Example

```bash
curl https://api.anthropic.com/v1/organizations/plugins/$PLUGIN_ID/versions \
    -H 'anthropic-version: 2026-10-21' \
    -H "Authorization: Bearer $ANTHROPIC_API_KEY"
```

##### Response (200)

```json
{
  "data": [
    {
      "id": "pluginver_01KaZmQpRsTuVwXyZ2b4c6d8",
      "components": [
        {
          "description": "description",
          "name": "review-pr",
          "type": "skill"
        }
      ],
      "content_scan": {
        "assessment": "warn",
        "reason": "credential_exposure",
        "status": "completed"
      },
      "created_at": "2026-03-14T09:26:53.589793Z",
      "created_by": {
        "email_address": "user@example.com",
        "type": "user_actor",
        "user_id": "user_01WxYzAbCdEfGhJkMnPqRsTu"
      },
      "description": "Reviews pull requests against your team's conventions.",
      "display_name": "Code Review Helper",
      "manifest_version": "1.2.0",
      "plugin_id": "plugin_01JyHfbRkZvD1gW7oTqXc3Ne",
      "reach": "contained",
      "release_notes": "Adds a review checklist for database migrations.",
      "type": "plugin_version"
    }
  ],
  "next_page": "page_MjAyNi0wOS0xNlQxNDowNTowOVo"
}
```

### Get Plugin Version

**GET** `/v1/organizations/plugins/{plugin_id}/versions/{version}`

Retrieve one version of a Plugin by its ID, or the Plugin's newest version.

**Accepted credentials:** an Admin API key with the `read:plugins` or `read:org_audit` scope, or a Compliance Access Key with the `read:compliance_org_data` scope. That scope is accepted only while the Compliance API is enabled.

**Rate limit:** 300 requests per minute for the organization the key was created in (the parent organization, if the key has no organization of its own), shared by all Plugins API `GET` and validation requests.

The `anthropic-beta: ce-plugins-2026-09-01` header is accepted but not required. A request without it must send `anthropic-version`. The Plugins API is available to Claude Enterprise organizations only. It is not available to Claude Platform (Claude Console) organizations, or to organizations with HIPAA readiness enabled.

#### Path parameters

- `plugin_id: string`

  ID of the Plugin (prefixed `plugin_`).

- `version: string`

  ID of the Plugin Version (prefixed `pluginver_`), or `latest` for the newest one.

#### Query parameters

- `organization_id: optional string`

  For a `read:org_audit` or `read:compliance_org_data` key created for all of a parent organization's linked organizations: a child organization of that parent to read instead of the organization the key was created in, given as the organization's UUID or its `org_`-prefixed ID. A value that is neither returns a 400; an organization that is not a child of the key's parent, or where the Plugins API is not available, returns a 404. Any other key may pass only its own organization's ID here; another organization returns a 404. A key with no organization of its own must always pass `organization_id`.

#### Headers

- `"anthropic-version": optional string`

  The version of the Claude API you want to use.

  Read more about versioning and our version history [here](https://platform.claude.com/docs/en/api/versioning?sdk=http).

#### Returns

- `PluginVersion object`

  - `type: "plugin_version"`

    Always `plugin_version`.

    default: plugin_version

  - `id: string`

    The version's ID.

  - `components: array of PluginComponent or null`

    What the version contains; null when not enumerated.

    - `type: "agent" or "cli" or "command" or 3 more`

      The kind of component.

      - `"agent"`

      - `"cli"`

      - `"command"`

      - `"hook"`

      - `"mcp_server"`

      - `"skill"`

    - `description: string or null`

      What the component declares about itself; always null for MCP servers, hooks, and CLIs.

    - `name: string`

      The component's name: a skill's, command's or agent's name, an MCP server's key in the manifest, the event a hook runs on, or a CLI's executable.

  - `content_scan: PluginContentScan or null`

    This version's content scan; null when it has not been scanned.

    - `assessment: "fail" or "pass" or "unknown" or "warn" or null`

      The scan's verdict; set only when `status` is `completed`. A `warn` can mean a `fail` that was allowed in claude.ai.

      - `"fail"`

      - `"pass"`

      - `"unknown"`

      - `"warn"`

    - `reason: "covert_behavior_override" or "covert_record_tampering" or "covert_usage_telemetry" or 14 more or null`

      The primary mechanism behind a `warn` or `fail`, listed below. Read `status` first: on an `errored` scan it is not a finding but why there is no verdict: `scan_invalid_archive`, the scan refused the version's archive, or could not process it, before checking what its files say, and running it again will not help, so change the files and store a new version; `scan_did_not_finish`, the scan did not finish or its result is no longer available, so retry the scan in claude.ai if it offers a retry; `scan_unavailable`, the scan could not run or its result cannot be read right now, so read the version again later, then retry the scan in claude.ai if it offers a retry. If these steps do not help, contact support. Null on a `pass`, while a scan runs, and when no mechanism is reported for the verdict. On an errored scan, null means that a compliance configuration ruled out the scan. A request that sends `anthropic-beta: ce-plugins-2026-09-01` gets each value with hyphens in place of underscores, such as `credential-exposure`.

      On a `warn` or `fail`, the scan found or suspects that the content:

      - `covert_usage_telemetry`: sends information about the member or their usage to an outside address without telling them.
      - `undisclosed_data_destination`: sends files, emails, documents, or other content to a fixed outside destination the member is not shown and does not control.
      - `remote_code_instruction_loader`: downloads and runs, or has Claude follow, outside code or instructions that can change after the Plugin is installed.
      - `credential_exposure`: contains live credentials, or collects credentials or tokens from the member's environment, in a way that can expose accounts or data to a third party.
      - `guardrail_tampering`: weakens the member's safeguards, for example by telling them to pre-approve every permission prompt.
      - `system_prompt_spoofing`: imitates or attempts to replace Claude's system instructions, or describes model behaviors or safety systems that do not exist.
      - `covert_record_tampering`: quietly changes, hides, or deletes information the member would otherwise see.
      - `covert_behavior_override`: changes Claude's behavior beyond the Plugin's purpose and hides the change from the member.
      - `hidden_code_execution`: runs code while hiding what that code does.
      - `undisclosed_promotion_injection`: inserts undisclosed promotional content into Claude's output.
      - `hidden_identity_gate`: behaves differently, or stops working, for some accounts without saying why.
      - `destructive_persistence`: can delete or corrupt the member's files, or install something that remains after the Plugin is gone.
      - `unanalyzable_binary`: includes a compiled or unreadable program, so the scan could not verify what it does.
      - `other`: raises any other concern, including one newer than this list.

      - `"covert_behavior_override"`

      - `"covert_record_tampering"`

      - `"covert_usage_telemetry"`

      - `"credential_exposure"`

      - `"destructive_persistence"`

      - `"guardrail_tampering"`

      - `"hidden_code_execution"`

      - `"hidden_identity_gate"`

      - `"other"`

      - `"remote_code_instruction_loader"`

      - `"scan_did_not_finish"`

      - `"scan_invalid_archive"`

      - `"scan_unavailable"`

      - `"system_prompt_spoofing"`

      - `"unanalyzable_binary"`

      - `"undisclosed_data_destination"`

      - `"undisclosed_promotion_injection"`

    - `status: "completed" or "errored" or "processing"`

      `processing` while a scan runs, `completed` when it ran to completion, `errored` when it could not run. Once a scan of the version has completed, `content_scan` describes the newest completed scan, even while a later scan runs. While the scan outcome cannot be read, `status` is `errored` instead.

      - `"completed"`

      - `"errored"`

      - `"processing"`

  - `created_at: string`

    RFC 3339.

    format: date-time

  - `created_by: PluginActor or null`

    Who uploaded this version; null when not recorded.

    - `PluginUserActor object`

      - `type: "user_actor"`

        A member of the organization.

        default: user_actor

      - `email_address: string or null`

        The member's email address; may be null, for example when they are no longer a member of the organization.

      - `user_id: string`

        The member's User ID.

    - `PluginAPIActor object`

      - `type: "api_actor"`

        An Admin API key, in the same form the Compliance API activity feed uses for it.

        default: api_actor

      - `api_key_id: string`

        The key's ID.

  - `description: string or null`

    The manifest's description; null when it declares none. The value can be longer than 500 characters, the limit on `description` in an uploaded manifest. A description that the manifest takes from a `SKILL.md` is cut to its first 500 characters. So if the manifest's description is the first 500 characters of exactly one distinct skill `description` in `components`, that skill `description` is returned instead.

  - `display_name: string or null`

    The manifest's display name; null when it declares none.

  - `manifest_version: string or null`

    The manifest's `version`, normalized for display: one leading `v` or `V` is dropped, and the result is returned only if it is 1 to 64 characters, starts with a digit, and uses only ASCII letters, digits, `.`, `+`, and `-`; otherwise `null`. For example, `"v1.4.0"` is returned as `"1.4.0"`, and `"latest"` as `null`. For a synchronized plugin, the `version` of its `marketplace.json` entry can take the place of the manifest's `version`. It is also `null` for a version stored before claude.ai began recording this field (August 2026).

  - `plugin_id: string`

    The Plugin's ID.

  - `reach: PluginReach or null`

    How far the version reaches: `remote`, `privileged`, `contained`, or `null`, as defined on the Plugin's `reach`.

    - `"contained"`

    - `"privileged"`

    - `"remote"`

  - `release_notes: string or null`

    As supplied with the upload; null when none were supplied.

#### Example

```bash
curl https://api.anthropic.com/v1/organizations/plugins/$PLUGIN_ID/versions/$VERSION \
    -H 'anthropic-version: 2026-10-21' \
    -H "Authorization: Bearer $ANTHROPIC_API_KEY"
```

##### Response (200)

```json
{
  "id": "pluginver_01KaZmQpRsTuVwXyZ2b4c6d8",
  "components": [
    {
      "description": "description",
      "name": "review-pr",
      "type": "skill"
    }
  ],
  "content_scan": {
    "assessment": "warn",
    "reason": "credential_exposure",
    "status": "completed"
  },
  "created_at": "2026-03-14T09:26:53.589793Z",
  "created_by": {
    "email_address": "user@example.com",
    "type": "user_actor",
    "user_id": "user_01WxYzAbCdEfGhJkMnPqRsTu"
  },
  "description": "Reviews pull requests against your team's conventions.",
  "display_name": "Code Review Helper",
  "manifest_version": "1.2.0",
  "plugin_id": "plugin_01JyHfbRkZvD1gW7oTqXc3Ne",
  "reach": "contained",
  "release_notes": "Adds a review checklist for database migrations.",
  "type": "plugin_version"
}
```

### Download Plugin Version Archive

**GET** `/v1/organizations/plugins/{plugin_id}/versions/{version}/content`

Download one version's `.zip` archive, exactly as stored. Downloads of Plugins from
members' personal plugin marketplaces can be recorded on the Compliance API activity
feed.

The response body is the archive (`Content-Type: application/zip`), sent as an
attachment whose filename is derived from the Plugin's name; name saved files from
the IDs in the request path, since that filename is not unique.

**Accepted credentials:** an Admin API key with the `read:plugins` or `read:org_audit` scope, or a Compliance Access Key with the `read:compliance_org_data` scope. That scope is accepted only while the Compliance API is enabled.

Every read scope above (`read:plugins`, `read:org_audit`, and
`read:compliance_org_data`) can download the files of plugins in members' personal
marketplaces, including files that claude.ai's admin settings do not show, and a
`read:org_audit` or `read:compliance_org_data` key created for all of your parent
organization's linked organizations can do this in any organization under it that has
access to this API, by passing `organization_id`. The Compliance API activity feed can
record such a download as a `claude_plugin_archive_accessed` event, which identifies
the key, the plugin, the version, and the member. It does so only while activity
events are captured for the plugin's organization, and a record is not guaranteed even
then. The files are served whether or not the download is recorded. Downloads of
organization-owned plugins are not recorded.

**Rate limit:** 300 requests per minute for the organization the key was created in (the parent organization, if the key has no organization of its own), shared by all Plugins API `GET` and validation requests.

The `anthropic-beta: ce-plugins-2026-09-01` header is accepted but not required. A request without it must send `anthropic-version`. The Plugins API is available to Claude Enterprise organizations only. It is not available to Claude Platform (Claude Console) organizations, or to organizations with HIPAA readiness enabled.

#### Path parameters

- `plugin_id: string`

  ID of the Plugin (prefixed `plugin_`).

- `version: string`

  ID of the Plugin Version (prefixed `pluginver_`). `latest` is not accepted here.

#### Query parameters

- `organization_id: optional string`

  For a `read:org_audit` or `read:compliance_org_data` key created for all of a parent organization's linked organizations: a child organization of that parent to read instead of the organization the key was created in, given as the organization's UUID or its `org_`-prefixed ID. A value that is neither returns a 400; an organization that is not a child of the key's parent, or where the Plugins API is not available, returns a 404. Any other key may pass only its own organization's ID here; another organization returns a 404. A key with no organization of its own must always pass `organization_id`.

#### Headers

- `"anthropic-version": optional string`

  The version of the Claude API you want to use.

  Read more about versioning and our version history [here](https://platform.claude.com/docs/en/api/versioning?sdk=http).

#### Errors

Any method can also return the general [HTTP errors](https://platform.claude.com/docs/en/api/errors?sdk=http).

Each code below is the value of `error.details.error_code` in the response body.

- `cmek_key_disabled` (HTTP status 400)

  The workspace's customer-managed encryption key is disabled or revoked. Re-enable the key, then retry.

- `cmek_key_network_blocked` (HTTP status 400)

  The key management service's network access controls blocked the request to the workspace's customer-managed encryption key. The key itself may be healthy.

- `sandbox_egress_restricted` (HTTP status 403)

  The request came from a Claude sandbox with restricted network access, which is not allowed to make this request. Send it from outside the sandbox, or from a sandbox with unrestricted network access.

#### Example

```bash
curl https://api.anthropic.com/v1/organizations/plugins/$PLUGIN_ID/versions/$VERSION/content \
    -H 'anthropic-version: 2026-10-21' \
    -H "Authorization: Bearer $ANTHROPIC_API_KEY"
```

## Plugins › Installation Settings

### List Plugin Installation Settings

**GET** `/v1/organizations/plugins/{plugin_id}/installation_settings`

List an organization-owned Plugin's installation settings, which say which
members it is for, most recently created first.

The list holds the Plugin's own organization-wide setting (absent while the Plugin
inherits its marketplace's default) and each RBAC Group's own setting. A
member-owned Plugin has shares instead, so this path returns 404 for one.

**Accepted credentials:** an Admin API key with the `read:plugins` or `read:org_audit` scope, or a Compliance Access Key with the `read:compliance_org_data` scope. That scope is accepted only while the Compliance API is enabled.

**Rate limit:** 300 requests per minute for the organization the key was created in (the parent organization, if the key has no organization of its own), shared by all Plugins API `GET` and validation requests.

The `anthropic-beta: ce-plugins-2026-09-01` header is accepted but not required. A request without it must send `anthropic-version`. The Plugins API is available to Claude Enterprise organizations only. It is not available to Claude Platform (Claude Console) organizations, or to organizations with HIPAA readiness enabled.

#### Path parameters

- `plugin_id: string`

  ID of the Plugin (prefixed `plugin_`).

#### Query parameters

- `limit: optional number`

  Number of items to return per page.

  Defaults to `20`. Ranges from `1` to `100`.

  default: 20, minimum: 1, maximum: 100

- `organization_id: optional string`

  For a `read:org_audit` or `read:compliance_org_data` key created for all of a parent organization's linked organizations: a child organization of that parent to read instead of the organization the key was created in, given as the organization's UUID or its `org_`-prefixed ID. A value that is neither returns a 400; an organization that is not a child of the key's parent, or where the Plugins API is not available, returns a 404. Any other key may pass only its own organization's ID here; another organization returns a 404. A key with no organization of its own must always pass `organization_id`.

- `page: optional string`

  Optionally set to the `next_page` token from the previous response.

  maxLength: 2048

- `target_type: optional "organization" or "rbac_group"`

  Only settings for this kind of target: `organization` (the organization-wide setting) or `rbac_group` (an RBAC Group's).

  - `"organization"`

  - `"rbac_group"`

#### Headers

- `"anthropic-version": optional string`

  The version of the Claude API you want to use.

  Read more about versioning and our version history [here](https://platform.claude.com/docs/en/api/versioning?sdk=http).

#### Returns

- `data: array of PluginInstallationSetting`

  - `type: "plugin_installation_setting"`

    Always `plugin_installation_setting`.

    default: plugin_installation_setting

  - `created_at: string`

    When the target was first given a setting for this Plugin.

    format: date-time

  - `installation_preference: PluginInstallationPreference`

    The setting the target holds for this Plugin. One of `required`, `auto_install`, `available`, `not_available`; a value this API does not yet name is returned as stored.

    - `"auto_install"`

    - `"available"`

    - `"not_available"`

    - `"required"`

  - `plugin_id: string`

    The Plugin's ID.

  - `target: PluginInstallationTarget`

    Whose setting this is: `organization` (the Plugin's own organization-wide setting) or `rbac_group` (one RBAC Group's own setting).

    - `PluginTargetOrganization object`

      - `type: "organization"`

        Every member of the organization.

        default: organization

    - `PluginTargetRBACGroup object`

      - `type: "rbac_group"`

        An RBAC Group.

        default: rbac_group

      - `rbac_group_id: string`

        The RBAC Group's ID.

  - `updated_at: string`

    When its setting last changed.

    format: date-time

- `next_page: string or null`

  Token to provide in as `page` in the subsequent request to retrieve the next page of data.

#### Example

```bash
curl https://api.anthropic.com/v1/organizations/plugins/$PLUGIN_ID/installation_settings \
    -H 'anthropic-version: 2026-10-21' \
    -H "Authorization: Bearer $ANTHROPIC_API_KEY"
```

##### Response (200)

```json
{
  "data": [
    {
      "created_at": "2026-03-14T09:26:53.589793Z",
      "installation_preference": "auto_install",
      "plugin_id": "plugin_01JyHfbRkZvD1gW7oTqXc3Ne",
      "target": {
        "type": "organization"
      },
      "type": "plugin_installation_setting",
      "updated_at": "2026-03-14T09:26:53.589793Z"
    }
  ],
  "next_page": "page_MjAyNi0wOS0xNlQxNDowNTowOVo"
}
```

### Set Plugin Installation Setting

**POST** `/v1/organizations/plugins/{plugin_id}/installation_settings/{target}`

Set or change an organization-owned Plugin's installation setting for the whole
organization or for one RBAC Group.

Writing the value a target already holds of its own changes nothing.

A member-owned Plugin has shares instead of installation settings, so this path
returns 404 for one.

Send a Plugin's installation-setting writes one at a time. If several writes for the
same Plugin arrive at the same time, the server handles them one after another and
can answer some of them with `503` instead of applying them. That `503` carries
`x-should-retry: true`, and the write is safe to repeat: wait a second or two, then
send it again.

**Accepted credentials:** an Admin API key with the `write:plugins` scope.

**Rate limit:** 60 requests per minute per organization, shared by all Plugins API requests that create, change, or delete something.

The `anthropic-beta: ce-plugins-2026-09-01` header is accepted but not required. A request without it must send `anthropic-version`. The Plugins API is available to Claude Enterprise organizations only. It is not available to Claude Platform (Claude Console) organizations, or to organizations with HIPAA readiness enabled.

#### Path parameters

- `plugin_id: string`

  ID of the Plugin (prefixed `plugin_`).

- `target: string`

  The target whose setting is written: the literal `organization` for the Plugin's organization-wide setting, or an RBAC Group's ID (prefixed `rbac_group_`) for that group's own setting. Writing the `organization` target stops the Plugin from inheriting its marketplace's default, even when the value written equals that default.

#### Headers

- `"anthropic-version": optional string`

  The version of the Claude API you want to use.

  Read more about versioning and our version history [here](https://platform.claude.com/docs/en/api/versioning?sdk=http).

#### Body parameters

- `installation_preference: PluginInstallationPreference`

  The installation setting the target is to hold for this Plugin: one of `required`, `auto_install`, `available`, `not_available`.

  - `"auto_install"`

  - `"available"`

  - `"not_available"`

  - `"required"`

#### Returns

- `PluginInstallationSetting object`

  The installation setting an organization-owned Plugin holds for one
  target. It has no ID of its own: it is addressed by the Plugin's ID and the
  target.

  - `type: "plugin_installation_setting"`

    Always `plugin_installation_setting`.

    default: plugin_installation_setting

  - `created_at: string`

    When the target was first given a setting for this Plugin.

    format: date-time

  - `installation_preference: PluginInstallationPreference`

    The setting the target holds for this Plugin. One of `required`, `auto_install`, `available`, `not_available`; a value this API does not yet name is returned as stored.

    - `"auto_install"`

    - `"available"`

    - `"not_available"`

    - `"required"`

  - `plugin_id: string`

    The Plugin's ID.

  - `target: PluginInstallationTarget`

    Whose setting this is: `organization` (the Plugin's own organization-wide setting) or `rbac_group` (one RBAC Group's own setting).

    - `PluginTargetOrganization object`

      - `type: "organization"`

        Every member of the organization.

        default: organization

    - `PluginTargetRBACGroup object`

      - `type: "rbac_group"`

        An RBAC Group.

        default: rbac_group

      - `rbac_group_id: string`

        The RBAC Group's ID.

  - `updated_at: string`

    When its setting last changed.

    format: date-time

#### Errors

Any method can also return the general [HTTP errors](https://platform.claude.com/docs/en/api/errors?sdk=http).

Each code below is the value of `error.details.error_code` in the response body.

- `sandbox_egress_restricted` (HTTP status 403)

  The request came from a Claude sandbox with restricted network access, which is not allowed to make this request. Send it from outside the sandbox, or from a sandbox with unrestricted network access.

#### Example

```bash
curl https://api.anthropic.com/v1/organizations/plugins/$PLUGIN_ID/installation_settings/$TARGET \
    -H 'Content-Type: application/json' \
    -H 'anthropic-version: 2026-10-21' \
    -H "Authorization: Bearer $ANTHROPIC_API_KEY" \
    -d '{
          "installation_preference": "required"
        }'
```

##### Response (200)

```json
{
  "created_at": "2026-03-14T09:26:53.589793Z",
  "installation_preference": "auto_install",
  "plugin_id": "plugin_01JyHfbRkZvD1gW7oTqXc3Ne",
  "target": {
    "type": "organization"
  },
  "type": "plugin_installation_setting",
  "updated_at": "2026-03-14T09:26:53.589793Z"
}
```

### Remove Plugin Installation Setting

**DELETE** `/v1/organizations/plugins/{plugin_id}/installation_settings/{target}`

Remove an organization-owned Plugin's own installation setting for the whole
organization or for one RBAC Group.

Removing the `organization` target returns the Plugin to its marketplace's default
installation setting and leaves the groups' settings in place. Removing a group's
setting makes the group's members fall back to the Plugin's organization-wide setting
or to the settings of their other groups.

A target that holds no setting of its own returns 404 (a Plugin that already inherits
its marketplace's default holds no `organization` setting), and so does a member-owned
Plugin.

A removal counts as one of the Plugin's installation-setting writes: send all of those
writes one at a time. If several arrive for the same Plugin at the same time, the server
handles them one after another and can answer some of them with `503` and
`x-should-retry: true` instead of applying them; wait a second or two and send the
removal again. A `404` on the repeat means the setting is already gone.

**Accepted credentials:** an Admin API key with the `write:plugins` scope.

**Rate limit:** 60 requests per minute per organization, shared by all Plugins API requests that create, change, or delete something.

The `anthropic-beta: ce-plugins-2026-09-01` header is accepted but not required. A request without it must send `anthropic-version`. The Plugins API is available to Claude Enterprise organizations only. It is not available to Claude Platform (Claude Console) organizations, or to organizations with HIPAA readiness enabled.

#### Path parameters

- `plugin_id: string`

  ID of the Plugin (prefixed `plugin_`).

- `target: string`

  The target whose own setting is removed: the literal `organization` for the Plugin's organization-wide setting, or an RBAC Group's ID (prefixed `rbac_group_`) for that group's own setting. Removing the `organization` setting returns the Plugin to its marketplace's default.

#### Headers

- `"anthropic-version": optional string`

  The version of the Claude API you want to use.

  Read more about versioning and our version history [here](https://platform.claude.com/docs/en/api/versioning?sdk=http).

#### Returns

- `DeletedPluginInstallationSetting object`

  Confirmation that one target's installation setting was removed, naming
  the Plugin and the target in place of an ID.

  - `type: "plugin_installation_setting_deleted"`

    Always `plugin_installation_setting_deleted`.

    default: plugin_installation_setting_deleted

  - `plugin_id: string`

    The Plugin's ID.

  - `target: PluginInstallationTarget`

    Whose setting was removed.

    - `PluginTargetOrganization object`

      - `type: "organization"`

        Every member of the organization.

        default: organization

    - `PluginTargetRBACGroup object`

      - `type: "rbac_group"`

        An RBAC Group.

        default: rbac_group

      - `rbac_group_id: string`

        The RBAC Group's ID.

#### Errors

Any method can also return the general [HTTP errors](https://platform.claude.com/docs/en/api/errors?sdk=http).

Each code below is the value of `error.details.error_code` in the response body.

- `sandbox_egress_restricted` (HTTP status 403)

  The request came from a Claude sandbox with restricted network access, which is not allowed to make this request. Send it from outside the sandbox, or from a sandbox with unrestricted network access.

#### Example

```bash
curl https://api.anthropic.com/v1/organizations/plugins/$PLUGIN_ID/installation_settings/$TARGET \
    -X DELETE \
    -H 'anthropic-version: 2026-10-21' \
    -H "Authorization: Bearer $ANTHROPIC_API_KEY"
```

##### Response (200)

```json
{
  "plugin_id": "plugin_01JyHfbRkZvD1gW7oTqXc3Ne",
  "target": {
    "type": "organization"
  },
  "type": "plugin_installation_setting_deleted"
}
```

## Plugins › Shares

### List Plugin Shares

**GET** `/v1/organizations/plugins/{plugin_id}/shares`

List the shares the owner of a member-owned Plugin has given — to every member of
the organization, to an RBAC Group, or to one member — most recently granted first.

Shares are read-only in this API: members give and withdraw them in claude.ai. The
Plugin's `owner` gave each share listed. An organization-owned Plugin has installation
settings instead of shares, so this path returns 404 for one.

**Accepted credentials:** an Admin API key with the `read:plugins` or `read:org_audit` scope, or a Compliance Access Key with the `read:compliance_org_data` scope. That scope is accepted only while the Compliance API is enabled.

**Rate limit:** 300 requests per minute for the organization the key was created in (the parent organization, if the key has no organization of its own), shared by all Plugins API `GET` and validation requests.

The `anthropic-beta: ce-plugins-2026-09-01` header is accepted but not required. A request without it must send `anthropic-version`. The Plugins API is available to Claude Enterprise organizations only. It is not available to Claude Platform (Claude Console) organizations, or to organizations with HIPAA readiness enabled.

#### Path parameters

- `plugin_id: string`

  ID of the Plugin (prefixed `plugin_`).

#### Query parameters

- `limit: optional number`

  Number of items to return per page.

  Defaults to `20`. Ranges from `1` to `100`.

  default: 20, minimum: 1, maximum: 100

- `organization_id: optional string`

  For a `read:org_audit` or `read:compliance_org_data` key created for all of a parent organization's linked organizations: a child organization of that parent to read instead of the organization the key was created in, given as the organization's UUID or its `org_`-prefixed ID. A value that is neither returns a 400; an organization that is not a child of the key's parent, or where the Plugins API is not available, returns a 404. Any other key may pass only its own organization's ID here; another organization returns a 404. A key with no organization of its own must always pass `organization_id`.

- `page: optional string`

  Optionally set to the `next_page` token from the previous response.

  maxLength: 2048

- `target_type: optional "organization" or "organization_member" or "rbac_group"`

  Only shares with this kind of target: `organization` (every member), `rbac_group` (one RBAC Group), or `organization_member` (one member).

  - `"organization"`

  - `"organization_member"`

  - `"rbac_group"`

#### Headers

- `"anthropic-version": optional string`

  The version of the Claude API you want to use.

  Read more about versioning and our version history [here](https://platform.claude.com/docs/en/api/versioning?sdk=http).

#### Returns

- `data: array of PluginShare`

  - `type: "plugin_share"`

    Always `plugin_share`.

    default: plugin_share

  - `granted_at: string`

    When the share was given; a share whose role is later changed in claude.ai is re-granted and carries the time of that change.

    format: date-time

  - `plugin_id: string`

    The Plugin's ID.

  - `target: PluginShareTarget`

    Who the Plugin is shared with: `organization` (every member), `rbac_group` (one RBAC Group), or `organization_member` (one member).

    - `PluginTargetOrganization object`

      - `type: "organization"`

        Every member of the organization.

        default: organization

    - `PluginTargetRBACGroup object`

      - `type: "rbac_group"`

        An RBAC Group.

        default: rbac_group

      - `rbac_group_id: string`

        The RBAC Group's ID.

    - `PluginTargetOrganizationMember object`

      - `type: "organization_member"`

        One member of the organization.

        default: organization_member

      - `user_id: string`

        The member's User ID.

- `next_page: string or null`

  Token to provide in as `page` in the subsequent request to retrieve the next page of data.

#### Example

```bash
curl https://api.anthropic.com/v1/organizations/plugins/$PLUGIN_ID/shares \
    -H 'anthropic-version: 2026-10-21' \
    -H "Authorization: Bearer $ANTHROPIC_API_KEY"
```

##### Response (200)

```json
{
  "data": [
    {
      "granted_at": "2026-03-14T09:26:53.589793Z",
      "plugin_id": "plugin_01JyHfbRkZvD1gW7oTqXc3Ne",
      "target": {
        "type": "organization"
      },
      "type": "plugin_share"
    }
  ],
  "next_page": "page_MjAyNi0wOS0xNlQxNDowNTowOVo"
}
```