---
title: Projects
url: https://platform.claude.com/docs/en/api/organization/analytics/apps/chat/projects
---

# Projects

## Get Chat Project Usage

**GET** `/v1/organizations/analytics/apps/chat/projects`

Get per-project activity for a given day, with cursor-based pagination.

Returns activity metrics for each project in the organization, sorted by
project ID. Use `group_by[]` to break projects out per member or per RBAC
group, and `filter[]` to scope results; the parameter descriptions list the
supported dimensions. Available to organizations on a Claude Enterprise
plan. Requires an API key with the `read:analytics` scope.

### Query parameters

- `date: optional string`

  UTC date in YYYY-MM-DD format. The day to get project activity for. Data is typically available with a 1-day lag (varies by query; the error for a too-recent date names the latest available day) and may be revised by a few percent over the following days. No earlier than 2026-01-01.

  format: date

- `ending_date: optional string`

  UTC date in YYYY-MM-DD format. End of the date range (exclusive); only valid with `starting_date`. Data is typically available with a 1-day lag (varies by query; the error for a too-recent date names the latest available day), so this can be at most today — which is also the default when omitted, resolved once when the first page is served and reused for the rest of the pagination sequence. At most 366 days after `starting_date`.

  format: date

- `"filter[]": optional array of string`

  Filters as `dimension:value`, e.g. `filter[]=rbac_group_id:{id}`. Repeat the param for OR within a dimension and across dimensions for AND. Supported dimensions on this endpoint: `project_id`, `rbac_group_id`, `user_id`. Value forms: `project_id` takes a tagged project id (`claude_proj_...`); `rbac_group_id` takes the tagged id (`rbac_group_...`, as emitted in responses and by the spend-limits API) or a bare group UUID, and matches users who held the group at any point during each covered UTC day (time-of-usage attribution); `user_id` takes a tagged user id (`user_...`), as emitted in responses. An unsupported dimension returns 400. At most 100 entries.

  maxItems: 100

- `"group_by[]": optional array of AnalyticsProjectGroupBy`

  Dimensions to break results out by (e.g. `group_by[]=user_id`). Supported on this endpoint: `rbac_group_id`, `user_id`. Grouped rows carry the requested dimension values as additional fields and paginate like ungrouped responses via `next_page`; an unsupported dimension returns 400. `rbac_group_id` attributes a user to every group they held at any point during each covered UTC day, so grouped rows are not an exclusive partition and can sum above org-level totals. At most 100 entries.

  maxItems: 100

  - `"rbac_group_id"`

  - `"user_id"`

- `limit: optional number`

  Number of results per page (1-1000, default 100).

  minimum: 1, maximum: 1000

- `order: optional AnalyticsOrder`

  Sort direction: `asc` or `desc`. Defaults to `asc` for the endpoint's sort column and to `desc` when `order_by` names a metric (a top-N ranking). Applies to `order_by`, or to the endpoint's default sort field when `order_by` is omitted.

  - `"asc"`

  - `"desc"`

- `order_by: optional string`

  Sort field. Supported on this endpoint: `project_id`. An unsupported value returns 400. The default is `project_id`. Sending it, or `order` without `order_by`, returns 400 if the request also has `group_by[]` or a filter on `rbac_group_id` or `user_id`.

- `page: optional string`

  Opaque cursor from a previous response's `next_page` field.

- `starting_date: optional string`

  UTC date in YYYY-MM-DD format. Start of a date range (inclusive). Enables rollup mode: one row per entity aggregated over the whole range — addable counters are summed across days, and a distinct count is never summed where summing could double-count (a field's range value is recomputed exactly over the window, approximate with typical error under 2%, null, or — for the creation-event counts, whose per-day values cannot overlap — a per-day sum that is itself exact; each field's own description says which). Use either `date` or `starting_date`, not both. Data is typically available with a 1-day lag (varies by query; the error for a too-recent date names the latest available day) and may be revised by a few percent over the following days. No earlier than 2026-01-01.

  format: date

### Headers

- `"anthropic-version": optional string`

  The version of the Claude API you want to use.

  Read more about versioning and our version history [here](https://platform.claude.com/docs/en/api/versioning?sdk=http).

### Returns

- `data: array of AnalyticsProjectActivity`

  - `created_at: string or null`

    Project creation timestamp in RFC 3339 format. Null if the project was deleted before attribution was recorded.

    format: date-time

  - `created_by: AnalyticsUser or null`

    User who created the project. Null if the project was deleted before attribution was recorded, or if the creator's account no longer exists.

    - `type: "user"`

      Object type. Always `user`.

      default: user

    - `id: string`

      Tagged user identifier (e.g. `user_...`)

    - `email_address: string`

      Email address of the user

  - `distinct_conversation_count: number or null`

    Number of distinct conversations in the project. Null on aggregated rows where a distinct count cannot be computed.

  - `distinct_user_count: number`

    Number of distinct users who used the project on the requested day, or, in date-range mode, over the requested window — recomputed as an exact distinct count over the window, never a sum of per-day values.

  - `message_count: number`

    Number of messages sent in the project on the requested day

  - `project_id: string`

    Tagged project identifier (e.g. `claude_proj_...`)

  - `project_name: string`

    Name of the project

  - `rbac_group_id: optional string or null`

    Tagged RBAC group identifier (`rbac_group_...`), matching the spend-limits API spelling. Present only when the request grouped by `rbac_group_id`.

  - `rbac_group_name: optional string or null`

    Resolved RBAC group display name, alongside `rbac_group_id` when name resolution is available. Null if the group has been deleted or its name could not be resolved; `rbac_group_id` remains the stable key.

  - `user_id: optional string or null`

    Tagged user identifier (e.g. `user_...`). Present only when the request grouped by `user_id`.

- `next_page: string or null`

  Opaque cursor for the next page, or null if no more results

### Example

```bash
curl https://api.anthropic.com/v1/organizations/analytics/apps/chat/projects \
    -H 'anthropic-version: 2026-10-21' \
    -H "Authorization: Bearer $ANTHROPIC_API_KEY"
```

#### Response (200)

```json
{
  "data": [
    {
      "created_at": "2019-12-27T18:11:19.117Z",
      "created_by": {
        "id": "id",
        "email_address": "email_address",
        "type": "user"
      },
      "distinct_conversation_count": 0,
      "distinct_user_count": 0,
      "message_count": 0,
      "project_id": "project_id",
      "project_name": "project_name",
      "rbac_group_id": "rbac_group_id",
      "rbac_group_name": "rbac_group_name",
      "user_id": "user_id"
    }
  ],
  "next_page": "next_page"
}
```