---
title: Rate Limits
url: https://platform.claude.com/docs/en/api/organization/workspaces/rate_limits
---

# Rate Limits

## List Workspace Rate Limits

**GET** `/v1/organizations/workspaces/{workspace_id}/rate_limits`

List a workspace's rate limits.

By default, returns only the groups and limiter types that have a
workspace-level override. With `include_inherited=true`, returns every
group with organization-level limits the workspace can see, listing for
each the values it inherits from the organization as well as its own
overrides. Each value's `source` says which it is.

When `limit` is omitted, every matching entry is returned in a single
page; when `limit` truncates the result, follow `next_page` to fetch
the remaining entries.

### Path parameters

- `workspace_id: string`

  The ID of the workspace.

### Query parameters

- `group_type: optional "batch" or "files" or "model_group" or 3 more`

  Filter by group type.

  - `"batch"`

  - `"files"`

  - `"model_group"`

  - `"skills"`

  - `"token_count"`

  - `"web_search"`

- `include_inherited: optional boolean`

  Also list the limiter values the workspace inherits from the organization, including groups with no workspace-level override.

  default: false

- `limit: optional number`

  Maximum number of items to return per page. Ranges from `1` to `1000`.

  When omitted, every remaining entry is returned in a single page and `next_page` is `null`.

  minimum: 1, maximum: 1000

- `page: optional string`

  Opaque cursor from a previous response's `next_page`.

### Headers

- `"anthropic-version": optional string`

  The version of the Claude API you want to use.

  Read more about versioning and our version history [here](https://platform.claude.com/docs/en/api/versioning?sdk=http).

### Returns

- `data: array of WorkspaceRateLimit`

  Rate-limit entries for the workspace: one per group with at least one override, or, with `include_inherited` set to `true`, one per group the workspace can see that has organization-level limits.

  - `type: "workspace_rate_limit"`

    Object type. Always `workspace_rate_limit` for workspace rate-limit entries.

    default: workspace_rate_limit

  - `group: OrganizationRateLimitModelGroup or OrganizationRateLimitBatchGroup or OrganizationRateLimitTokenCountGroup or 3 more`

    The rate-limit group this entry's limits apply to.

    - `OrganizationRateLimitModelGroup object`

      - `type: "model_group"`

        Always `model_group`: a family of models.

        default: model_group

      - `id: string`

        Opaque identifier of the rate-limit group (for example, `rlg_01VPTCmyiu5ZLsWkcxYG2pY8`). It is the same in every organization and never changes, unlike the entry's own identifier, which differs per organization.

      - `display_name: string`

        Human-readable name of the model group (for example, `Claude Sonnet 4.x`). For display only; it may change.

    - `OrganizationRateLimitBatchGroup object`

      - `type: "batch"`

        Always `batch`: the Message Batches API.

        default: batch

      - `id: string`

        Opaque identifier of the rate-limit group (for example, `rlg_01VPTCmyiu5ZLsWkcxYG2pY8`). It is the same in every organization and never changes, unlike the entry's own identifier, which differs per organization.

    - `OrganizationRateLimitTokenCountGroup object`

      - `type: "token_count"`

        Always `token_count`: the Token Count API.

        default: token_count

      - `id: string`

        Opaque identifier of the rate-limit group (for example, `rlg_01VPTCmyiu5ZLsWkcxYG2pY8`). It is the same in every organization and never changes, unlike the entry's own identifier, which differs per organization.

    - `OrganizationRateLimitFilesGroup object`

      - `type: "files"`

        Always `files`: the Files API.

        default: files

      - `id: string`

        Opaque identifier of the rate-limit group (for example, `rlg_01VPTCmyiu5ZLsWkcxYG2pY8`). It is the same in every organization and never changes, unlike the entry's own identifier, which differs per organization.

    - `OrganizationRateLimitSkillsGroup object`

      - `type: "skills"`

        Always `skills`: the Skills API.

        default: skills

      - `id: string`

        Opaque identifier of the rate-limit group (for example, `rlg_01VPTCmyiu5ZLsWkcxYG2pY8`). It is the same in every organization and never changes, unlike the entry's own identifier, which differs per organization.

    - `OrganizationRateLimitWebSearchGroup object`

      - `type: "web_search"`

        Always `web_search`: the Messages API web search tool.

        default: web_search

      - `id: string`

        Opaque identifier of the rate-limit group (for example, `rlg_01VPTCmyiu5ZLsWkcxYG2pY8`). It is the same in every organization and never changes, unlike the entry's own identifier, which differs per organization.

  - `limits: array of WorkspaceRateLimitValue`

    The workspace's limiter values for this group. By default only the limiter types with a workspace-level override are listed. With `include_inherited` set to `true`, the limiter types the workspace inherits from the organization are listed too, each marked by `source`.

    - `type: string`

      The limiter type (for example, `requests_per_minute` or `input_tokens_per_minute_cache_aware`).

    - `org_limit: number or null`

      The organization-level value for the same limiter type, for reference. `null` when the organization has no limit configured for this limiter type.

    - `source: WorkspaceRateLimitWorkspaceSource or WorkspaceRateLimitOrganizationSource`

      Where `value` comes from. `organization` values are listed only when `include_inherited` is `true`, and then `value` equals `org_limit`.

      - `WorkspaceRateLimitWorkspaceSource object`

        - `type: "workspace"`

          Always `workspace`: a workspace-level override is stored.

          default: workspace

      - `WorkspaceRateLimitOrganizationSource object`

        - `type: "organization"`

          Always `organization`: no workspace-level override is stored, so the organization's value applies.

          default: organization

    - `value: number`

      The workspace's value for this limiter type: the workspace-level override when `source.type` is `workspace`, otherwise the organization's value.

  - `models: array of string or null`

    Model names this entry's limits apply to, including aliases. `null` when `group.type` is not `"model_group"`. The list covers the models this workspace has access to, so it can differ between workspaces.

  - `rate_limit_id: string`

    The `id` of the organization's RateLimit entry this entry applies to.

  - `workspace_id: string`

    ID of the Workspace this entry applies to.

- `next_page: string or null`

  Opaque cursor for the next page of results, or `null` when no entries remain beyond this response.

### Example

```bash
curl https://api.anthropic.com/v1/organizations/workspaces/$WORKSPACE_ID/rate_limits \
    -H 'anthropic-version: 2026-10-21' \
    -H "Authorization: Bearer $ANTHROPIC_API_KEY"
```

#### Response (200)

```json
{
  "data": [
    {
      "group": {
        "id": "id",
        "display_name": "display_name",
        "type": "model_group"
      },
      "limits": [
        {
          "org_limit": 0,
          "source": {
            "type": "workspace"
          },
          "type": "type",
          "value": 0
        }
      ],
      "models": [
        "string"
      ],
      "rate_limit_id": "rate_limit_id",
      "type": "workspace_rate_limit",
      "workspace_id": "workspace_id"
    }
  ],
  "next_page": "next_page"
}
```

### Example (Claude Platform on AWS)

```bash
curl https://aws-external-anthropic.$AWS_REGION.api.aws/v1/organizations/workspaces/$WORKSPACE_ID/rate_limits \
    -H 'anthropic-version: 2026-10-21' \
    --aws-sigv4 "aws:amz:$AWS_REGION:aws-external-anthropic" \
    --user "$AWS_ACCESS_KEY_ID:$AWS_SECRET_ACCESS_KEY" \
    -H "x-amz-security-token: $AWS_SESSION_TOKEN" \
    -H "anthropic-workspace-id: $ANTHROPIC_AWS_WORKSPACE_ID"
```

### Example (Google Cloud, Anthropic managed)

```bash
curl https://claude.googleapis.com/v1/projects/$ANTHROPIC_GOOGLE_CLOUD_PROJECT/locations/global/claudeOrganization/invoke/v1/organizations/workspaces/$WORKSPACE_ID/rate_limits \
    -H 'anthropic-version: 2026-10-21' \
    -H "Authorization: Bearer $(gcloud auth application-default print-access-token)"
```

## Set Workspace Rate Limits

**POST** `/v1/organizations/workspaces/{workspace_id}/rate_limits/{rate_limit_id}`

Set or clear rate-limit overrides for one rate-limit group in a workspace.

Only the limiter types named in `limits` change: an integer `value` sets
that type's override and `null` clears it. Types not named keep their
current value. A value above the organization's own limit is stored, but
the organization limit still applies, so the lower of the two is
enforced.

Returns the targeted group's entry with this request applied, in the shape
`GET /v1/organizations/workspaces/{workspace_id}/rate_limits` returns.
Changes take effect within about an hour.

### Path parameters

- `workspace_id: string`

  The ID of the workspace.

- `rate_limit_id: string`

  The `id` of the organization's rate-limit entry to set overrides for.

### Headers

- `"anthropic-version": optional string`

  The version of the Claude API you want to use.

  Read more about versioning and our version history [here](https://platform.claude.com/docs/en/api/versioning?sdk=http).

### Body parameters

- `limits: array of WorkspaceRateLimitUpdateValue`

  Limits to set or clear. Unspecified limit types are unchanged.

  minItems: 1, maxItems: 16

  - `type: WorkspaceRateLimitType`

    Rate limiter type. `input_tokens_per_minute` counts every input token, cache reads included. `input_tokens_per_minute_cache_aware` does not count cache reads, and on current models the organization's input-token limit usually has this type. A workspace limit of either type applies alongside the organization's limit, not in place of it. Because cache reads count toward an `input_tokens_per_minute` limit, it can reject requests that read mostly from the cache while the organization's limit still has room.

    - `"fast_itpmca"`

    - `"fast_otpm"`

    - `"input_tokens_per_minute"`

    - `"input_tokens_per_minute_cache_aware"`

    - `"output_tokens_per_minute"`

    - `"requests_per_minute"`

    - `"tokens_per_day"`

    - `"tokens_per_minute"`

    - `"tool_uses_per_second"`

  - `value: number or null`

    New limit value. Set to null to clear the workspace override and fall back to the organization limit.

    minimum: 0, maximum: 9007199254740991

### Returns

- `WorkspaceRateLimit object`

  - `type: "workspace_rate_limit"`

    Object type. Always `workspace_rate_limit` for workspace rate-limit entries.

    default: workspace_rate_limit

  - `group: OrganizationRateLimitModelGroup or OrganizationRateLimitBatchGroup or OrganizationRateLimitTokenCountGroup or 3 more`

    The rate-limit group this entry's limits apply to.

    - `OrganizationRateLimitModelGroup object`

      - `type: "model_group"`

        Always `model_group`: a family of models.

        default: model_group

      - `id: string`

        Opaque identifier of the rate-limit group (for example, `rlg_01VPTCmyiu5ZLsWkcxYG2pY8`). It is the same in every organization and never changes, unlike the entry's own identifier, which differs per organization.

      - `display_name: string`

        Human-readable name of the model group (for example, `Claude Sonnet 4.x`). For display only; it may change.

    - `OrganizationRateLimitBatchGroup object`

      - `type: "batch"`

        Always `batch`: the Message Batches API.

        default: batch

      - `id: string`

        Opaque identifier of the rate-limit group (for example, `rlg_01VPTCmyiu5ZLsWkcxYG2pY8`). It is the same in every organization and never changes, unlike the entry's own identifier, which differs per organization.

    - `OrganizationRateLimitTokenCountGroup object`

      - `type: "token_count"`

        Always `token_count`: the Token Count API.

        default: token_count

      - `id: string`

        Opaque identifier of the rate-limit group (for example, `rlg_01VPTCmyiu5ZLsWkcxYG2pY8`). It is the same in every organization and never changes, unlike the entry's own identifier, which differs per organization.

    - `OrganizationRateLimitFilesGroup object`

      - `type: "files"`

        Always `files`: the Files API.

        default: files

      - `id: string`

        Opaque identifier of the rate-limit group (for example, `rlg_01VPTCmyiu5ZLsWkcxYG2pY8`). It is the same in every organization and never changes, unlike the entry's own identifier, which differs per organization.

    - `OrganizationRateLimitSkillsGroup object`

      - `type: "skills"`

        Always `skills`: the Skills API.

        default: skills

      - `id: string`

        Opaque identifier of the rate-limit group (for example, `rlg_01VPTCmyiu5ZLsWkcxYG2pY8`). It is the same in every organization and never changes, unlike the entry's own identifier, which differs per organization.

    - `OrganizationRateLimitWebSearchGroup object`

      - `type: "web_search"`

        Always `web_search`: the Messages API web search tool.

        default: web_search

      - `id: string`

        Opaque identifier of the rate-limit group (for example, `rlg_01VPTCmyiu5ZLsWkcxYG2pY8`). It is the same in every organization and never changes, unlike the entry's own identifier, which differs per organization.

  - `limits: array of WorkspaceRateLimitValue`

    The workspace's limiter values for this group. By default only the limiter types with a workspace-level override are listed. With `include_inherited` set to `true`, the limiter types the workspace inherits from the organization are listed too, each marked by `source`.

    - `type: string`

      The limiter type (for example, `requests_per_minute` or `input_tokens_per_minute_cache_aware`).

    - `org_limit: number or null`

      The organization-level value for the same limiter type, for reference. `null` when the organization has no limit configured for this limiter type.

    - `source: WorkspaceRateLimitWorkspaceSource or WorkspaceRateLimitOrganizationSource`

      Where `value` comes from. `organization` values are listed only when `include_inherited` is `true`, and then `value` equals `org_limit`.

      - `WorkspaceRateLimitWorkspaceSource object`

        - `type: "workspace"`

          Always `workspace`: a workspace-level override is stored.

          default: workspace

      - `WorkspaceRateLimitOrganizationSource object`

        - `type: "organization"`

          Always `organization`: no workspace-level override is stored, so the organization's value applies.

          default: organization

    - `value: number`

      The workspace's value for this limiter type: the workspace-level override when `source.type` is `workspace`, otherwise the organization's value.

  - `models: array of string or null`

    Model names this entry's limits apply to, including aliases. `null` when `group.type` is not `"model_group"`. The list covers the models this workspace has access to, so it can differ between workspaces.

  - `rate_limit_id: string`

    The `id` of the organization's RateLimit entry this entry applies to.

  - `workspace_id: string`

    ID of the Workspace this entry applies to.

### Errors

Any method can also return the general [HTTP errors](https://platform.claude.com/docs/en/api/errors?sdk=http).

Each code below is the value of `error.details.error_code` in the response body.

- `sandbox_egress_restricted` (HTTP status 403)

  The request came from a Claude sandbox with restricted network access, which is not allowed to make this request. Send it from outside the sandbox, or from a sandbox with unrestricted network access.

### Example

```bash
curl https://api.anthropic.com/v1/organizations/workspaces/$WORKSPACE_ID/rate_limits/$RATE_LIMIT_ID \
    -H 'Content-Type: application/json' \
    -H 'anthropic-version: 2026-10-21' \
    -H "Authorization: Bearer $ANTHROPIC_API_KEY" \
    -d '{
          "limits": [
            {
              "type": "fast_itpmca",
              "value": 0
            }
          ]
        }'
```

#### Response (200)

```json
{
  "group": {
    "id": "id",
    "display_name": "display_name",
    "type": "model_group"
  },
  "limits": [
    {
      "org_limit": 0,
      "source": {
        "type": "workspace"
      },
      "type": "type",
      "value": 0
    }
  ],
  "models": [
    "string"
  ],
  "rate_limit_id": "rate_limit_id",
  "type": "workspace_rate_limit",
  "workspace_id": "workspace_id"
}
```

### Example (Claude Platform on AWS)

```bash
curl https://aws-external-anthropic.$AWS_REGION.api.aws/v1/organizations/workspaces/$WORKSPACE_ID/rate_limits/$RATE_LIMIT_ID \
    -H 'Content-Type: application/json' \
    -H 'anthropic-version: 2026-10-21' \
    --aws-sigv4 "aws:amz:$AWS_REGION:aws-external-anthropic" \
    --user "$AWS_ACCESS_KEY_ID:$AWS_SECRET_ACCESS_KEY" \
    -H "x-amz-security-token: $AWS_SESSION_TOKEN" \
    -H "anthropic-workspace-id: $ANTHROPIC_AWS_WORKSPACE_ID" \
    -d '{
          "limits": [
            {
              "type": "fast_itpmca",
              "value": 0
            }
          ]
        }'
```

## Domain types

### Workspace Rate Limit

- `WorkspaceRateLimit object`

  - `type: "workspace_rate_limit"`

    Object type. Always `workspace_rate_limit` for workspace rate-limit entries.

    default: workspace_rate_limit

  - `group: OrganizationRateLimitModelGroup or OrganizationRateLimitBatchGroup or OrganizationRateLimitTokenCountGroup or 3 more`

    The rate-limit group this entry's limits apply to.

    - `OrganizationRateLimitModelGroup object`

      - `type: "model_group"`

        Always `model_group`: a family of models.

        default: model_group

      - `id: string`

        Opaque identifier of the rate-limit group (for example, `rlg_01VPTCmyiu5ZLsWkcxYG2pY8`). It is the same in every organization and never changes, unlike the entry's own identifier, which differs per organization.

      - `display_name: string`

        Human-readable name of the model group (for example, `Claude Sonnet 4.x`). For display only; it may change.

    - `OrganizationRateLimitBatchGroup object`

      - `type: "batch"`

        Always `batch`: the Message Batches API.

        default: batch

      - `id: string`

        Opaque identifier of the rate-limit group (for example, `rlg_01VPTCmyiu5ZLsWkcxYG2pY8`). It is the same in every organization and never changes, unlike the entry's own identifier, which differs per organization.

    - `OrganizationRateLimitTokenCountGroup object`

      - `type: "token_count"`

        Always `token_count`: the Token Count API.

        default: token_count

      - `id: string`

        Opaque identifier of the rate-limit group (for example, `rlg_01VPTCmyiu5ZLsWkcxYG2pY8`). It is the same in every organization and never changes, unlike the entry's own identifier, which differs per organization.

    - `OrganizationRateLimitFilesGroup object`

      - `type: "files"`

        Always `files`: the Files API.

        default: files

      - `id: string`

        Opaque identifier of the rate-limit group (for example, `rlg_01VPTCmyiu5ZLsWkcxYG2pY8`). It is the same in every organization and never changes, unlike the entry's own identifier, which differs per organization.

    - `OrganizationRateLimitSkillsGroup object`

      - `type: "skills"`

        Always `skills`: the Skills API.

        default: skills

      - `id: string`

        Opaque identifier of the rate-limit group (for example, `rlg_01VPTCmyiu5ZLsWkcxYG2pY8`). It is the same in every organization and never changes, unlike the entry's own identifier, which differs per organization.

    - `OrganizationRateLimitWebSearchGroup object`

      - `type: "web_search"`

        Always `web_search`: the Messages API web search tool.

        default: web_search

      - `id: string`

        Opaque identifier of the rate-limit group (for example, `rlg_01VPTCmyiu5ZLsWkcxYG2pY8`). It is the same in every organization and never changes, unlike the entry's own identifier, which differs per organization.

  - `limits: array of WorkspaceRateLimitValue`

    The workspace's limiter values for this group. By default only the limiter types with a workspace-level override are listed. With `include_inherited` set to `true`, the limiter types the workspace inherits from the organization are listed too, each marked by `source`.

    - `type: string`

      The limiter type (for example, `requests_per_minute` or `input_tokens_per_minute_cache_aware`).

    - `org_limit: number or null`

      The organization-level value for the same limiter type, for reference. `null` when the organization has no limit configured for this limiter type.

    - `source: WorkspaceRateLimitWorkspaceSource or WorkspaceRateLimitOrganizationSource`

      Where `value` comes from. `organization` values are listed only when `include_inherited` is `true`, and then `value` equals `org_limit`.

      - `WorkspaceRateLimitWorkspaceSource object`

        - `type: "workspace"`

          Always `workspace`: a workspace-level override is stored.

          default: workspace

      - `WorkspaceRateLimitOrganizationSource object`

        - `type: "organization"`

          Always `organization`: no workspace-level override is stored, so the organization's value applies.

          default: organization

    - `value: number`

      The workspace's value for this limiter type: the workspace-level override when `source.type` is `workspace`, otherwise the organization's value.

  - `models: array of string or null`

    Model names this entry's limits apply to, including aliases. `null` when `group.type` is not `"model_group"`. The list covers the models this workspace has access to, so it can differ between workspaces.

  - `rate_limit_id: string`

    The `id` of the organization's RateLimit entry this entry applies to.

  - `workspace_id: string`

    ID of the Workspace this entry applies to.

### Workspace Rate Limit Organization Source

- `WorkspaceRateLimitOrganizationSource object`

  - `type: "organization"`

    Always `organization`: no workspace-level override is stored, so the organization's value applies.

    default: organization

### Workspace Rate Limit Type

- `WorkspaceRateLimitType = "fast_itpmca" or "fast_otpm" or "input_tokens_per_minute" or 6 more`

  Rate limiter type. `input_tokens_per_minute` counts every input token, cache reads included. `input_tokens_per_minute_cache_aware` does not count cache reads, and on current models the organization's input-token limit usually has this type. A workspace limit of either type applies alongside the organization's limit, not in place of it. Because cache reads count toward an `input_tokens_per_minute` limit, it can reject requests that read mostly from the cache while the organization's limit still has room.

  - `"fast_itpmca"`

  - `"fast_otpm"`

  - `"input_tokens_per_minute"`

  - `"input_tokens_per_minute_cache_aware"`

  - `"output_tokens_per_minute"`

  - `"requests_per_minute"`

  - `"tokens_per_day"`

  - `"tokens_per_minute"`

  - `"tool_uses_per_second"`

### Workspace Rate Limit Update Value

- `WorkspaceRateLimitUpdateValue object`

  - `type: WorkspaceRateLimitType`

    Rate limiter type. `input_tokens_per_minute` counts every input token, cache reads included. `input_tokens_per_minute_cache_aware` does not count cache reads, and on current models the organization's input-token limit usually has this type. A workspace limit of either type applies alongside the organization's limit, not in place of it. Because cache reads count toward an `input_tokens_per_minute` limit, it can reject requests that read mostly from the cache while the organization's limit still has room.

    - `"fast_itpmca"`

    - `"fast_otpm"`

    - `"input_tokens_per_minute"`

    - `"input_tokens_per_minute_cache_aware"`

    - `"output_tokens_per_minute"`

    - `"requests_per_minute"`

    - `"tokens_per_day"`

    - `"tokens_per_minute"`

    - `"tool_uses_per_second"`

  - `value: number or null`

    New limit value. Set to null to clear the workspace override and fall back to the organization limit.

    minimum: 0, maximum: 9007199254740991

### Workspace Rate Limit Value

- `WorkspaceRateLimitValue object`

  - `type: string`

    The limiter type (for example, `requests_per_minute` or `input_tokens_per_minute_cache_aware`).

  - `org_limit: number or null`

    The organization-level value for the same limiter type, for reference. `null` when the organization has no limit configured for this limiter type.

  - `source: WorkspaceRateLimitWorkspaceSource or WorkspaceRateLimitOrganizationSource`

    Where `value` comes from. `organization` values are listed only when `include_inherited` is `true`, and then `value` equals `org_limit`.

    - `WorkspaceRateLimitWorkspaceSource object`

      - `type: "workspace"`

        Always `workspace`: a workspace-level override is stored.

        default: workspace

    - `WorkspaceRateLimitOrganizationSource object`

      - `type: "organization"`

        Always `organization`: no workspace-level override is stored, so the organization's value applies.

        default: organization

  - `value: number`

    The workspace's value for this limiter type: the workspace-level override when `source.type` is `workspace`, otherwise the organization's value.

### Workspace Rate Limit Workspace Source

- `WorkspaceRateLimitWorkspaceSource object`

  - `type: "workspace"`

    Always `workspace`: a workspace-level override is stored.

    default: workspace