---
title: Rate Limits
url: https://platform.claude.com/docs/en/api/organization/rate_limits
---

# Rate Limits

## List Organization Rate Limits

**GET** `/v1/organizations/rate_limits`

List Messages API rate limits for your organization.

Each entry corresponds to one rate-limit group (either a model family
or an API-surface category such as the Message Batches API or the web
search tool) and contains the set of limiter values that apply to it.

When `limit` is omitted, every matching entry is returned in a single
page; when `limit` truncates the result, follow `next_page` to fetch
the remaining entries.

### Query parameters

- `group_type: optional "batch" or "files" or "model_group" or 3 more`

  Filter by group type.

  - `"batch"`

  - `"files"`

  - `"model_group"`

  - `"skills"`

  - `"token_count"`

  - `"web_search"`

- `limit: optional number`

  Maximum number of items to return per page. Ranges from `1` to `1000`.

  When omitted, every remaining entry is returned in a single page and `next_page` is `null`.

  minimum: 1, maximum: 1000

- `model: optional string`

  Filter to the single entry containing this model. Accepts full model names and aliases. Returns 404 if the model is not found or has no rate limits for this organization.

- `page: optional string`

  Opaque cursor from a previous response's `next_page`.

### Headers

- `"anthropic-version": optional string`

  The version of the Claude API you want to use.

  Read more about versioning and our version history [here](https://platform.claude.com/docs/en/api/versioning?sdk=http).

### Returns

- `data: array of OrganizationRateLimit`

  Rate-limit entries for the organization, one per group.

  - `type: "rate_limit"`

    Object type. Always `rate_limit` for organization rate-limit entries.

    default: rate_limit

  - `id: string`

    Identifier of this rate-limit entry. It is stable within the organization and differs between organizations; the group's own identifier is `group.id`. Pass it as `rate_limit_id` to set a workspace's overrides for this group.

  - `group: OrganizationRateLimitModelGroup or OrganizationRateLimitBatchGroup or OrganizationRateLimitTokenCountGroup or 3 more`

    The rate-limit group this entry's limits apply to.

    - `OrganizationRateLimitModelGroup object`

      - `type: "model_group"`

        Always `model_group`: a family of models.

        default: model_group

      - `id: string`

        Opaque identifier of the rate-limit group (for example, `rlg_01VPTCmyiu5ZLsWkcxYG2pY8`). It is the same in every organization and never changes, unlike the entry's own identifier, which differs per organization.

      - `display_name: string`

        Human-readable name of the model group (for example, `Claude Sonnet 4.x`). For display only; it may change.

    - `OrganizationRateLimitBatchGroup object`

      - `type: "batch"`

        Always `batch`: the Message Batches API.

        default: batch

      - `id: string`

        Opaque identifier of the rate-limit group (for example, `rlg_01VPTCmyiu5ZLsWkcxYG2pY8`). It is the same in every organization and never changes, unlike the entry's own identifier, which differs per organization.

    - `OrganizationRateLimitTokenCountGroup object`

      - `type: "token_count"`

        Always `token_count`: the Token Count API.

        default: token_count

      - `id: string`

        Opaque identifier of the rate-limit group (for example, `rlg_01VPTCmyiu5ZLsWkcxYG2pY8`). It is the same in every organization and never changes, unlike the entry's own identifier, which differs per organization.

    - `OrganizationRateLimitFilesGroup object`

      - `type: "files"`

        Always `files`: the Files API.

        default: files

      - `id: string`

        Opaque identifier of the rate-limit group (for example, `rlg_01VPTCmyiu5ZLsWkcxYG2pY8`). It is the same in every organization and never changes, unlike the entry's own identifier, which differs per organization.

    - `OrganizationRateLimitSkillsGroup object`

      - `type: "skills"`

        Always `skills`: the Skills API.

        default: skills

      - `id: string`

        Opaque identifier of the rate-limit group (for example, `rlg_01VPTCmyiu5ZLsWkcxYG2pY8`). It is the same in every organization and never changes, unlike the entry's own identifier, which differs per organization.

    - `OrganizationRateLimitWebSearchGroup object`

      - `type: "web_search"`

        Always `web_search`: the Messages API web search tool.

        default: web_search

      - `id: string`

        Opaque identifier of the rate-limit group (for example, `rlg_01VPTCmyiu5ZLsWkcxYG2pY8`). It is the same in every organization and never changes, unlike the entry's own identifier, which differs per organization.

  - `limits: array of OrganizationRateLimitValue`

    The limiter values that apply to this group.

    - `type: string`

      The limiter type (for example, `requests_per_minute` or `input_tokens_per_minute_cache_aware`).

    - `value: number`

      The configured limit value for this limiter type.

  - `models: array of string or null`

    Model names this entry's limits apply to, including aliases. `null` when `group.type` is not `"model_group"`. The list covers the models your organization has access to, so it can differ between organizations.

- `next_page: string or null`

  Opaque cursor for the next page of results, or `null` when no entries remain beyond this response.

### Example

```bash
curl https://api.anthropic.com/v1/organizations/rate_limits \
    -H 'anthropic-version: 2026-10-21' \
    -H "Authorization: Bearer $ANTHROPIC_API_KEY"
```

#### Response (200)

```json
{
  "data": [
    {
      "id": "id",
      "group": {
        "id": "id",
        "display_name": "display_name",
        "type": "model_group"
      },
      "limits": [
        {
          "type": "type",
          "value": 0
        }
      ],
      "models": [
        "string"
      ],
      "type": "rate_limit"
    }
  ],
  "next_page": "next_page"
}
```

### Example (Claude Platform on AWS)

```bash
curl https://aws-external-anthropic.$AWS_REGION.api.aws/v1/organizations/rate_limits \
    -H 'anthropic-version: 2026-10-21' \
    --aws-sigv4 "aws:amz:$AWS_REGION:aws-external-anthropic" \
    --user "$AWS_ACCESS_KEY_ID:$AWS_SECRET_ACCESS_KEY" \
    -H "x-amz-security-token: $AWS_SESSION_TOKEN" \
    -H "anthropic-workspace-id: $ANTHROPIC_AWS_WORKSPACE_ID"
```

### Example (Google Cloud, Anthropic managed)

```bash
curl https://claude.googleapis.com/v1/projects/$ANTHROPIC_GOOGLE_CLOUD_PROJECT/locations/global/claudeOrganization/invoke/v1/organizations/rate_limits \
    -H 'anthropic-version: 2026-10-21' \
    -H "Authorization: Bearer $(gcloud auth application-default print-access-token)"
```

## Domain types

### Organization Rate Limit

- `OrganizationRateLimit object`

  - `type: "rate_limit"`

    Object type. Always `rate_limit` for organization rate-limit entries.

    default: rate_limit

  - `id: string`

    Identifier of this rate-limit entry. It is stable within the organization and differs between organizations; the group's own identifier is `group.id`. Pass it as `rate_limit_id` to set a workspace's overrides for this group.

  - `group: OrganizationRateLimitModelGroup or OrganizationRateLimitBatchGroup or OrganizationRateLimitTokenCountGroup or 3 more`

    The rate-limit group this entry's limits apply to.

    - `OrganizationRateLimitModelGroup object`

      - `type: "model_group"`

        Always `model_group`: a family of models.

        default: model_group

      - `id: string`

        Opaque identifier of the rate-limit group (for example, `rlg_01VPTCmyiu5ZLsWkcxYG2pY8`). It is the same in every organization and never changes, unlike the entry's own identifier, which differs per organization.

      - `display_name: string`

        Human-readable name of the model group (for example, `Claude Sonnet 4.x`). For display only; it may change.

    - `OrganizationRateLimitBatchGroup object`

      - `type: "batch"`

        Always `batch`: the Message Batches API.

        default: batch

      - `id: string`

        Opaque identifier of the rate-limit group (for example, `rlg_01VPTCmyiu5ZLsWkcxYG2pY8`). It is the same in every organization and never changes, unlike the entry's own identifier, which differs per organization.

    - `OrganizationRateLimitTokenCountGroup object`

      - `type: "token_count"`

        Always `token_count`: the Token Count API.

        default: token_count

      - `id: string`

        Opaque identifier of the rate-limit group (for example, `rlg_01VPTCmyiu5ZLsWkcxYG2pY8`). It is the same in every organization and never changes, unlike the entry's own identifier, which differs per organization.

    - `OrganizationRateLimitFilesGroup object`

      - `type: "files"`

        Always `files`: the Files API.

        default: files

      - `id: string`

        Opaque identifier of the rate-limit group (for example, `rlg_01VPTCmyiu5ZLsWkcxYG2pY8`). It is the same in every organization and never changes, unlike the entry's own identifier, which differs per organization.

    - `OrganizationRateLimitSkillsGroup object`

      - `type: "skills"`

        Always `skills`: the Skills API.

        default: skills

      - `id: string`

        Opaque identifier of the rate-limit group (for example, `rlg_01VPTCmyiu5ZLsWkcxYG2pY8`). It is the same in every organization and never changes, unlike the entry's own identifier, which differs per organization.

    - `OrganizationRateLimitWebSearchGroup object`

      - `type: "web_search"`

        Always `web_search`: the Messages API web search tool.

        default: web_search

      - `id: string`

        Opaque identifier of the rate-limit group (for example, `rlg_01VPTCmyiu5ZLsWkcxYG2pY8`). It is the same in every organization and never changes, unlike the entry's own identifier, which differs per organization.

  - `limits: array of OrganizationRateLimitValue`

    The limiter values that apply to this group.

    - `type: string`

      The limiter type (for example, `requests_per_minute` or `input_tokens_per_minute_cache_aware`).

    - `value: number`

      The configured limit value for this limiter type.

  - `models: array of string or null`

    Model names this entry's limits apply to, including aliases. `null` when `group.type` is not `"model_group"`. The list covers the models your organization has access to, so it can differ between organizations.

### Organization Rate Limit Batch Group

- `OrganizationRateLimitBatchGroup object`

  - `type: "batch"`

    Always `batch`: the Message Batches API.

    default: batch

  - `id: string`

    Opaque identifier of the rate-limit group (for example, `rlg_01VPTCmyiu5ZLsWkcxYG2pY8`). It is the same in every organization and never changes, unlike the entry's own identifier, which differs per organization.

### Organization Rate Limit Files Group

- `OrganizationRateLimitFilesGroup object`

  - `type: "files"`

    Always `files`: the Files API.

    default: files

  - `id: string`

    Opaque identifier of the rate-limit group (for example, `rlg_01VPTCmyiu5ZLsWkcxYG2pY8`). It is the same in every organization and never changes, unlike the entry's own identifier, which differs per organization.

### Organization Rate Limit Model Group

- `OrganizationRateLimitModelGroup object`

  - `type: "model_group"`

    Always `model_group`: a family of models.

    default: model_group

  - `id: string`

    Opaque identifier of the rate-limit group (for example, `rlg_01VPTCmyiu5ZLsWkcxYG2pY8`). It is the same in every organization and never changes, unlike the entry's own identifier, which differs per organization.

  - `display_name: string`

    Human-readable name of the model group (for example, `Claude Sonnet 4.x`). For display only; it may change.

### Organization Rate Limit Skills Group

- `OrganizationRateLimitSkillsGroup object`

  - `type: "skills"`

    Always `skills`: the Skills API.

    default: skills

  - `id: string`

    Opaque identifier of the rate-limit group (for example, `rlg_01VPTCmyiu5ZLsWkcxYG2pY8`). It is the same in every organization and never changes, unlike the entry's own identifier, which differs per organization.

### Organization Rate Limit Token Count Group

- `OrganizationRateLimitTokenCountGroup object`

  - `type: "token_count"`

    Always `token_count`: the Token Count API.

    default: token_count

  - `id: string`

    Opaque identifier of the rate-limit group (for example, `rlg_01VPTCmyiu5ZLsWkcxYG2pY8`). It is the same in every organization and never changes, unlike the entry's own identifier, which differs per organization.

### Organization Rate Limit Value

- `OrganizationRateLimitValue object`

  - `type: string`

    The limiter type (for example, `requests_per_minute` or `input_tokens_per_minute_cache_aware`).

  - `value: number`

    The configured limit value for this limiter type.

### Organization Rate Limit Web Search Group

- `OrganizationRateLimitWebSearchGroup object`

  - `type: "web_search"`

    Always `web_search`: the Messages API web search tool.

    default: web_search

  - `id: string`

    Opaque identifier of the rate-limit group (for example, `rlg_01VPTCmyiu5ZLsWkcxYG2pY8`). It is the same in every organization and never changes, unlike the entry's own identifier, which differs per organization.