---
title: RBAC Groups
url: https://platform.claude.com/docs/en/api/organization/rbac_groups
---

# RBAC Groups

## Create RBAC Group

**POST** `/v1/organizations/rbac_groups`

Create an RBAC Group in the Claude Enterprise tenant. Groups created via the API have source type `"direct"`.

The RBAC Groups API is available to Claude Enterprise organizations only.

### Headers

- `"anthropic-version": optional string`

  The version of the Claude API you want to use.

  Read more about versioning and our version history [here](https://platform.claude.com/docs/en/api/versioning?sdk=http).

### Body parameters

- `name: string`

  Name of the RBAC Group. Not uniqueness-enforced.

  minLength: 1, maxLength: 255

### Returns

- `RBACGroup object`

  - `type: "rbac_group"`

    Object type.

    For RBAC Groups, this is always `"rbac_group"`.

    default: rbac_group

  - `id: string`

    ID of the RBAC Group.

  - `created_at: string`

    RFC 3339 timestamp of when the RBAC Group was created.

    format: date-time

  - `name: string`

    Name of the RBAC Group. Not uniqueness-enforced.

  - `role_ids: array of string or null`

    RBAC Role IDs attached to this RBAC Group. Role attachment is managed in the admin settings and is read-only on this API. `null` means role data was temporarily unavailable — retry to distinguish from an empty list.

  - `source_type: "direct" or "scim"`

    How the RBAC Group was created: `"direct"` for groups created directly (for example, in the organization's admin settings), `"scim"` for groups provisioned by the identity provider.

    - `"direct"`

    - `"scim"`

  - `updated_at: string`

    RFC 3339 timestamp of when the RBAC Group was last updated.

    format: date-time

### Errors

Any method can also return the general [HTTP errors](https://platform.claude.com/docs/en/api/errors?sdk=http).

Each code below is the value of `error.details.error_code` in the response body.

- `sandbox_egress_restricted` (HTTP status 403)

  The request came from a Claude sandbox with restricted network access, which is not allowed to make this request. Send it from outside the sandbox, or from a sandbox with unrestricted network access.

### Example

```bash
curl https://api.anthropic.com/v1/organizations/rbac_groups \
    -H 'Content-Type: application/json' \
    -H 'anthropic-version: 2026-10-21' \
    -H "Authorization: Bearer $ANTHROPIC_API_KEY" \
    -d '{
          "name": "Engineering"
        }'
```

#### Response (200)

```json
{
  "id": "rbac_group_012rppKaSVsmTo6NqRDXQXNF",
  "created_at": "2024-10-30T23:58:27.427722Z",
  "name": "Engineering",
  "role_ids": [
    "rbac_role_016J8xVtKpDq3Wy9ZmN2hR4s"
  ],
  "source_type": "direct",
  "type": "rbac_group",
  "updated_at": "2024-10-30T23:58:27.427722Z"
}
```

## List RBAC Groups

**GET** `/v1/organizations/rbac_groups`

List RBAC Groups in the Claude Enterprise tenant.

The RBAC Groups API is available to Claude Enterprise organizations only.

### Query parameters

- `limit: optional number`

  Number of items to return per page.

  Defaults to `20`. Ranges from `1` to `1000`.

  default: 20, minimum: 1, maximum: 1000

- `page: optional string`

  Optionally set to the `next_page` token from the previous response.

### Headers

- `"anthropic-version": optional string`

  The version of the Claude API you want to use.

  Read more about versioning and our version history [here](https://platform.claude.com/docs/en/api/versioning?sdk=http).

### Returns

- `data: array of RBACGroup`

  - `type: "rbac_group"`

    Object type.

    For RBAC Groups, this is always `"rbac_group"`.

    default: rbac_group

  - `id: string`

    ID of the RBAC Group.

  - `created_at: string`

    RFC 3339 timestamp of when the RBAC Group was created.

    format: date-time

  - `name: string`

    Name of the RBAC Group. Not uniqueness-enforced.

  - `role_ids: array of string or null`

    RBAC Role IDs attached to this RBAC Group. Role attachment is managed in the admin settings and is read-only on this API. `null` means role data was temporarily unavailable — retry to distinguish from an empty list.

  - `source_type: "direct" or "scim"`

    How the RBAC Group was created: `"direct"` for groups created directly (for example, in the organization's admin settings), `"scim"` for groups provisioned by the identity provider.

    - `"direct"`

    - `"scim"`

  - `updated_at: string`

    RFC 3339 timestamp of when the RBAC Group was last updated.

    format: date-time

- `has_more: boolean`

  Indicates if there are more results in the requested page direction.

- `next_page: string or null`

  Token to provide in as `page` in the subsequent request to retrieve the next page of data.

### Example

```bash
curl https://api.anthropic.com/v1/organizations/rbac_groups \
    -H 'anthropic-version: 2026-10-21' \
    -H "Authorization: Bearer $ANTHROPIC_API_KEY"
```

#### Response (200)

```json
{
  "data": [
    {
      "id": "rbac_group_012rppKaSVsmTo6NqRDXQXNF",
      "created_at": "2024-10-30T23:58:27.427722Z",
      "name": "Engineering",
      "role_ids": [
        "rbac_role_016J8xVtKpDq3Wy9ZmN2hR4s"
      ],
      "source_type": "direct",
      "type": "rbac_group",
      "updated_at": "2024-10-30T23:58:27.427722Z"
    }
  ],
  "has_more": false,
  "next_page": "eyJjdXJzb3IiOiAicmJhY19ncm91cF8wMSJ9"
}
```

## Get RBAC Group

**GET** `/v1/organizations/rbac_groups/{rbac_group_id}`

Retrieve an RBAC Group by ID.

The RBAC Groups API is available to Claude Enterprise organizations only.

### Path parameters

- `rbac_group_id: string`

  ID of the RBAC Group.

### Headers

- `"anthropic-version": optional string`

  The version of the Claude API you want to use.

  Read more about versioning and our version history [here](https://platform.claude.com/docs/en/api/versioning?sdk=http).

### Returns

- `RBACGroup object`

  - `type: "rbac_group"`

    Object type.

    For RBAC Groups, this is always `"rbac_group"`.

    default: rbac_group

  - `id: string`

    ID of the RBAC Group.

  - `created_at: string`

    RFC 3339 timestamp of when the RBAC Group was created.

    format: date-time

  - `name: string`

    Name of the RBAC Group. Not uniqueness-enforced.

  - `role_ids: array of string or null`

    RBAC Role IDs attached to this RBAC Group. Role attachment is managed in the admin settings and is read-only on this API. `null` means role data was temporarily unavailable — retry to distinguish from an empty list.

  - `source_type: "direct" or "scim"`

    How the RBAC Group was created: `"direct"` for groups created directly (for example, in the organization's admin settings), `"scim"` for groups provisioned by the identity provider.

    - `"direct"`

    - `"scim"`

  - `updated_at: string`

    RFC 3339 timestamp of when the RBAC Group was last updated.

    format: date-time

### Example

```bash
curl https://api.anthropic.com/v1/organizations/rbac_groups/$RBAC_GROUP_ID \
    -H 'anthropic-version: 2026-10-21' \
    -H "Authorization: Bearer $ANTHROPIC_API_KEY"
```

#### Response (200)

```json
{
  "id": "rbac_group_012rppKaSVsmTo6NqRDXQXNF",
  "created_at": "2024-10-30T23:58:27.427722Z",
  "name": "Engineering",
  "role_ids": [
    "rbac_role_016J8xVtKpDq3Wy9ZmN2hR4s"
  ],
  "source_type": "direct",
  "type": "rbac_group",
  "updated_at": "2024-10-30T23:58:27.427722Z"
}
```

## Update RBAC Group

**POST** `/v1/organizations/rbac_groups/{rbac_group_id}`

Update an RBAC Group's name. Groups provisioned by an identity provider (source type `"scim"`) cannot be modified via the API.

The RBAC Groups API is available to Claude Enterprise organizations only.

### Path parameters

- `rbac_group_id: string`

  ID of the RBAC Group.

### Headers

- `"anthropic-version": optional string`

  The version of the Claude API you want to use.

  Read more about versioning and our version history [here](https://platform.claude.com/docs/en/api/versioning?sdk=http).

### Body parameters

- `name: optional string or null`

  Name of the RBAC Group. Not uniqueness-enforced.

  minLength: 1, maxLength: 255

### Returns

- `RBACGroup object`

  - `type: "rbac_group"`

    Object type.

    For RBAC Groups, this is always `"rbac_group"`.

    default: rbac_group

  - `id: string`

    ID of the RBAC Group.

  - `created_at: string`

    RFC 3339 timestamp of when the RBAC Group was created.

    format: date-time

  - `name: string`

    Name of the RBAC Group. Not uniqueness-enforced.

  - `role_ids: array of string or null`

    RBAC Role IDs attached to this RBAC Group. Role attachment is managed in the admin settings and is read-only on this API. `null` means role data was temporarily unavailable — retry to distinguish from an empty list.

  - `source_type: "direct" or "scim"`

    How the RBAC Group was created: `"direct"` for groups created directly (for example, in the organization's admin settings), `"scim"` for groups provisioned by the identity provider.

    - `"direct"`

    - `"scim"`

  - `updated_at: string`

    RFC 3339 timestamp of when the RBAC Group was last updated.

    format: date-time

### Errors

Any method can also return the general [HTTP errors](https://platform.claude.com/docs/en/api/errors?sdk=http).

Each code below is the value of `error.details.error_code` in the response body.

- `sandbox_egress_restricted` (HTTP status 403)

  The request came from a Claude sandbox with restricted network access, which is not allowed to make this request. Send it from outside the sandbox, or from a sandbox with unrestricted network access.

### Example

```bash
curl https://api.anthropic.com/v1/organizations/rbac_groups/$RBAC_GROUP_ID \
    -H 'Content-Type: application/json' \
    -H 'anthropic-version: 2026-10-21' \
    -H "Authorization: Bearer $ANTHROPIC_API_KEY" \
    -d '{
          "name": "Engineering"
        }'
```

#### Response (200)

```json
{
  "id": "rbac_group_012rppKaSVsmTo6NqRDXQXNF",
  "created_at": "2024-10-30T23:58:27.427722Z",
  "name": "Engineering",
  "role_ids": [
    "rbac_role_016J8xVtKpDq3Wy9ZmN2hR4s"
  ],
  "source_type": "direct",
  "type": "rbac_group",
  "updated_at": "2024-10-30T23:58:27.427722Z"
}
```

## Delete RBAC Group

**DELETE** `/v1/organizations/rbac_groups/{rbac_group_id}`

Delete an RBAC Group. Groups provisioned by an identity provider (source type `"scim"`) cannot be deleted via the API while a directory is connected.

The RBAC Groups API is available to Claude Enterprise organizations only.

### Path parameters

- `rbac_group_id: string`

  ID of the RBAC Group.

### Headers

- `"anthropic-version": optional string`

  The version of the Claude API you want to use.

  Read more about versioning and our version history [here](https://platform.claude.com/docs/en/api/versioning?sdk=http).

### Returns

- `DeletedRBACGroup object`

  - `type: "rbac_group_deleted"`

    Deleted object type.

    For RBAC Groups, this is always `"rbac_group_deleted"`.

    default: rbac_group_deleted

  - `rbac_group_id: string`

    ID of the RBAC Group.

  - `id: string`

    **Deprecated**: Use `rbac_group_id` instead; `id` always has the same value.

    ID of the RBAC Group.

### Errors

Any method can also return the general [HTTP errors](https://platform.claude.com/docs/en/api/errors?sdk=http).

Each code below is the value of `error.details.error_code` in the response body.

- `rbac_group_grants_owner_access` (HTTP status 400)

  A role attached to an RBAC Group in the request grants owner access, so this API does not add members to that group (directly or through an invite), remove its members, or delete it. Make the change in the organization's admin settings in Claude.

- `rbac_group_owner_access_unconfirmed` (HTTP status 400)

  The API could not finish checking whether an RBAC Group in the request grants owner access, so it made no change. Retrying the same request will not help. Make the change in the organization's admin settings in Claude.

- `sandbox_egress_restricted` (HTTP status 403)

  The request came from a Claude sandbox with restricted network access, which is not allowed to make this request. Send it from outside the sandbox, or from a sandbox with unrestricted network access.

### Example

```bash
curl https://api.anthropic.com/v1/organizations/rbac_groups/$RBAC_GROUP_ID \
    -X DELETE \
    -H 'anthropic-version: 2026-10-21' \
    -H "Authorization: Bearer $ANTHROPIC_API_KEY"
```

#### Response (200)

```json
{
  "id": "rbac_group_012rppKaSVsmTo6NqRDXQXNF",
  "rbac_group_id": "rbac_group_012rppKaSVsmTo6NqRDXQXNF",
  "type": "rbac_group_deleted"
}
```

## Domain types

### Deleted RBAC Group

- `DeletedRBACGroup object`

  - `type: "rbac_group_deleted"`

    Deleted object type.

    For RBAC Groups, this is always `"rbac_group_deleted"`.

    default: rbac_group_deleted

  - `rbac_group_id: string`

    ID of the RBAC Group.

  - `id: string`

    **Deprecated**: Use `rbac_group_id` instead; `id` always has the same value.

    ID of the RBAC Group.

### RBAC Group

- `RBACGroup object`

  - `type: "rbac_group"`

    Object type.

    For RBAC Groups, this is always `"rbac_group"`.

    default: rbac_group

  - `id: string`

    ID of the RBAC Group.

  - `created_at: string`

    RFC 3339 timestamp of when the RBAC Group was created.

    format: date-time

  - `name: string`

    Name of the RBAC Group. Not uniqueness-enforced.

  - `role_ids: array of string or null`

    RBAC Role IDs attached to this RBAC Group. Role attachment is managed in the admin settings and is read-only on this API. `null` means role data was temporarily unavailable — retry to distinguish from an empty list.

  - `source_type: "direct" or "scim"`

    How the RBAC Group was created: `"direct"` for groups created directly (for example, in the organization's admin settings), `"scim"` for groups provisioned by the identity provider.

    - `"direct"`

    - `"scim"`

  - `updated_at: string`

    RFC 3339 timestamp of when the RBAC Group was last updated.

    format: date-time

### RBAC Group Grants Owner Access Error Details

- `RBACGroupGrantsOwnerAccessErrorDetails object`

  - `error_code: "rbac_group_grants_owner_access"`

### RBAC Group Owner Access Unconfirmed Error Details

- `RBACGroupOwnerAccessUnconfirmedErrorDetails object`

  - `error_code: "rbac_group_owner_access_unconfirmed"`

## Errors

### rbac_group_grants_owner_access

HTTP status 400

- `error_code: "rbac_group_grants_owner_access"`

  A role attached to an RBAC Group in the request grants owner access, so this API does not add members to that group (directly or through an invite), remove its members, or delete it. Make the change in the organization's admin settings in Claude.

  - `details: RBACGroupGrantsOwnerAccessErrorDetails`

    - `error_code: "rbac_group_grants_owner_access"`

### rbac_group_owner_access_unconfirmed

HTTP status 400

- `error_code: "rbac_group_owner_access_unconfirmed"`

  The API could not finish checking whether an RBAC Group in the request grants owner access, so it made no change. Retrying the same request will not help. Make the change in the organization's admin settings in Claude.

  - `details: RBACGroupOwnerAccessUnconfirmedErrorDetails`

    - `error_code: "rbac_group_owner_access_unconfirmed"`

## RBAC Groups › Members

### List RBAC Group Members

**GET** `/v1/organizations/rbac_groups/{rbac_group_id}/members`

List members of an RBAC Group.

The RBAC Groups API is available to Claude Enterprise organizations only.

#### Path parameters

- `rbac_group_id: string`

  ID of the RBAC Group.

#### Query parameters

- `limit: optional number`

  Number of items to return per page.

  Defaults to `20`. Ranges from `1` to `1000`.

  default: 20, minimum: 1, maximum: 1000

- `page: optional string`

  Optionally set to the `next_page` token from the previous response.

#### Headers

- `"anthropic-version": optional string`

  The version of the Claude API you want to use.

  Read more about versioning and our version history [here](https://platform.claude.com/docs/en/api/versioning?sdk=http).

#### Returns

- `data: array of RBACGroupMember`

  - `type: "rbac_group_member"`

    Object type.

    For RBAC Group Members, this is always `"rbac_group_member"`.

    default: rbac_group_member

  - `created_at: string`

    RFC 3339 timestamp of when the User was added to the RBAC Group.

    format: date-time

  - `email: string`

    Email of the User.

  - `rbac_group_id: string`

    ID of the RBAC Group.

  - `user_id: string`

    ID of the User.

- `has_more: boolean`

  Indicates if there are more results in the requested page direction.

- `next_page: string or null`

  Token to provide in as `page` in the subsequent request to retrieve the next page of data.

#### Example

```bash
curl https://api.anthropic.com/v1/organizations/rbac_groups/$RBAC_GROUP_ID/members \
    -H 'anthropic-version: 2026-10-21' \
    -H "Authorization: Bearer $ANTHROPIC_API_KEY"
```

##### Response (200)

```json
{
  "data": [
    {
      "created_at": "2024-10-30T23:58:27.427722Z",
      "email": "user@example.com",
      "rbac_group_id": "rbac_group_012rppKaSVsmTo6NqRDXQXNF",
      "type": "rbac_group_member",
      "user_id": "user_01WxYzAbCdEfGhJkMnPqRsTu"
    }
  ],
  "has_more": false,
  "next_page": "eyJjdXJzb3IiOiAicmJhY19ncm91cF8wMSJ9"
}
```

### Add RBAC Group Member

**POST** `/v1/organizations/rbac_groups/{rbac_group_id}/members`

Add a User to an RBAC Group. Membership of groups provisioned by an identity provider (source type `"scim"`) cannot be modified via the API.

The RBAC Groups API is available to Claude Enterprise organizations only.

#### Path parameters

- `rbac_group_id: string`

  ID of the RBAC Group.

#### Headers

- `"anthropic-version": optional string`

  The version of the Claude API you want to use.

  Read more about versioning and our version history [here](https://platform.claude.com/docs/en/api/versioning?sdk=http).

#### Body parameters

- `user_id: string`

  ID of the User.

#### Returns

- `RBACGroupMember object`

  - `type: "rbac_group_member"`

    Object type.

    For RBAC Group Members, this is always `"rbac_group_member"`.

    default: rbac_group_member

  - `created_at: string`

    RFC 3339 timestamp of when the User was added to the RBAC Group.

    format: date-time

  - `email: string`

    Email of the User.

  - `rbac_group_id: string`

    ID of the RBAC Group.

  - `user_id: string`

    ID of the User.

#### Errors

Any method can also return the general [HTTP errors](https://platform.claude.com/docs/en/api/errors?sdk=http).

Each code below is the value of `error.details.error_code` in the response body.

- `rbac_group_grants_owner_access` (HTTP status 400)

  A role attached to an RBAC Group in the request grants owner access, so this API does not add members to that group (directly or through an invite), remove its members, or delete it. Make the change in the organization's admin settings in Claude.

- `rbac_group_owner_access_unconfirmed` (HTTP status 400)

  The API could not finish checking whether an RBAC Group in the request grants owner access, so it made no change. Retrying the same request will not help. Make the change in the organization's admin settings in Claude.

- `sandbox_egress_restricted` (HTTP status 403)

  The request came from a Claude sandbox with restricted network access, which is not allowed to make this request. Send it from outside the sandbox, or from a sandbox with unrestricted network access.

#### Example

```bash
curl https://api.anthropic.com/v1/organizations/rbac_groups/$RBAC_GROUP_ID/members \
    -H 'Content-Type: application/json' \
    -H 'anthropic-version: 2026-10-21' \
    -H "Authorization: Bearer $ANTHROPIC_API_KEY" \
    -d '{
          "user_id": "user_01WxYzAbCdEfGhJkMnPqRsTu"
        }'
```

##### Response (200)

```json
{
  "created_at": "2024-10-30T23:58:27.427722Z",
  "email": "user@example.com",
  "rbac_group_id": "rbac_group_012rppKaSVsmTo6NqRDXQXNF",
  "type": "rbac_group_member",
  "user_id": "user_01WxYzAbCdEfGhJkMnPqRsTu"
}
```

### Remove RBAC Group Member

**DELETE** `/v1/organizations/rbac_groups/{rbac_group_id}/members/{user_id}`

Remove a User from an RBAC Group. Membership of groups provisioned by an identity provider (source type `"scim"`) cannot be modified via the API.

The RBAC Groups API is available to Claude Enterprise organizations only.

#### Path parameters

- `rbac_group_id: string`

  ID of the RBAC Group.

- `user_id: string`

  ID of the User.

#### Headers

- `"anthropic-version": optional string`

  The version of the Claude API you want to use.

  Read more about versioning and our version history [here](https://platform.claude.com/docs/en/api/versioning?sdk=http).

#### Returns

- `DeletedRBACGroupMember object`

  - `type: "rbac_group_member_deleted"`

    Deleted object type. For RBAC Group Members, this is always `"rbac_group_member_deleted"`.

    default: rbac_group_member_deleted

  - `rbac_group_id: string`

    ID of the RBAC Group.

  - `user_id: string`

    ID of the User.

#### Errors

Any method can also return the general [HTTP errors](https://platform.claude.com/docs/en/api/errors?sdk=http).

Each code below is the value of `error.details.error_code` in the response body.

- `rbac_group_grants_owner_access` (HTTP status 400)

  A role attached to an RBAC Group in the request grants owner access, so this API does not add members to that group (directly or through an invite), remove its members, or delete it. Make the change in the organization's admin settings in Claude.

- `rbac_group_owner_access_unconfirmed` (HTTP status 400)

  The API could not finish checking whether an RBAC Group in the request grants owner access, so it made no change. Retrying the same request will not help. Make the change in the organization's admin settings in Claude.

- `sandbox_egress_restricted` (HTTP status 403)

  The request came from a Claude sandbox with restricted network access, which is not allowed to make this request. Send it from outside the sandbox, or from a sandbox with unrestricted network access.

#### Example

```bash
curl https://api.anthropic.com/v1/organizations/rbac_groups/$RBAC_GROUP_ID/members/$USER_ID \
    -X DELETE \
    -H 'anthropic-version: 2026-10-21' \
    -H "Authorization: Bearer $ANTHROPIC_API_KEY"
```

##### Response (200)

```json
{
  "rbac_group_id": "rbac_group_012rppKaSVsmTo6NqRDXQXNF",
  "type": "rbac_group_member_deleted",
  "user_id": "user_01WxYzAbCdEfGhJkMnPqRsTu"
}
```