---
title: RBAC Roles
url: https://platform.claude.com/docs/en/api/organization/rbac_roles
---

# RBAC Roles

## List RBAC Roles

**GET** `/v1/organizations/rbac_roles`

List RBAC Roles in the organization.

The RBAC Roles API is available to Claude Enterprise organizations only.

### Query parameters

- `limit: optional number`

  Number of items to return per page.

  Defaults to `20`. Ranges from `1` to `1000`.

  default: 20, minimum: 1, maximum: 1000

- `page: optional string`

  Optionally set to the `next_page` token from the previous response.

### Headers

- `"anthropic-version": optional string`

  The version of the Claude API you want to use.

  Read more about versioning and our version history [here](https://platform.claude.com/docs/en/api/versioning?sdk=http).

### Returns

- `data: array of RBACRole`

  - `type: "rbac_role"`

    Object type.

    For RBAC Roles, this is always `"rbac_role"`.

    default: rbac_role

  - `id: string`

    ID of the RBAC Role.

  - `created_at: string`

    RFC 3339 datetime string indicating when the RBAC Role was created.

    format: date-time

  - `display_name: string`

    Name of the RBAC Role. For a built-in role, this is Anthropic's name for the access that the role grants. Anthropic may change this name, so to keep a lasting reference to a role, store its `id`.

  - `source: RBACRoleSource`

    Whether the RBAC Role is built-in or custom. More values of `type` may be added, so do not treat every role that is not `built_in` as `custom`.

    - `RBACRoleSourceBuiltIn object`

      - `type: "built_in"`

        Anthropic provisions the RBAC Role, and the organization's administrators cannot change or delete it.

        default: built_in

    - `RBACRoleSourceCustom object`

      - `type: "custom"`

        The organization's administrators can change and delete the RBAC Role.

        default: custom

  - `updated_at: string`

    RFC 3339 datetime string indicating when the RBAC Role was last updated.

    format: date-time

- `has_more: boolean`

  Indicates whether there are more results beyond this page.

- `next_page: string or null`

  Opaque cursor for the next page. Pass as the `page` parameter on the next
  request.

### Errors

Any method can also return the general [HTTP errors](https://platform.claude.com/docs/en/api/errors?sdk=http).

Each code below is the value of `error.details.error_code` in the response body.

- `organization_type_not_supported` (HTTP status 400)

  The endpoint does not support the organization's type. Each endpoint's description says which organization types it supports.

- `parent_organization_required` (HTTP status 400)

  The endpoint serves only organizations that belong to a parent organization, and this organization belongs to none.

### Example

```bash
curl https://api.anthropic.com/v1/organizations/rbac_roles \
    -H 'anthropic-version: 2026-10-21' \
    -H "Authorization: Bearer $ANTHROPIC_API_KEY"
```

#### Response (200)

```json
{
  "data": [
    {
      "id": "rbac_role_016J8xVtKpDq3Wy9ZmN2hR4s",
      "created_at": "2024-10-30T23:58:27.427722Z",
      "display_name": "Project Editor",
      "source": {
        "type": "built_in"
      },
      "type": "rbac_role",
      "updated_at": "2024-10-30T23:58:27.427722Z"
    }
  ],
  "has_more": true,
  "next_page": "eyJjdXJzb3IiOiAicmJhY19yb2xlXzAxIn0"
}
```

## Get RBAC Role

**GET** `/v1/organizations/rbac_roles/{rbac_role_id}`

Retrieve an RBAC Role by ID.

The RBAC Roles API is available to Claude Enterprise organizations only.

### Path parameters

- `rbac_role_id: string`

  ID of the RBAC Role.

### Headers

- `"anthropic-version": optional string`

  The version of the Claude API you want to use.

  Read more about versioning and our version history [here](https://platform.claude.com/docs/en/api/versioning?sdk=http).

### Returns

- `RBACRole object`

  - `type: "rbac_role"`

    Object type.

    For RBAC Roles, this is always `"rbac_role"`.

    default: rbac_role

  - `id: string`

    ID of the RBAC Role.

  - `created_at: string`

    RFC 3339 datetime string indicating when the RBAC Role was created.

    format: date-time

  - `display_name: string`

    Name of the RBAC Role. For a built-in role, this is Anthropic's name for the access that the role grants. Anthropic may change this name, so to keep a lasting reference to a role, store its `id`.

  - `source: RBACRoleSource`

    Whether the RBAC Role is built-in or custom. More values of `type` may be added, so do not treat every role that is not `built_in` as `custom`.

    - `RBACRoleSourceBuiltIn object`

      - `type: "built_in"`

        Anthropic provisions the RBAC Role, and the organization's administrators cannot change or delete it.

        default: built_in

    - `RBACRoleSourceCustom object`

      - `type: "custom"`

        The organization's administrators can change and delete the RBAC Role.

        default: custom

  - `updated_at: string`

    RFC 3339 datetime string indicating when the RBAC Role was last updated.

    format: date-time

### Errors

Any method can also return the general [HTTP errors](https://platform.claude.com/docs/en/api/errors?sdk=http).

Each code below is the value of `error.details.error_code` in the response body.

- `organization_type_not_supported` (HTTP status 400)

  The endpoint does not support the organization's type. Each endpoint's description says which organization types it supports.

- `parent_organization_required` (HTTP status 400)

  The endpoint serves only organizations that belong to a parent organization, and this organization belongs to none.

- `rbac_role_not_found` (HTTP status 404)

  No RBAC Role with this ID was found.

### Example

```bash
curl https://api.anthropic.com/v1/organizations/rbac_roles/$RBAC_ROLE_ID \
    -H 'anthropic-version: 2026-10-21' \
    -H "Authorization: Bearer $ANTHROPIC_API_KEY"
```

#### Response (200)

```json
{
  "id": "rbac_role_016J8xVtKpDq3Wy9ZmN2hR4s",
  "created_at": "2024-10-30T23:58:27.427722Z",
  "display_name": "Project Editor",
  "source": {
    "type": "built_in"
  },
  "type": "rbac_role",
  "updated_at": "2024-10-30T23:58:27.427722Z"
}
```

## Domain types

### RBAC Role

- `RBACRole object`

  - `type: "rbac_role"`

    Object type.

    For RBAC Roles, this is always `"rbac_role"`.

    default: rbac_role

  - `id: string`

    ID of the RBAC Role.

  - `created_at: string`

    RFC 3339 datetime string indicating when the RBAC Role was created.

    format: date-time

  - `display_name: string`

    Name of the RBAC Role. For a built-in role, this is Anthropic's name for the access that the role grants. Anthropic may change this name, so to keep a lasting reference to a role, store its `id`.

  - `source: RBACRoleSource`

    Whether the RBAC Role is built-in or custom. More values of `type` may be added, so do not treat every role that is not `built_in` as `custom`.

    - `RBACRoleSourceBuiltIn object`

      - `type: "built_in"`

        Anthropic provisions the RBAC Role, and the organization's administrators cannot change or delete it.

        default: built_in

    - `RBACRoleSourceCustom object`

      - `type: "custom"`

        The organization's administrators can change and delete the RBAC Role.

        default: custom

  - `updated_at: string`

    RFC 3339 datetime string indicating when the RBAC Role was last updated.

    format: date-time

### RBAC Role Source

- `RBACRoleSource = RBACRoleSourceBuiltIn or RBACRoleSourceCustom`

  - `RBACRoleSourceBuiltIn object`

    - `type: "built_in"`

      Anthropic provisions the RBAC Role, and the organization's administrators cannot change or delete it.

      default: built_in

  - `RBACRoleSourceCustom object`

    - `type: "custom"`

      The organization's administrators can change and delete the RBAC Role.

      default: custom

### RBAC Role Source Built In

- `RBACRoleSourceBuiltIn object`

  - `type: "built_in"`

    Anthropic provisions the RBAC Role, and the organization's administrators cannot change or delete it.

    default: built_in

### RBAC Role Source Custom

- `RBACRoleSourceCustom object`

  - `type: "custom"`

    The organization's administrators can change and delete the RBAC Role.

    default: custom

## RBAC Roles › Permissions

### List RBAC Role Permissions

**GET** `/v1/organizations/rbac_roles/{rbac_role_id}/permissions`

List the permissions an RBAC Role grants.

The RBAC Roles API is available to Claude Enterprise organizations only.

#### Path parameters

- `rbac_role_id: string`

  ID of the RBAC Role.

#### Query parameters

- `limit: optional number`

  Number of items to return per page.

  Defaults to `20`. Ranges from `1` to `1000`.

  default: 20, minimum: 1, maximum: 1000

- `page: optional string`

  Optionally set to the `next_page` token from the previous response.

#### Headers

- `"anthropic-version": optional string`

  The version of the Claude API you want to use.

  Read more about versioning and our version history [here](https://platform.claude.com/docs/en/api/versioning?sdk=http).

#### Returns

- `data: array of RBACRolePermission`

  - `type: "rbac_role_permission"`

    Object type.

    For RBAC Role Permissions, this is always `"rbac_role_permission"`.

    default: rbac_role_permission

  - `action: string`

    Action the permission grants on the resource.

    The vocabulary follows the resource: an `organization` grant carries a
    product-feature entitlement (for example `chat`), an admin-panel
    permission entitlement (`permission_*`), or a blanket capability-access
    mode — `capability_access_all` grants every product-feature entitlement
    except `inference_hooks_inspection`, which a role holds only through its
    own row, and `capability_access_all_ga` grants the subset of those for
    stable features as it stands at permission-check time; neither mode grants
    model-access entitlements. A consumer enumerating a role's per-feature grants should
    treat a blanket row as granting every product-feature entitlement it
    covers, or it will under-report the role's effective access. A `connector_tool` grant carries
    a tool-access action (`use` or `always_allow`); a `connector_scope` grant
    carries the scope action `grant` (the role may receive the named OAuth
    scope when tokens are minted for the connector); `connector` and
    `all_connectors` grants carry a tool-access action, the scope action, or
    an authentication-method action (`interactive` or `managed`).

  - `resource: RBACOrganizationPermissionResource or RBACConnectorToolPermissionResource or RBACConnectorScopePermissionResource or 2 more`

    What the permission applies to.

    A tagged union: `type` names the kind of resource and determines which
    identifier fields are present.

    - `RBACOrganizationPermissionResource object`

      - `type: "organization"`

        Kind of resource the permission applies to.

        default: organization

      - `organization_id: string`

        UUID of the organization the permission applies to.

    - `RBACConnectorToolPermissionResource object`

      - `type: "connector_tool"`

        Kind of resource the permission applies to.

        default: connector_tool

      - `connector_id: string`

        ID of the connector the permission applies to.

      - `tool_name: string`

        Published name of the connector tool the permission applies to.

        When the published name contains characters outside `[a-zA-Z0-9_-]` (or
        collides with a reserved form), it is server-encoded into a stable
        `{prefix}_{32-hex}` form — a shortened readable prefix of the name plus
        a hash — from which the published name is not recoverable.

    - `RBACConnectorScopePermissionResource object`

      - `type: "connector_scope"`

        Kind of resource the permission applies to.

        default: connector_scope

      - `connector_id: string`

        ID of the connector the permission applies to.

      - `scope: string`

        OAuth scope the permission names — the role may receive this scope when
        tokens are minted for the connector.

        Subject to the same encoding rule as `tool_name`: a scope containing
        characters outside `[a-zA-Z0-9_-]` (or colliding with a reserved form)
        appears server-encoded in a stable `{prefix}_{32-hex}` form. OAuth
        scopes routinely contain `:` and `/`, so most appear encoded.

    - `RBACConnectorPermissionResource object`

      - `type: "connector"`

        Kind of resource the permission applies to.

        default: connector

      - `connector_id: string`

        ID of the connector the permission applies to.

    - `RBACAllConnectorsPermissionResource object`

      - `type: "all_connectors"`

        Kind of resource the permission applies to.

        default: all_connectors

- `has_more: boolean`

  Indicates whether there are more results beyond this page.

- `next_page: string or null`

  Opaque cursor for the next page. Pass as the `page` parameter on the next
  request.

#### Errors

Any method can also return the general [HTTP errors](https://platform.claude.com/docs/en/api/errors?sdk=http).

Each code below is the value of `error.details.error_code` in the response body.

- `organization_type_not_supported` (HTTP status 400)

  The endpoint does not support the organization's type. Each endpoint's description says which organization types it supports.

- `parent_organization_required` (HTTP status 400)

  The endpoint serves only organizations that belong to a parent organization, and this organization belongs to none.

- `rbac_role_not_found` (HTTP status 404)

  No RBAC Role with this ID was found.

#### Example

```bash
curl https://api.anthropic.com/v1/organizations/rbac_roles/$RBAC_ROLE_ID/permissions \
    -H 'anthropic-version: 2026-10-21' \
    -H "Authorization: Bearer $ANTHROPIC_API_KEY"
```

##### Response (200)

```json
{
  "data": [
    {
      "action": "use",
      "resource": {
        "organization_id": "3c4f5e6d-7a8b-49c0-9d1e-2f3a4b5c6d7e",
        "type": "organization"
      },
      "type": "rbac_role_permission"
    }
  ],
  "has_more": true,
  "next_page": "eyJjdXJzb3IiOiAicmJhY19yb2xlXzAxIn0"
}
```