---
title: Remove a Telemetry Destination Workspace
url: https://platform.claude.com/docs/en/api/organization/telemetry_destinations/workspaces/remove
---

# Remove a Telemetry Destination Workspace

**DELETE** `/v1/organizations/telemetry_destinations/{destination_id}/workspaces/{workspace_id}`

Remove one workspace from a destination's workspace list.

Under `include` the workspace's spans stop going to the destination. Under `exclude` they start. An archived workspace can be removed too.

The API returns 404 when the workspace isn't on the list. A destination whose `workspaces.type` is `all` doesn't have a list, so the API returns 400.

See the [OpenTelemetry export guide](https://platform.claude.com/docs/en/manage-claude/opentelemetry/api?sdk=http#choose-workspaces-for-a-destination) to learn more about choosing the workspaces of a destination.

## Path parameters

- `destination_id: string`

  ID of the destination (`tdst_...`).

- `workspace_id: string`

  ID of the workspace to remove (`wrkspc_...`).

## Headers

- `"anthropic-version": optional string`

  The version of the Claude API you want to use.

  Read more about versioning and our version history [here](https://platform.claude.com/docs/en/api/versioning?sdk=http).

## Returns

- `DeletedTelemetryDestinationWorkspace object`

  Confirmation that a workspace was removed from a destination's list.

  - `type: "telemetry_destination_workspace_deleted"`

  - `telemetry_destination_id: string`

    ID of the telemetry destination (`tdst_...`).

  - `workspace_id: string`

    ID of the workspace that was removed (`wrkspc_...`).

## Example

```bash
curl https://api.anthropic.com/v1/organizations/telemetry_destinations/$DESTINATION_ID/workspaces/$WORKSPACE_ID \
    -X DELETE \
    -H 'anthropic-version: 2026-10-21' \
    -H "Authorization: Bearer $ANTHROPIC_API_KEY"
```

### Response (200)

```json
{
  "telemetry_destination_id": "telemetry_destination_id",
  "type": "telemetry_destination_workspace_deleted",
  "workspace_id": "workspace_id"
}
```

## Example (Claude Platform on AWS)

```bash
curl https://aws-external-anthropic.$AWS_REGION.api.aws/v1/organizations/telemetry_destinations/$DESTINATION_ID/workspaces/$WORKSPACE_ID \
    -X DELETE \
    -H 'anthropic-version: 2026-10-21' \
    --aws-sigv4 "aws:amz:$AWS_REGION:aws-external-anthropic" \
    --user "$AWS_ACCESS_KEY_ID:$AWS_SECRET_ACCESS_KEY" \
    -H "x-amz-security-token: $AWS_SESSION_TOKEN" \
    -H "anthropic-workspace-id: $ANTHROPIC_AWS_WORKSPACE_ID"
```

## Example (Google Cloud, Anthropic managed)

```bash
curl https://claude.googleapis.com/v1/projects/$ANTHROPIC_GOOGLE_CLOUD_PROJECT/locations/global/claudeOrganization/invoke/v1/organizations/telemetry_destinations/$DESTINATION_ID/workspaces/$WORKSPACE_ID \
    -X DELETE \
    -H 'anthropic-version: 2026-10-21' \
    -H "Authorization: Bearer $(gcloud auth application-default print-access-token)"
```