---
title: Remove Federation Rule Workspace
url: https://platform.claude.com/docs/en/api/organization/federation/rules/workspaces/remove
---

# Remove Federation Rule Workspace

**DELETE** `/v1/organizations/federation_rules/{federation_rule_id}/workspaces/{workspace_id}`

**Requires an OAuth access token with the `org:admin` scope**, from `ant auth login --scope org:admin` or a workload identity federation rule; Admin API keys are not accepted. See [Manage WIF with the Admin API](https://platform.claude.com/docs/en/manage-claude/wif-admin-api?sdk=http).

Disable a federation rule for a workspace.

Idempotent; succeeds even if the enablement was already removed. With an
OAuth token, you can manage rules whose `oauth_scope` is
`workspace:developer` or `workspace:inference`. For other scopes, you may
need a Console session. See [Permissions and
constraints](https://platform.claude.com/docs/en/manage-claude/wif-admin-api?sdk=http#permissions-and-constraints).

## Path parameters

- `federation_rule_id: string`

  ID of the federation rule.

- `workspace_id: string`

  ID of the workspace to disable for.

## Headers

- `"anthropic-version": optional string`

  The version of the Claude API you want to use.

  Read more about versioning and our version history [here](https://platform.claude.com/docs/en/api/versioning?sdk=http).

## Returns

- `type: "federation_rule_workspace_deleted"`

  default: federation_rule_workspace_deleted

- `federation_rule_id: string`

  Tagged ID of the federation rule.

- `workspace_id: string`

  Tagged ID of the workspace named in the delete request. Removal is idempotent.

## Errors

Any method can also return the general [HTTP errors](https://platform.claude.com/docs/en/api/errors?sdk=http).

Each code below is the value of `error.details.error_code` in the response body.

- `sandbox_egress_restricted` (HTTP status 403)

  The request came from a Claude sandbox with restricted network access, which is not allowed to make this request. Send it from outside the sandbox, or from a sandbox with unrestricted network access.

## Example

```bash
curl https://api.anthropic.com/v1/organizations/federation_rules/$FEDERATION_RULE_ID/workspaces/$WORKSPACE_ID \
    -X DELETE \
    -H 'anthropic-version: 2026-10-21' \
    -H "Authorization: Bearer $ANTHROPIC_API_KEY"
```

### Response (200)

```json
{
  "federation_rule_id": "federation_rule_id",
  "type": "federation_rule_workspace_deleted",
  "workspace_id": "workspace_id"
}
```