---
title: Remove Plugin Installation Setting
url: https://platform.claude.com/docs/en/api/organization/plugins/installation_settings/remove
---

# Remove Plugin Installation Setting

**DELETE** `/v1/organizations/plugins/{plugin_id}/installation_settings/{target}`

Remove an organization-owned Plugin's own installation setting for the whole
organization or for one RBAC Group.

Removing the `organization` target returns the Plugin to its marketplace's default
installation setting and leaves the groups' settings in place. Removing a group's
setting makes the group's members fall back to the Plugin's organization-wide setting
or to the settings of their other groups.

A target that holds no setting of its own returns 404 (a Plugin that already inherits
its marketplace's default holds no `organization` setting), and so does a member-owned
Plugin.

A removal counts as one of the Plugin's installation-setting writes: send all of those
writes one at a time. If several arrive for the same Plugin at the same time, the server
handles them one after another and can answer some of them with `503` and
`x-should-retry: true` instead of applying them; wait a second or two and send the
removal again. A `404` on the repeat means the setting is already gone.

**Accepted credentials:** an Admin API key with the `write:plugins` scope.

**Rate limit:** 60 requests per minute per organization, shared by all Plugins API requests that create, change, or delete something.

The `anthropic-beta: ce-plugins-2026-09-01` header is accepted but not required. A request without it must send `anthropic-version`. The Plugins API is available to Claude Enterprise organizations only. It is not available to Claude Platform (Claude Console) organizations, or to organizations with HIPAA readiness enabled.

## Path parameters

- `plugin_id: string`

  ID of the Plugin (prefixed `plugin_`).

- `target: string`

  The target whose own setting is removed: the literal `organization` for the Plugin's organization-wide setting, or an RBAC Group's ID (prefixed `rbac_group_`) for that group's own setting. Removing the `organization` setting returns the Plugin to its marketplace's default.

## Headers

- `"anthropic-version": optional string`

  The version of the Claude API you want to use.

  Read more about versioning and our version history [here](https://platform.claude.com/docs/en/api/versioning?sdk=http).

## Returns

- `DeletedPluginInstallationSetting object`

  Confirmation that one target's installation setting was removed, naming
  the Plugin and the target in place of an ID.

  - `type: "plugin_installation_setting_deleted"`

    Always `plugin_installation_setting_deleted`.

    default: plugin_installation_setting_deleted

  - `plugin_id: string`

    The Plugin's ID.

  - `target: PluginInstallationTarget`

    Whose setting was removed.

    - `PluginTargetOrganization object`

      - `type: "organization"`

        Every member of the organization.

        default: organization

    - `PluginTargetRBACGroup object`

      - `type: "rbac_group"`

        An RBAC Group.

        default: rbac_group

      - `rbac_group_id: string`

        The RBAC Group's ID.

## Errors

Any method can also return the general [HTTP errors](https://platform.claude.com/docs/en/api/errors?sdk=http).

Each code below is the value of `error.details.error_code` in the response body.

- `sandbox_egress_restricted` (HTTP status 403)

  The request came from a Claude sandbox with restricted network access, which is not allowed to make this request. Send it from outside the sandbox, or from a sandbox with unrestricted network access.

## Example

```bash
curl https://api.anthropic.com/v1/organizations/plugins/$PLUGIN_ID/installation_settings/$TARGET \
    -X DELETE \
    -H 'anthropic-version: 2026-10-21' \
    -H "Authorization: Bearer $ANTHROPIC_API_KEY"
```

### Response (200)

```json
{
  "plugin_id": "plugin_01JyHfbRkZvD1gW7oTqXc3Ne",
  "target": {
    "type": "organization"
  },
  "type": "plugin_installation_setting_deleted"
}
```