---
title: Remove RBAC Group Member
url: https://platform.claude.com/docs/en/api/organization/rbac_groups/members/remove
---

# Remove RBAC Group Member

**DELETE** `/v1/organizations/rbac_groups/{rbac_group_id}/members/{user_id}`

Remove a User from an RBAC Group. Membership of groups provisioned by an identity provider (source type `"scim"`) cannot be modified via the API.

The RBAC Groups API is available to Claude Enterprise organizations only.

## Path parameters

- `rbac_group_id: string`

  ID of the RBAC Group.

- `user_id: string`

  ID of the User.

## Headers

- `"anthropic-version": optional string`

  The version of the Claude API you want to use.

  Read more about versioning and our version history [here](https://platform.claude.com/docs/en/api/versioning?sdk=http).

## Returns

- `DeletedRBACGroupMember object`

  - `type: "rbac_group_member_deleted"`

    Deleted object type. For RBAC Group Members, this is always `"rbac_group_member_deleted"`.

    default: rbac_group_member_deleted

  - `rbac_group_id: string`

    ID of the RBAC Group.

  - `user_id: string`

    ID of the User.

## Errors

Any method can also return the general [HTTP errors](https://platform.claude.com/docs/en/api/errors?sdk=http).

Each code below is the value of `error.details.error_code` in the response body.

- `rbac_group_grants_owner_access` (HTTP status 400)

  A role attached to an RBAC Group in the request grants owner access, so this API does not add members to that group (directly or through an invite), remove its members, or delete it. Make the change in the organization's admin settings in Claude.

- `rbac_group_owner_access_unconfirmed` (HTTP status 400)

  The API could not finish checking whether an RBAC Group in the request grants owner access, so it made no change. Retrying the same request will not help. Make the change in the organization's admin settings in Claude.

- `sandbox_egress_restricted` (HTTP status 403)

  The request came from a Claude sandbox with restricted network access, which is not allowed to make this request. Send it from outside the sandbox, or from a sandbox with unrestricted network access.

## Example

```bash
curl https://api.anthropic.com/v1/organizations/rbac_groups/$RBAC_GROUP_ID/members/$USER_ID \
    -X DELETE \
    -H 'anthropic-version: 2026-10-21' \
    -H "Authorization: Bearer $ANTHROPIC_API_KEY"
```

### Response (200)

```json
{
  "rbac_group_id": "rbac_group_012rppKaSVsmTo6NqRDXQXNF",
  "type": "rbac_group_member_deleted",
  "user_id": "user_01WxYzAbCdEfGhJkMnPqRsTu"
}
```