---
title: Remove User
url: https://platform.claude.com/docs/en/api/organization/users/remove
---

# Remove User

**DELETE** `/v1/organizations/users/{user_id}`

Remove a member from the organization.

## Path parameters

- `user_id: string`

  ID of the User.

## Headers

- `"anthropic-version": optional string`

  The version of the Claude API you want to use.

  Read more about versioning and our version history [here](https://platform.claude.com/docs/en/api/versioning?sdk=http).

## Returns

- `type: "user_deleted"`

  Deleted object type.

  For Users, this is always `"user_deleted"`.

  default: user_deleted

- `user_id: string`

  ID of the User.

- `id: string`

  **Deprecated**: Use `user_id` instead; `id` always has the same value.

  ID of the User.

## Errors

Any method can also return the general [HTTP errors](https://platform.claude.com/docs/en/api/errors?sdk=http).

Each code below is the value of `error.details.error_code` in the response body.

- `cannot_remove_last_member` (HTTP status 400)

  The user is the organization's only member. Add another member before removing this one.

- `api_key_requester_unconfirmed` (HTTP status 403)

  The API could not confirm that this request came from your organization, so it refused a change to an API key. If you were updating an API key, the key did not change. If you were archiving a service account, it is archived, but some of its API keys are not. If you were removing a user, they are still a member, but they may be signed out and some of their API keys may be turned off. It is safe to send the same request again. If the error continues, contact Anthropic support and give them the `request_id` from this response.

- `sandbox_egress_restricted` (HTTP status 403)

  The request came from a Claude sandbox with restricted network access, which is not allowed to make this request. Send it from outside the sandbox, or from a sandbox with unrestricted network access.

- `concurrent_membership_change` (HTTP status 409)

  Another change to the organization's members is in progress. Retry the request once it completes.

## Example

```bash
curl https://api.anthropic.com/v1/organizations/users/$USER_ID \
    -X DELETE \
    -H 'anthropic-version: 2026-10-21' \
    -H "Authorization: Bearer $ANTHROPIC_API_KEY"
```

### Response (200)

```json
{
  "id": "user_01WxYzAbCdEfGhJkMnPqRsTu",
  "type": "user_deleted",
  "user_id": "user_01WxYzAbCdEfGhJkMnPqRsTu"
}
```