---
title: Remove Workspace From Service Account
url: https://platform.claude.com/docs/en/api/organization/service_accounts/workspaces/remove
---

# Remove Workspace From Service Account

**DELETE** `/v1/organizations/service_accounts/{service_account_id}/workspaces/{workspace_id}`

**Requires an OAuth access token with the `org:admin` scope**, from `ant auth login --scope org:admin` or a workload identity federation rule; Admin API keys are not accepted. See [Manage WIF with the Admin API](https://platform.claude.com/docs/en/manage-claude/wif-admin-api?sdk=http).

Remove a service account from a workspace.

Mirror of `DELETE /workspaces/{workspace_id}/service_accounts/{service_account_id}`,
addressed from the service-account side. Removal is idempotent (returns
200 even if the membership was already removed). A DELETE against the
implicit default-workspace membership returns 200 but is a no-op and the
membership persists; deleting an explicit default-workspace row reverts
to the implicit `workspace_user` membership. Archived workspaces return
400.

## Path parameters

- `service_account_id: string`

  ID of the service account.

- `workspace_id: string`

  ID of the workspace.

## Headers

- `"anthropic-version": optional string`

  The version of the Claude API you want to use.

  Read more about versioning and our version history [here](https://platform.claude.com/docs/en/api/versioning?sdk=http).

## Returns

- `type: "service_account_workspace_member_deleted"`

  default: service_account_workspace_member_deleted

- `service_account_id: string`

  Tagged service account ID (`svac_...`) named in the delete request. Removal is idempotent; see the endpoint description for the implicit-membership no-op.

- `workspace_id: string`

  Tagged workspace ID (`wrkspc_...`) named in the delete request.

## Errors

Any method can also return the general [HTTP errors](https://platform.claude.com/docs/en/api/errors?sdk=http).

Each code below is the value of `error.details.error_code` in the response body.

- `sandbox_egress_restricted` (HTTP status 403)

  The request came from a Claude sandbox with restricted network access, which is not allowed to make this request. Send it from outside the sandbox, or from a sandbox with unrestricted network access.

## Example

```bash
curl https://api.anthropic.com/v1/organizations/service_accounts/$SERVICE_ACCOUNT_ID/workspaces/$WORKSPACE_ID \
    -X DELETE \
    -H 'anthropic-version: 2026-10-21' \
    -H "Authorization: Bearer $ANTHROPIC_API_KEY"
```

### Response (200)

```json
{
  "service_account_id": "service_account_id",
  "type": "service_account_workspace_member_deleted",
  "workspace_id": "workspace_id"
}
```