---
title: Retrieve a Telemetry Destination
url: https://platform.claude.com/docs/en/api/organization/telemetry_destinations/retrieve
---

# Retrieve a Telemetry Destination

**GET** `/v1/organizations/telemetry_destinations/{destination_id}`

Read a destination's configuration, state, and most recent delivery results.

See the [OpenTelemetry export guide](https://platform.claude.com/docs/en/manage-claude/opentelemetry/api?sdk=http#delivery-and-health) to learn how the API delivers spans and when it disables a destination.

## Path parameters

- `destination_id: string`

  ID of the destination (`tdst_...`).

## Headers

- `"anthropic-version": optional string`

  The version of the Claude API you want to use.

  Read more about versioning and our version history [here](https://platform.claude.com/docs/en/api/versioning?sdk=http).

## Returns

- `TelemetryDestination object`

  An OpenTelemetry destination: an OTLP/HTTP endpoint, the request headers sent with every delivery to it, what the exported spans contain, and which workspaces it covers. A destination belongs to an organization. A workspace's spans go to every enabled destination that covers it.

  - `type: "telemetry_destination"`

  - `id: string`

    The unique ID of the destination (`tdst_...`).

  - `created_at: string`

    Time the destination was created.

    format: date-time

  - `delivery_health: TelemetryDestinationDeliveryHealth`

    The most recent delivery results for this destination.

    - `traces: TelemetryDestinationSignalDeliveryHealth`

      The most recent results of the deliveries of spans to this destination.

      - `last_error: string or null`

        A message that describes the most recent failed delivery to the destination, or `null` if no delivery has failed yet.

        Examples are `temporary DNS failure`, `TLS failure`, `timeout`, `connection failure`, `invalid address`, `HTTP error (status 503)`, and `redirect (status 301)`. The message is `invalid address` both for a hostname that doesn't exist and for an address that isn't publicly routable. It never contains the endpoint's response body, a header value, a network address, or TLS details.

        `last_error` and `last_error_at` always change together. A later successful delivery doesn't clear them. If `last_success_at` is later than `last_error_at`, a delivery has succeeded since this failure.

        See the [OpenTelemetry export guide](https://platform.claude.com/docs/en/manage-claude/opentelemetry/api?sdk=http#delivery-errors) to learn the likely cause of each error.

      - `last_error_at: string or null`

        Time of the failure that `last_error` describes. Changes together with `last_error`. Null until a delivery first fails.

        format: date-time

      - `last_success_at: string or null`

        Time of the most recent successful delivery to the destination, or `null` if no delivery has succeeded yet.

        format: date-time

  - `display_name: string or null`

    Human-readable name for the destination. Null when none was set.

  - `endpoint_url: string`

    The base URL of the destination's OTLP/HTTP endpoint, exactly as registered.

    The API appends the per-signal path, such as `/v1/traces`, on delivery, unless `traces.endpoint_url` is set.

  - `header_names: array of string`

    Names of the registered request headers. Header values are write-only and are never returned.

  - `state: TelemetryDestinationState`

    Whether the destination receives deliveries.

    - `TelemetryDestinationStateEnabled object`

      The telemetry destination receives the spans of the workspaces that it covers.

      - `type: "enabled"`

    - `TelemetryDestinationStateDisabled object`

      The API doesn't deliver anything to the telemetry destination.

      Spans produced while it is disabled aren't delivered later.

      - `type: "disabled"`

      - `reason: TelemetryDestinationDisabledReason`

        Whether a caller or the API disabled the destination and, when the API did, why. Read-only.

        - `TelemetryDestinationDisabledReasonCaller object`

          A caller disabled the destination with an update that set `state` to `disabled`.

          - `type: "caller"`

        - `TelemetryDestinationDisabledReasonSustainedFailure object`

          The API disabled the destination because deliveries to it failed, with no successful delivery in between, for longer than a threshold that Anthropic configures and that is not part of this contract. The reason is `invalid_address` instead when the most recent failed delivery failed with an invalid address.

          - `type: "sustained_failure"`

        - `TelemetryDestinationDisabledReasonInvalidAddress object`

          The API disabled the destination because deliveries to it failed for longer than the same threshold as for `sustained_failure`, and the most recent failed delivery failed with an invalid address: the DNS answer says that the endpoint's hostname doesn't exist or doesn't have an address, or the address that the API would connect to isn't publicly routable or is reserved, for example a loopback, link-local, private-network, or cloud-metadata address. The API doesn't connect to such an address, and retries the delivery a bounded number of times as it does after a timeout. A timeout or a server failure of the DNS lookup is a temporary DNS failure instead, not an invalid address.

          - `type: "invalid_address"`

        - `TelemetryDestinationDisabledReasonRedirect object`

          The API disabled the destination because the endpoint answered a delivery with a 3xx status. Redirects are never followed, and one such answer disables the destination at once.

          - `type: "redirect"`

  - `traces: TelemetryDestinationTraces`

    The destination's settings for the traces it receives.

    - `content_mode: TelemetryDestinationContentMode`

      What the exported spans contain.

      - `"metadata_only"`

        The spans contain identifiers, timing, status, token counts, and similar metadata. They don't contain prompt text, completion text, or tool inputs and outputs.

      - `"content"`

        The spans contain the same metadata as `metadata_only`, plus message and tool content.

        An organization with a data-handling restriction, such as under HIPAA, can't choose this mode. The API exports only metadata for such an organization, even to a destination that already has `content`.

    - `enabled: boolean`

      Whether the destination receives traces. A destination whose `enabled` is false keeps its other settings.

    - `endpoint_url: string or null`

      The full URL that the API posts traces to, exactly as registered, or `null` if the destination doesn't have one.

      When it is `null`, the API posts traces to the destination's `endpoint_url` with `/v1/traces` appended.

    - `max_content_bytes: number or null`

      The most bytes of content that one exported span can contain, or `null` if only the API's maximum applies.

      Content means model prompts and responses, and tool inputs and outputs. The API shortens longer content to this size before it delivers the span. A destination whose `content_mode` is `metadata_only` keeps this value. It applies once `content_mode` is `content`.

      format: int32

  - `updated_at: string`

    Time of the last change to the destination's configuration or state. Changes to `delivery_health` don't change it.

    An update that sets a header value always changes it, even when the value is the same as before. Adding or removing a single workspace on the destination's list doesn't change it. An update that changes the list does.

    format: date-time

  - `workspaces: TelemetryDestinationWorkspaces`

    Which of the organization's workspaces the destination covers.

    - `TelemetryDestinationWorkspacesAll object`

      The destination covers every workspace of the organization, including the default workspace, archived workspaces, and workspaces created later. It doesn't have a list.

      - `type: "all"`

    - `TelemetryDestinationWorkspacesInclude object`

      The destination covers the workspaces on its list, and no others.

      - `type: "include"`

    - `TelemetryDestinationWorkspacesExclude object`

      The destination covers every workspace of the organization except the workspaces on its list. A workspace created later is covered until it is added to the list.

      - `type: "exclude"`

## Example

```bash
curl https://api.anthropic.com/v1/organizations/telemetry_destinations/$DESTINATION_ID \
    -H 'anthropic-version: 2026-10-21' \
    -H "Authorization: Bearer $ANTHROPIC_API_KEY"
```

### Response (200)

```json
{
  "id": "id",
  "created_at": "2019-12-27T18:11:19.117Z",
  "delivery_health": {
    "traces": {
      "last_error": "last_error",
      "last_error_at": "2019-12-27T18:11:19.117Z",
      "last_success_at": "2019-12-27T18:11:19.117Z"
    }
  },
  "display_name": "display_name",
  "endpoint_url": "endpoint_url",
  "header_names": [
    "string"
  ],
  "state": {
    "type": "enabled"
  },
  "traces": {
    "content_mode": "metadata_only",
    "enabled": true,
    "endpoint_url": "endpoint_url",
    "max_content_bytes": 0
  },
  "type": "telemetry_destination",
  "updated_at": "2019-12-27T18:11:19.117Z",
  "workspaces": {
    "type": "all"
  }
}
```

## Example (Claude Platform on AWS)

```bash
curl https://aws-external-anthropic.$AWS_REGION.api.aws/v1/organizations/telemetry_destinations/$DESTINATION_ID \
    -H 'anthropic-version: 2026-10-21' \
    --aws-sigv4 "aws:amz:$AWS_REGION:aws-external-anthropic" \
    --user "$AWS_ACCESS_KEY_ID:$AWS_SECRET_ACCESS_KEY" \
    -H "x-amz-security-token: $AWS_SESSION_TOKEN" \
    -H "anthropic-workspace-id: $ANTHROPIC_AWS_WORKSPACE_ID"
```

## Example (Google Cloud, Anthropic managed)

```bash
curl https://claude.googleapis.com/v1/projects/$ANTHROPIC_GOOGLE_CLOUD_PROJECT/locations/global/claudeOrganization/invoke/v1/organizations/telemetry_destinations/$DESTINATION_ID \
    -H 'anthropic-version: 2026-10-21' \
    -H "Authorization: Bearer $(gcloud auth application-default print-access-token)"
```