---
title: Retrieve API Key (Admin API)
url: https://platform.claude.com/docs/en/api/organization/api_keys/retrieve
---

# Retrieve API Key (Admin API)

**GET** `/v1/organizations/api_keys/{api_key_id}`

Retrieve information about a single API key in your organization, looked up by its ID. This Admin API endpoint requires an Admin API key, is intended for programmatic key management, and never returns the key's secret value. To view or create your own API keys, go to [API keys](https://platform.claude.com/keys/api-keys) in the Claude Console.

## Path parameters

- `api_key_id: string`

  ID of the API key.

## Headers

- `"anthropic-version": optional string`

  The version of the Claude API you want to use.

  Read more about versioning and our version history [here](https://platform.claude.com/docs/en/api/versioning?sdk=http).

## Returns

- `APIKey object`

  - `type: "api_key"`

    Object type.

    For API Keys, this is always `"api_key"`.

    default: api_key

  - `id: string`

    ID of the API key.

  - `created_at: string`

    RFC 3339 datetime string indicating when the API Key was created.

    format: date-time

  - `created_by: APIKeyCreatedBy or null`

    The ID and type of the actor that created the API key, or `null` when the
    creator is not recorded (legacy, workload-identity-federated, or
    system-created keys).

    - `type: "service_account" or "user"`

      Type of the actor that created the object.

      - `"service_account"`

      - `"user"`

    - `id: string`

      ID of the actor that created the object.

  - `expires_at: string or null`

    RFC 3339 datetime string indicating when the API Key expires, or `null` if it never expires.

    format: date-time

  - `key_type: APIKeyType`

    Type of the API key.

    - `"user"` or `"service_account"`: acts as the user or service account in `principal`.
    - `"legacy_workspace"`: has a Workspace and no `principal`.
    - `"legacy_admin"`: an Admin API key, which has no Workspace and no `principal`.

    No type will ever need more data, because `principal` and `scope` hold it.

    - `"legacy_admin"`

    - `"legacy_workspace"`

    - `"service_account"`

    - `"user"`

  - `name: string`

    Name of the API key.

  - `partial_key_hint: string or null`

    Partially redacted hint for the API key.

  - `principal: APIKeyUserActor or APIKeyServiceAccountActor or null`

    The principal the API key acts as (a User or a Service Account), or `null` if the API key is not bound to a principal.

    - `APIKeyUserActor object`

      - `type: "user_actor"`

        Principal type. Always `"user_actor"` for a User.

        default: user_actor

      - `user_id: string`

        ID of the User the API key acts as.

    - `APIKeyServiceAccountActor object`

      - `type: "service_account_actor"`

        Principal type. Always `"service_account_actor"` for a Service Account.

        default: service_account_actor

      - `service_account_id: string`

        ID of the Service Account the API key acts as.

  - `scope: APIKeyOrganizationScope or APIKeyWorkspaceScope`

    Where the API key belongs: its Workspace (`{"type": "workspace", "workspace_id": "wrkspc_..."}`, with the Workspace's real ID even when it is the organization's default Workspace), or the organization (`{"type": "organization"}`) for an Admin API key or a principal-bound API key that has no Workspace.

    - `APIKeyOrganizationScope object`

      - `type: "organization"`

        Scope type. Always `"organization"`: the API key has no Workspace. Only a principal-bound API key or an Admin API key can have this scope.

        default: organization

    - `APIKeyWorkspaceScope object`

      - `type: "workspace"`

        Scope type. Always `"workspace"`: the API key belongs to one Workspace.

        default: workspace

      - `workspace_id: string`

        ID of the Workspace the API key belongs to, including when it is the organization's default Workspace.

  - `status: "active" or "archived" or "expired" or "inactive"`

    Status of the API key.

    - `"active"`

    - `"archived"`

    - `"expired"`

    - `"inactive"`

## Example

```bash
curl https://api.anthropic.com/v1/organizations/api_keys/$API_KEY_ID \
    -H 'anthropic-version: 2026-10-21' \
    -H "Authorization: Bearer $ANTHROPIC_API_KEY"
```

### Response (200)

```json
{
  "id": "apikey_01BcDeFgHjKmNpQrStUvWxYz",
  "created_at": "2024-10-30T23:58:27.427722Z",
  "created_by": {
    "id": "user_01WxYzAbCdEfGhJkMnPqRsTu",
    "type": "user"
  },
  "expires_at": "2024-10-30T23:58:27.427722Z",
  "key_type": "user",
  "name": "Developer Key",
  "partial_key_hint": "sk-ant-api03-R2D...igAA",
  "principal": {
    "type": "user_actor",
    "user_id": "user_01WxYzAbCdEfGhJkMnPqRsTu"
  },
  "scope": {
    "type": "workspace",
    "workspace_id": "wrkspc_01AbCdEfGhJkLmNpQrStUvWx"
  },
  "status": "active",
  "type": "api_key"
}
```