---
title: Revoke API Key
url: https://platform.claude.com/docs/en/api/organization/api_keys/revoke
---

# Revoke API Key

**POST** `/v1/organizations/api_keys/{api_key_id}/revoke`

Turn an API key off for good. This can't be undone.

Its `status` becomes `archived`, and requests that use it are refused. If this
returns a 5xx error, the API key might still work, so send the request again.

## Path parameters

- `api_key_id: string`

  ID of the API key.

## Headers

- `"anthropic-version": optional string`

  The version of the Claude API you want to use.

  Read more about versioning and our version history [here](https://platform.claude.com/docs/en/api/versioning?sdk=http).

## Returns

- `APIKey object`

  - `type: "api_key"`

    Object type.

    For API Keys, this is always `"api_key"`.

    default: api_key

  - `id: string`

    ID of the API key.

  - `created_at: string`

    RFC 3339 datetime string indicating when the API Key was created.

    format: date-time

  - `created_by: APIKeyCreatedBy or null`

    The ID and type of the actor that created the API key, or `null` when the
    creator is not recorded (legacy, workload-identity-federated, or
    system-created keys).

    - `type: "service_account" or "user"`

      Type of the actor that created the object.

      - `"service_account"`

      - `"user"`

    - `id: string`

      ID of the actor that created the object.

  - `expires_at: string or null`

    RFC 3339 datetime string indicating when the API Key expires, or `null` if it never expires.

    format: date-time

  - `key_type: APIKeyType`

    Type of the API key.

    - `"user"` or `"service_account"`: acts as the user or service account in `principal`.
    - `"legacy_workspace"`: has a Workspace and no `principal`.
    - `"legacy_admin"`: an Admin API key, which has no Workspace and no `principal`.

    No type will ever need more data, because `principal` and `scope` hold it.

    - `"legacy_admin"`

    - `"legacy_workspace"`

    - `"service_account"`

    - `"user"`

  - `name: string`

    Name of the API key.

  - `partial_key_hint: string or null`

    Partially redacted hint for the API key.

  - `principal: APIKeyUserActor or APIKeyServiceAccountActor or null`

    The principal the API key acts as (a User or a Service Account), or `null` if the API key is not bound to a principal.

    - `APIKeyUserActor object`

      - `type: "user_actor"`

        Principal type. Always `"user_actor"` for a User.

        default: user_actor

      - `user_id: string`

        ID of the User the API key acts as.

    - `APIKeyServiceAccountActor object`

      - `type: "service_account_actor"`

        Principal type. Always `"service_account_actor"` for a Service Account.

        default: service_account_actor

      - `service_account_id: string`

        ID of the Service Account the API key acts as.

  - `scope: APIKeyOrganizationScope or APIKeyWorkspaceScope`

    Where the API key belongs: its Workspace (`{"type": "workspace", "workspace_id": "wrkspc_..."}`, with the Workspace's real ID even when it is the organization's default Workspace), or the organization (`{"type": "organization"}`) for an Admin API key or a principal-bound API key that has no Workspace.

    - `APIKeyOrganizationScope object`

      - `type: "organization"`

        Scope type. Always `"organization"`: the API key has no Workspace. Only a principal-bound API key or an Admin API key can have this scope.

        default: organization

    - `APIKeyWorkspaceScope object`

      - `type: "workspace"`

        Scope type. Always `"workspace"`: the API key belongs to one Workspace.

        default: workspace

      - `workspace_id: string`

        ID of the Workspace the API key belongs to, including when it is the organization's default Workspace.

  - `status: "active" or "archived" or "expired" or "inactive"`

    Status of the API key.

    - `"active"`

    - `"archived"`

    - `"expired"`

    - `"inactive"`

## Errors

Any method can also return the general [HTTP errors](https://platform.claude.com/docs/en/api/errors?sdk=http).

Each code below is the value of `error.details.error_code` in the response body.

- `api_key_requester_unconfirmed` (HTTP status 403)

  The API could not confirm that this request came from your organization, so it refused a change to an API key. If you were updating an API key, the key did not change. If you were archiving a service account, it is archived, but some of its API keys are not. If you were removing a user, they are still a member, but they may be signed out and some of their API keys may be turned off. It is safe to send the same request again. If the error continues, contact Anthropic support and give them the `request_id` from this response.

- `sandbox_egress_restricted` (HTTP status 403)

  The request came from a Claude sandbox with restricted network access, which is not allowed to make this request. Send it from outside the sandbox, or from a sandbox with unrestricted network access.

## Example

```bash
curl https://api.anthropic.com/v1/organizations/api_keys/$API_KEY_ID/revoke \
    -X POST \
    -H 'Content-Length: 0' \
    -H 'anthropic-version: 2026-10-21' \
    -H "Authorization: Bearer $ANTHROPIC_API_KEY"
```

### Response (200)

```json
{
  "id": "apikey_01BcDeFgHjKmNpQrStUvWxYz",
  "created_at": "2024-10-30T23:58:27.427722Z",
  "created_by": {
    "id": "user_01WxYzAbCdEfGhJkMnPqRsTu",
    "type": "user"
  },
  "expires_at": "2024-10-30T23:58:27.427722Z",
  "key_type": "user",
  "name": "Developer Key",
  "partial_key_hint": "sk-ant-api03-R2D...igAA",
  "principal": {
    "type": "user_actor",
    "user_id": "user_01WxYzAbCdEfGhJkMnPqRsTu"
  },
  "scope": {
    "type": "workspace",
    "workspace_id": "wrkspc_01AbCdEfGhJkLmNpQrStUvWx"
  },
  "status": "active",
  "type": "api_key"
}
```