---
title: Rules
url: https://platform.claude.com/docs/en/api/organization/federation/rules
---

# Rules

## Create Federation Rule

**POST** `/v1/organizations/federation_rules`

**Requires an OAuth access token with the `org:admin` scope**, from `ant auth login --scope org:admin` or a workload identity federation rule; Admin API keys are not accepted. See [Manage WIF with the Admin API](https://platform.claude.com/docs/en/manage-claude/wif-admin-api?sdk=http).

Create a federation rule owned by your organization.

The referenced issuer and the target service account must already exist
in the same organization; invalid references are rejected with a 400
error. The workspace reference is validated. Membership is not checked
at rule creation: token exchange resolves a single enabled workspace per
call and is rejected unless the target service account is a member of
that workspace (it is implicitly a member of the default workspace).
Rules on well-known shared issuers (GitHub Actions, GitLab, Buildkite,
Terraform Cloud, Google) must constrain tenant identity via an
identity-bearing claim, a tenant-pinning subject prefix (such as
`repo:YOUR_ORG/...`), or a CEL condition referencing one of those
identity claims (e.g. `claims.repository_owner`). With an OAuth token, you can
manage rules whose `oauth_scope` is `workspace:developer` or
`workspace:inference`. For other scopes, you may need a Console session. See
[Permissions and
constraints](https://platform.claude.com/docs/en/manage-claude/wif-admin-api?sdk=http#permissions-and-constraints).

### Headers

- `"anthropic-version": optional string`

  The version of the Claude API you want to use.

  Read more about versioning and our version history [here](https://platform.claude.com/docs/en/api/versioning?sdk=http).

### Body parameters

- `issuer_id: string`

  Tagged ID of the federation issuer.

- `match: FederationRuleMatch`

  Conditions the verified JWT must satisfy for this rule to apply. At least one of `subject_prefix` (other than a wildcard-only value like `*`), `claims`, or `condition` is required; `audience` alone is not sufficient, and neither is an `iss` entry in `claims` that equals the issuer's own `issuer_url`.

  - `audience: optional string or null`

    Exact match against the `aud` claim (any element if array). When omitted, the JWT's `aud` must still equal Anthropic's expected audience for the issuer; setting this field overrides that default.

    maxLength: 1024

  - `claims: optional map[string] or null`

    Exact-match `{claim: value}` pairs against top-level claims. Only string-valued claims can be matched; use `condition` for non-string claims.

  - `condition: optional string or null`

    CEL expression over claims for logic the structural fields can't express. Must evaluate to a boolean and may reference only the `claims` variable; a constant-true expression (such as `true`) is rejected with 400.

    maxLength: 4096

  - `subject_prefix: optional string or null`

    Match the verified JWT `sub` claim. Exact match unless the value ends with `*`, in which case it is a prefix match. Example: `repo:my-org/my-repo:ref:refs/heads/main`.

    maxLength: 1024

- `name: string`

  Slug identifier (lowercase, digits, hyphens). Unique within the organization; a duplicate name returns 409.

  minLength: 1, maxLength: 255

- `oauth_scope: string`

  Space-separated OAuth scopes. With an OAuth token, you can set `workspace:developer` or `workspace:inference`. To set other scopes, such as `org:admin`, you may need a Console session. See [Permissions and constraints](https://platform.claude.com/docs/en/manage-claude/wif-admin-api?sdk=http#permissions-and-constraints).

  minLength: 1

- `target: ServiceAccountTarget`

  Identity that tokens minted via this rule act as. Currently always a `service_account` target.

  - `type: "service_account"`

  - `service_account_id: string`

    Tagged ID of the service account to mint tokens for.

  - `service_account_name: optional string or null`

    Service account's display name at read time. Ignored on writes.

- `applies_to_all_workspaces: optional boolean`

  When true, enable this rule for every workspace in the org (including workspaces created later).

- `attributes: optional map[string] or null`

  CEL expressions `{name: expr}` extracting named values from claims. Not yet supported; any non-empty value is rejected with 400.

- `description: optional string or null`

  Optional free-text description.

  maxLength: 2000

- `token_lifetime_seconds: optional number`

  Lifetime in seconds for access tokens minted via this rule (60-86400). Defaults to 3600 (1h). Minted tokens are capped at `max(60, min(this value, 2 × remaining assertion validity))` seconds.

  minimum: 60, maximum: 86400

- `workspace_id: optional string or null`

  Tagged ID of the workspace to enable this rule for. Required unless `applies_to_all_workspaces` is true. Additional workspaces can be added via the `/federation_rules/{federation_rule_id}/workspaces` sub-resource.

### Returns

- `FederationRule object`

  Authorization rule binding an external OIDC identity to Anthropic.

  Evaluates the match conditions and mints an OAuth access token for the
  resolved target, scoped to a single workspace where the rule is enabled
  (chosen by the caller at exchange time when the rule is enabled for more
  than one). For rules enabled via `workspace_ids` or
  `applies_to_all_workspaces`, the target service account must be a member
  of that workspace (it is implicitly a member of the default workspace);
  rules carrying only the legacy `workspace_id` binding do not enforce
  this.

  - `type: "federation_rule"`

    default: federation_rule

  - `id: string`

    Tagged ID of the federation rule.

  - `applies_to_all_workspaces: boolean`

    When true, this rule is enabled for every workspace in the org (including ones created after the rule). `workspace_ids` is ignored at exchange time.

  - `archived_at: string or null`

    If set, this rule is archived and rejects token exchange.

    format: date-time

  - `archived_by_actor_id: string or null`

    Tagged ID (`user_`/`svac_`) of the actor that archived this rule.

  - `attributes: map[string] or null`

    CEL expressions extracting named values from claims. Not yet supported; always null.

  - `created_at: string`

    When this rule was created.

    format: date-time

  - `created_by_actor_id: string or null`

    Tagged ID (`user_`/`svac_`) of the actor that created this rule.

  - `description: string or null`

    Optional free-text description.

  - `issuer_id: string`

    Tagged ID of the issuer whose tokens this rule accepts.

  - `issuer_name: string or null`

    Issuer's display name at read time.

  - `match: FederationRuleMatch`

    Conditions the verified JWT must satisfy for this rule to apply. All populated matcher fields must pass.

    - `audience: optional string or null`

      Exact match against the `aud` claim (any element if array). When omitted, the JWT's `aud` must still equal Anthropic's expected audience for the issuer; setting this field overrides that default.

      maxLength: 1024

    - `claims: optional map[string] or null`

      Exact-match `{claim: value}` pairs against top-level claims. Only string-valued claims can be matched; use `condition` for non-string claims.

    - `condition: optional string or null`

      CEL expression over claims for logic the structural fields can't express. Must evaluate to a boolean and may reference only the `claims` variable; a constant-true expression (such as `true`) is rejected with 400.

      maxLength: 4096

    - `subject_prefix: optional string or null`

      Match the verified JWT `sub` claim. Exact match unless the value ends with `*`, in which case it is a prefix match. Example: `repo:my-org/my-repo:ref:refs/heads/main`.

      maxLength: 1024

  - `name: string`

    Admin-chosen slug identifier.

  - `oauth_scope: string`

    Space-separated OAuth scopes granted on the minted token.

  - `target: ServiceAccountTarget`

    What this rule targets. Check `type` before reading the other fields. Tokens minted via a rule whose target `type` is `service_account` act as that service account.

    - `type: "service_account"`

    - `service_account_id: string`

      Tagged ID of the service account to mint tokens for.

    - `service_account_name: optional string or null`

      Service account's display name at read time. Ignored on writes.

  - `token_lifetime_seconds: number`

    Lifetime in seconds of access tokens minted via this rule. Minted tokens are capped at `max(60, min(this value, 2 × remaining assertion validity))` seconds.

  - `updated_at: string`

    When this rule was last updated.

    format: date-time

  - `updated_by_actor_id: string or null`

    Tagged ID (`user_`/`svac_`) of the actor that last updated this rule.

  - `workspace_id: string or null`

    Legacy single-workspace binding. Prefer `workspace_ids` and the `/federation_rules/{federation_rule_id}/workspaces` sub-resource for managing workspace enablement.

  - `workspace_ids: array of string`

    Tagged IDs of the workspaces this rule is enabled for. May be empty for older rules that only carry the legacy `workspace_id` binding. Ignored at exchange time when `applies_to_all_workspaces` is true (the list may still be non-empty).

### Errors

Any method can also return the general [HTTP errors](https://platform.claude.com/docs/en/api/errors?sdk=http).

Each code below is the value of `error.details.error_code` in the response body.

- `sandbox_egress_restricted` (HTTP status 403)

  The request came from a Claude sandbox with restricted network access, which is not allowed to make this request. Send it from outside the sandbox, or from a sandbox with unrestricted network access.

### Example

```bash
curl https://api.anthropic.com/v1/organizations/federation_rules \
    -H 'Content-Type: application/json' \
    -H 'anthropic-version: 2026-10-21' \
    -H "Authorization: Bearer $ANTHROPIC_API_KEY" \
    -d '{
          "issuer_id": "fdis_01SDCCSbTxrXDpWc1phhtcfK",
          "match": {
            "claims": {
              "event_name": "push",
              "ref": "refs/heads/main",
              "repository_id": "123456789",
              "repository_owner_id": "987654321"
            }
          },
          "name": "prod-deploy-pipeline",
          "oauth_scope": "workspace:developer",
          "target": {
            "service_account_id": "svac_01SDCCSbTxrXDpWc1phhtcfK",
            "type": "service_account"
          },
          "workspace_id": "wrkspc_01AbCdEfGhJkLmNpQrStUvWx"
        }'
```

#### Response (200)

```json
{
  "id": "fdrl_01SDCCSbTxrXDpWc1phhtcfK",
  "applies_to_all_workspaces": true,
  "archived_at": "2019-12-27T18:11:19.117Z",
  "archived_by_actor_id": "archived_by_actor_id",
  "attributes": {
    "foo": "string"
  },
  "created_at": "2024-10-30T23:58:27.427722Z",
  "created_by_actor_id": "created_by_actor_id",
  "description": "description",
  "issuer_id": "issuer_id",
  "issuer_name": "issuer_name",
  "match": {
    "audience": "audience",
    "claims": {
      "foo": "string"
    },
    "condition": "condition",
    "subject_prefix": "subject_prefix"
  },
  "name": "prod-deploy-pipeline",
  "oauth_scope": "oauth_scope",
  "target": {
    "service_account_id": "svac_01SDCCSbTxrXDpWc1phhtcfK",
    "type": "service_account",
    "service_account_name": "service_account_name"
  },
  "token_lifetime_seconds": 0,
  "type": "federation_rule",
  "updated_at": "2024-10-30T23:58:27.427722Z",
  "updated_by_actor_id": "updated_by_actor_id",
  "workspace_id": "workspace_id",
  "workspace_ids": [
    "string"
  ]
}
```

## List Federation Rules

**GET** `/v1/organizations/federation_rules`

**Requires an OAuth access token with the `org:admin` scope**, from `ant auth login --scope org:admin` or a workload identity federation rule; Admin API keys are not accepted. See [Manage WIF with the Admin API](https://platform.claude.com/docs/en/manage-claude/wif-admin-api?sdk=http).

List federation rules in your organization.

Optionally filter by issuer with `issuer_id`. Archived rules are excluded
unless `include_archived=true`.

### Query parameters

- `include_archived: optional boolean`

  Include archived resources. Defaults to false.

  default: false

- `issuer_id: optional string`

  Filter to rules referencing this federation issuer.

- `limit: optional number`

  Number of results per page.

  default: 20, minimum: 1, maximum: 100

- `page: optional string`

  Opaque cursor from a previous response's `next_page`.

### Headers

- `"anthropic-version": optional string`

  The version of the Claude API you want to use.

  Read more about versioning and our version history [here](https://platform.claude.com/docs/en/api/versioning?sdk=http).

### Returns

- `data: array of FederationRule`

  - `type: "federation_rule"`

    default: federation_rule

  - `id: string`

    Tagged ID of the federation rule.

  - `applies_to_all_workspaces: boolean`

    When true, this rule is enabled for every workspace in the org (including ones created after the rule). `workspace_ids` is ignored at exchange time.

  - `archived_at: string or null`

    If set, this rule is archived and rejects token exchange.

    format: date-time

  - `archived_by_actor_id: string or null`

    Tagged ID (`user_`/`svac_`) of the actor that archived this rule.

  - `attributes: map[string] or null`

    CEL expressions extracting named values from claims. Not yet supported; always null.

  - `created_at: string`

    When this rule was created.

    format: date-time

  - `created_by_actor_id: string or null`

    Tagged ID (`user_`/`svac_`) of the actor that created this rule.

  - `description: string or null`

    Optional free-text description.

  - `issuer_id: string`

    Tagged ID of the issuer whose tokens this rule accepts.

  - `issuer_name: string or null`

    Issuer's display name at read time.

  - `match: FederationRuleMatch`

    Conditions the verified JWT must satisfy for this rule to apply. All populated matcher fields must pass.

    - `audience: optional string or null`

      Exact match against the `aud` claim (any element if array). When omitted, the JWT's `aud` must still equal Anthropic's expected audience for the issuer; setting this field overrides that default.

      maxLength: 1024

    - `claims: optional map[string] or null`

      Exact-match `{claim: value}` pairs against top-level claims. Only string-valued claims can be matched; use `condition` for non-string claims.

    - `condition: optional string or null`

      CEL expression over claims for logic the structural fields can't express. Must evaluate to a boolean and may reference only the `claims` variable; a constant-true expression (such as `true`) is rejected with 400.

      maxLength: 4096

    - `subject_prefix: optional string or null`

      Match the verified JWT `sub` claim. Exact match unless the value ends with `*`, in which case it is a prefix match. Example: `repo:my-org/my-repo:ref:refs/heads/main`.

      maxLength: 1024

  - `name: string`

    Admin-chosen slug identifier.

  - `oauth_scope: string`

    Space-separated OAuth scopes granted on the minted token.

  - `target: ServiceAccountTarget`

    What this rule targets. Check `type` before reading the other fields. Tokens minted via a rule whose target `type` is `service_account` act as that service account.

    - `type: "service_account"`

    - `service_account_id: string`

      Tagged ID of the service account to mint tokens for.

    - `service_account_name: optional string or null`

      Service account's display name at read time. Ignored on writes.

  - `token_lifetime_seconds: number`

    Lifetime in seconds of access tokens minted via this rule. Minted tokens are capped at `max(60, min(this value, 2 × remaining assertion validity))` seconds.

  - `updated_at: string`

    When this rule was last updated.

    format: date-time

  - `updated_by_actor_id: string or null`

    Tagged ID (`user_`/`svac_`) of the actor that last updated this rule.

  - `workspace_id: string or null`

    Legacy single-workspace binding. Prefer `workspace_ids` and the `/federation_rules/{federation_rule_id}/workspaces` sub-resource for managing workspace enablement.

  - `workspace_ids: array of string`

    Tagged IDs of the workspaces this rule is enabled for. May be empty for older rules that only carry the legacy `workspace_id` binding. Ignored at exchange time when `applies_to_all_workspaces` is true (the list may still be non-empty).

- `next_page: string or null`

  Opaque cursor for the next page, or null if no more results.

### Example

```bash
curl https://api.anthropic.com/v1/organizations/federation_rules \
    -H 'anthropic-version: 2026-10-21' \
    -H "Authorization: Bearer $ANTHROPIC_API_KEY"
```

#### Response (200)

```json
{
  "data": [
    {
      "id": "fdrl_01SDCCSbTxrXDpWc1phhtcfK",
      "applies_to_all_workspaces": true,
      "archived_at": "2019-12-27T18:11:19.117Z",
      "archived_by_actor_id": "archived_by_actor_id",
      "attributes": {
        "foo": "string"
      },
      "created_at": "2024-10-30T23:58:27.427722Z",
      "created_by_actor_id": "created_by_actor_id",
      "description": "description",
      "issuer_id": "issuer_id",
      "issuer_name": "issuer_name",
      "match": {
        "audience": "audience",
        "claims": {
          "foo": "string"
        },
        "condition": "condition",
        "subject_prefix": "subject_prefix"
      },
      "name": "prod-deploy-pipeline",
      "oauth_scope": "oauth_scope",
      "target": {
        "service_account_id": "svac_01SDCCSbTxrXDpWc1phhtcfK",
        "type": "service_account",
        "service_account_name": "service_account_name"
      },
      "token_lifetime_seconds": 0,
      "type": "federation_rule",
      "updated_at": "2024-10-30T23:58:27.427722Z",
      "updated_by_actor_id": "updated_by_actor_id",
      "workspace_id": "workspace_id",
      "workspace_ids": [
        "string"
      ]
    }
  ],
  "next_page": "next_page"
}
```

## Get Federation Rule

**GET** `/v1/organizations/federation_rules/{federation_rule_id}`

**Requires an OAuth access token with the `org:admin` scope**, from `ant auth login --scope org:admin` or a workload identity federation rule; Admin API keys are not accepted. See [Manage WIF with the Admin API](https://platform.claude.com/docs/en/manage-claude/wif-admin-api?sdk=http).

Retrieve a federation rule by its ID (`fdrl_...`).

### Path parameters

- `federation_rule_id: string`

  ID of the federation rule.

### Headers

- `"anthropic-version": optional string`

  The version of the Claude API you want to use.

  Read more about versioning and our version history [here](https://platform.claude.com/docs/en/api/versioning?sdk=http).

### Returns

- `FederationRule object`

  Authorization rule binding an external OIDC identity to Anthropic.

  Evaluates the match conditions and mints an OAuth access token for the
  resolved target, scoped to a single workspace where the rule is enabled
  (chosen by the caller at exchange time when the rule is enabled for more
  than one). For rules enabled via `workspace_ids` or
  `applies_to_all_workspaces`, the target service account must be a member
  of that workspace (it is implicitly a member of the default workspace);
  rules carrying only the legacy `workspace_id` binding do not enforce
  this.

  - `type: "federation_rule"`

    default: federation_rule

  - `id: string`

    Tagged ID of the federation rule.

  - `applies_to_all_workspaces: boolean`

    When true, this rule is enabled for every workspace in the org (including ones created after the rule). `workspace_ids` is ignored at exchange time.

  - `archived_at: string or null`

    If set, this rule is archived and rejects token exchange.

    format: date-time

  - `archived_by_actor_id: string or null`

    Tagged ID (`user_`/`svac_`) of the actor that archived this rule.

  - `attributes: map[string] or null`

    CEL expressions extracting named values from claims. Not yet supported; always null.

  - `created_at: string`

    When this rule was created.

    format: date-time

  - `created_by_actor_id: string or null`

    Tagged ID (`user_`/`svac_`) of the actor that created this rule.

  - `description: string or null`

    Optional free-text description.

  - `issuer_id: string`

    Tagged ID of the issuer whose tokens this rule accepts.

  - `issuer_name: string or null`

    Issuer's display name at read time.

  - `match: FederationRuleMatch`

    Conditions the verified JWT must satisfy for this rule to apply. All populated matcher fields must pass.

    - `audience: optional string or null`

      Exact match against the `aud` claim (any element if array). When omitted, the JWT's `aud` must still equal Anthropic's expected audience for the issuer; setting this field overrides that default.

      maxLength: 1024

    - `claims: optional map[string] or null`

      Exact-match `{claim: value}` pairs against top-level claims. Only string-valued claims can be matched; use `condition` for non-string claims.

    - `condition: optional string or null`

      CEL expression over claims for logic the structural fields can't express. Must evaluate to a boolean and may reference only the `claims` variable; a constant-true expression (such as `true`) is rejected with 400.

      maxLength: 4096

    - `subject_prefix: optional string or null`

      Match the verified JWT `sub` claim. Exact match unless the value ends with `*`, in which case it is a prefix match. Example: `repo:my-org/my-repo:ref:refs/heads/main`.

      maxLength: 1024

  - `name: string`

    Admin-chosen slug identifier.

  - `oauth_scope: string`

    Space-separated OAuth scopes granted on the minted token.

  - `target: ServiceAccountTarget`

    What this rule targets. Check `type` before reading the other fields. Tokens minted via a rule whose target `type` is `service_account` act as that service account.

    - `type: "service_account"`

    - `service_account_id: string`

      Tagged ID of the service account to mint tokens for.

    - `service_account_name: optional string or null`

      Service account's display name at read time. Ignored on writes.

  - `token_lifetime_seconds: number`

    Lifetime in seconds of access tokens minted via this rule. Minted tokens are capped at `max(60, min(this value, 2 × remaining assertion validity))` seconds.

  - `updated_at: string`

    When this rule was last updated.

    format: date-time

  - `updated_by_actor_id: string or null`

    Tagged ID (`user_`/`svac_`) of the actor that last updated this rule.

  - `workspace_id: string or null`

    Legacy single-workspace binding. Prefer `workspace_ids` and the `/federation_rules/{federation_rule_id}/workspaces` sub-resource for managing workspace enablement.

  - `workspace_ids: array of string`

    Tagged IDs of the workspaces this rule is enabled for. May be empty for older rules that only carry the legacy `workspace_id` binding. Ignored at exchange time when `applies_to_all_workspaces` is true (the list may still be non-empty).

### Example

```bash
curl https://api.anthropic.com/v1/organizations/federation_rules/$FEDERATION_RULE_ID \
    -H 'anthropic-version: 2026-10-21' \
    -H "Authorization: Bearer $ANTHROPIC_API_KEY"
```

#### Response (200)

```json
{
  "id": "fdrl_01SDCCSbTxrXDpWc1phhtcfK",
  "applies_to_all_workspaces": true,
  "archived_at": "2019-12-27T18:11:19.117Z",
  "archived_by_actor_id": "archived_by_actor_id",
  "attributes": {
    "foo": "string"
  },
  "created_at": "2024-10-30T23:58:27.427722Z",
  "created_by_actor_id": "created_by_actor_id",
  "description": "description",
  "issuer_id": "issuer_id",
  "issuer_name": "issuer_name",
  "match": {
    "audience": "audience",
    "claims": {
      "foo": "string"
    },
    "condition": "condition",
    "subject_prefix": "subject_prefix"
  },
  "name": "prod-deploy-pipeline",
  "oauth_scope": "oauth_scope",
  "target": {
    "service_account_id": "svac_01SDCCSbTxrXDpWc1phhtcfK",
    "type": "service_account",
    "service_account_name": "service_account_name"
  },
  "token_lifetime_seconds": 0,
  "type": "federation_rule",
  "updated_at": "2024-10-30T23:58:27.427722Z",
  "updated_by_actor_id": "updated_by_actor_id",
  "workspace_id": "workspace_id",
  "workspace_ids": [
    "string"
  ]
}
```

## Update Federation Rule

**POST** `/v1/organizations/federation_rules/{federation_rule_id}`

**Requires an OAuth access token with the `org:admin` scope**, from `ant auth login --scope org:admin` or a workload identity federation rule; Admin API keys are not accepted. See [Manage WIF with the Admin API](https://platform.claude.com/docs/en/manage-claude/wif-admin-api?sdk=http).

Partially update a federation rule.

`issuer_id` is immutable. `match` and `target` are replaced as whole
objects when set. Referenced service accounts and workspaces must exist
in your organization; invalid references are rejected with a 400 error.
Archived rules cannot be updated; this returns 400. Create a new rule
instead. Rules on well-known shared issuers (GitHub Actions, GitLab,
Buildkite, Terraform Cloud, Google) must constrain tenant identity via
an identity-bearing claim, a tenant-pinning subject prefix (such as
`repo:YOUR_ORG/...`), or a CEL condition referencing one of those
identity claims (e.g. `claims.repository_owner`). On these issuers the
requirement is re-checked on every update; if an existing rule's stored
match does not yet constrain tenant identity, any update (even a rename
or description change) must also supply a conforming `match` in the same
request. With an OAuth token, you can
manage rules whose `oauth_scope` is `workspace:developer` or
`workspace:inference`. For other scopes, you may need a Console session. See
[Permissions and
constraints](https://platform.claude.com/docs/en/manage-claude/wif-admin-api?sdk=http#permissions-and-constraints).

### Path parameters

- `federation_rule_id: string`

  ID of the federation rule to update.

### Headers

- `"anthropic-version": optional string`

  The version of the Claude API you want to use.

  Read more about versioning and our version history [here](https://platform.claude.com/docs/en/api/versioning?sdk=http).

### Body parameters

- `applies_to_all_workspaces: optional boolean or null`

  When true, enables this rule for every workspace in the org (including workspaces created later). Setting `false` is rejected with 400 if no workspace would remain enabled; a rule with only a legacy `workspace_id` binding continues to mint.

- `attributes: optional map[string] or null`

  Replaces the CEL expressions `{name: expr}` extracting named values from claims. Send null to clear them. Not yet supported; any non-empty value is rejected with 400.

- `description: optional string or null`

  Replaces the description. Omit to leave unchanged; send `null` to clear (the field is stored as an empty string).

  maxLength: 2000

- `match: optional FederationRuleMatch or null`

  Replaces the entire match object. All populated matcher fields must pass.

  - `audience: optional string or null`

    Exact match against the `aud` claim (any element if array). When omitted, the JWT's `aud` must still equal Anthropic's expected audience for the issuer; setting this field overrides that default.

    maxLength: 1024

  - `claims: optional map[string] or null`

    Exact-match `{claim: value}` pairs against top-level claims. Only string-valued claims can be matched; use `condition` for non-string claims.

  - `condition: optional string or null`

    CEL expression over claims for logic the structural fields can't express. Must evaluate to a boolean and may reference only the `claims` variable; a constant-true expression (such as `true`) is rejected with 400.

    maxLength: 4096

  - `subject_prefix: optional string or null`

    Match the verified JWT `sub` claim. Exact match unless the value ends with `*`, in which case it is a prefix match. Example: `repo:my-org/my-repo:ref:refs/heads/main`.

    maxLength: 1024

- `name: optional string or null`

  Replaces the slug identifier (lowercase, digits, hyphens). Unique within the organization; a duplicate name returns 409.

  minLength: 1, maxLength: 255

- `oauth_scope: optional string or null`

  Replaces the space-separated OAuth scopes granted on minted tokens. With an OAuth token, you can set `workspace:developer` or `workspace:inference`. To set other scopes, such as `org:admin`, you may need a Console session. See [Permissions and constraints](https://platform.claude.com/docs/en/manage-claude/wif-admin-api?sdk=http#permissions-and-constraints).

  minLength: 1

- `target: optional ServiceAccountTarget or null`

  Replaces the entire target object. Currently always a `service_account` target.

  - `type: "service_account"`

  - `service_account_id: string`

    Tagged ID of the service account to mint tokens for.

  - `service_account_name: optional string or null`

    Service account's display name at read time. Ignored on writes.

- `token_lifetime_seconds: optional number or null`

  Replaces the lifetime in seconds for access tokens minted via this rule (60-86400). Minted tokens are capped at `max(60, min(this value, 2 × remaining assertion validity))` seconds.

  minimum: 60, maximum: 86400

- `workspace_id: optional string or null`

  Replaces the existing single workspace enablement (the previous one is removed). Rejected with 400 if the rule is enabled for more than one workspace; use the `/federation_rules/{federation_rule_id}/workspaces` sub-resource instead.

### Returns

- `FederationRule object`

  Authorization rule binding an external OIDC identity to Anthropic.

  Evaluates the match conditions and mints an OAuth access token for the
  resolved target, scoped to a single workspace where the rule is enabled
  (chosen by the caller at exchange time when the rule is enabled for more
  than one). For rules enabled via `workspace_ids` or
  `applies_to_all_workspaces`, the target service account must be a member
  of that workspace (it is implicitly a member of the default workspace);
  rules carrying only the legacy `workspace_id` binding do not enforce
  this.

  - `type: "federation_rule"`

    default: federation_rule

  - `id: string`

    Tagged ID of the federation rule.

  - `applies_to_all_workspaces: boolean`

    When true, this rule is enabled for every workspace in the org (including ones created after the rule). `workspace_ids` is ignored at exchange time.

  - `archived_at: string or null`

    If set, this rule is archived and rejects token exchange.

    format: date-time

  - `archived_by_actor_id: string or null`

    Tagged ID (`user_`/`svac_`) of the actor that archived this rule.

  - `attributes: map[string] or null`

    CEL expressions extracting named values from claims. Not yet supported; always null.

  - `created_at: string`

    When this rule was created.

    format: date-time

  - `created_by_actor_id: string or null`

    Tagged ID (`user_`/`svac_`) of the actor that created this rule.

  - `description: string or null`

    Optional free-text description.

  - `issuer_id: string`

    Tagged ID of the issuer whose tokens this rule accepts.

  - `issuer_name: string or null`

    Issuer's display name at read time.

  - `match: FederationRuleMatch`

    Conditions the verified JWT must satisfy for this rule to apply. All populated matcher fields must pass.

    - `audience: optional string or null`

      Exact match against the `aud` claim (any element if array). When omitted, the JWT's `aud` must still equal Anthropic's expected audience for the issuer; setting this field overrides that default.

      maxLength: 1024

    - `claims: optional map[string] or null`

      Exact-match `{claim: value}` pairs against top-level claims. Only string-valued claims can be matched; use `condition` for non-string claims.

    - `condition: optional string or null`

      CEL expression over claims for logic the structural fields can't express. Must evaluate to a boolean and may reference only the `claims` variable; a constant-true expression (such as `true`) is rejected with 400.

      maxLength: 4096

    - `subject_prefix: optional string or null`

      Match the verified JWT `sub` claim. Exact match unless the value ends with `*`, in which case it is a prefix match. Example: `repo:my-org/my-repo:ref:refs/heads/main`.

      maxLength: 1024

  - `name: string`

    Admin-chosen slug identifier.

  - `oauth_scope: string`

    Space-separated OAuth scopes granted on the minted token.

  - `target: ServiceAccountTarget`

    What this rule targets. Check `type` before reading the other fields. Tokens minted via a rule whose target `type` is `service_account` act as that service account.

    - `type: "service_account"`

    - `service_account_id: string`

      Tagged ID of the service account to mint tokens for.

    - `service_account_name: optional string or null`

      Service account's display name at read time. Ignored on writes.

  - `token_lifetime_seconds: number`

    Lifetime in seconds of access tokens minted via this rule. Minted tokens are capped at `max(60, min(this value, 2 × remaining assertion validity))` seconds.

  - `updated_at: string`

    When this rule was last updated.

    format: date-time

  - `updated_by_actor_id: string or null`

    Tagged ID (`user_`/`svac_`) of the actor that last updated this rule.

  - `workspace_id: string or null`

    Legacy single-workspace binding. Prefer `workspace_ids` and the `/federation_rules/{federation_rule_id}/workspaces` sub-resource for managing workspace enablement.

  - `workspace_ids: array of string`

    Tagged IDs of the workspaces this rule is enabled for. May be empty for older rules that only carry the legacy `workspace_id` binding. Ignored at exchange time when `applies_to_all_workspaces` is true (the list may still be non-empty).

### Errors

Any method can also return the general [HTTP errors](https://platform.claude.com/docs/en/api/errors?sdk=http).

Each code below is the value of `error.details.error_code` in the response body.

- `sandbox_egress_restricted` (HTTP status 403)

  The request came from a Claude sandbox with restricted network access, which is not allowed to make this request. Send it from outside the sandbox, or from a sandbox with unrestricted network access.

### Example

```bash
curl https://api.anthropic.com/v1/organizations/federation_rules/$FEDERATION_RULE_ID \
    -H 'Content-Type: application/json' \
    -H 'anthropic-version: 2026-10-21' \
    -H "Authorization: Bearer $ANTHROPIC_API_KEY" \
    -d '{}'
```

#### Response (200)

```json
{
  "id": "fdrl_01SDCCSbTxrXDpWc1phhtcfK",
  "applies_to_all_workspaces": true,
  "archived_at": "2019-12-27T18:11:19.117Z",
  "archived_by_actor_id": "archived_by_actor_id",
  "attributes": {
    "foo": "string"
  },
  "created_at": "2024-10-30T23:58:27.427722Z",
  "created_by_actor_id": "created_by_actor_id",
  "description": "description",
  "issuer_id": "issuer_id",
  "issuer_name": "issuer_name",
  "match": {
    "audience": "audience",
    "claims": {
      "foo": "string"
    },
    "condition": "condition",
    "subject_prefix": "subject_prefix"
  },
  "name": "prod-deploy-pipeline",
  "oauth_scope": "oauth_scope",
  "target": {
    "service_account_id": "svac_01SDCCSbTxrXDpWc1phhtcfK",
    "type": "service_account",
    "service_account_name": "service_account_name"
  },
  "token_lifetime_seconds": 0,
  "type": "federation_rule",
  "updated_at": "2024-10-30T23:58:27.427722Z",
  "updated_by_actor_id": "updated_by_actor_id",
  "workspace_id": "workspace_id",
  "workspace_ids": [
    "string"
  ]
}
```

## Archive Federation Rule

**POST** `/v1/organizations/federation_rules/{federation_rule_id}/archive`

**Requires an OAuth access token with the `org:admin` scope**, from `ant auth login --scope org:admin` or a workload identity federation rule; Admin API keys are not accepted. See [Manage WIF with the Admin API](https://platform.claude.com/docs/en/manage-claude/wif-admin-api?sdk=http).

Archive a federation rule.

Token exchange through this rule stops immediately. Idempotent;
re-archiving returns the rule with its original `archived_at`. Archiving
clears the rule's workspace targeting (`workspace_id` and
`workspace_ids` are emptied). Tokens already minted before archive
remain valid until they expire. With an OAuth token, you can
manage rules whose `oauth_scope` is `workspace:developer` or
`workspace:inference`. For other scopes, you may need a Console session. See
[Permissions and
constraints](https://platform.claude.com/docs/en/manage-claude/wif-admin-api?sdk=http#permissions-and-constraints).

### Path parameters

- `federation_rule_id: string`

  ID of the federation rule to archive.

### Headers

- `"anthropic-version": optional string`

  The version of the Claude API you want to use.

  Read more about versioning and our version history [here](https://platform.claude.com/docs/en/api/versioning?sdk=http).

### Returns

- `FederationRule object`

  Authorization rule binding an external OIDC identity to Anthropic.

  Evaluates the match conditions and mints an OAuth access token for the
  resolved target, scoped to a single workspace where the rule is enabled
  (chosen by the caller at exchange time when the rule is enabled for more
  than one). For rules enabled via `workspace_ids` or
  `applies_to_all_workspaces`, the target service account must be a member
  of that workspace (it is implicitly a member of the default workspace);
  rules carrying only the legacy `workspace_id` binding do not enforce
  this.

  - `type: "federation_rule"`

    default: federation_rule

  - `id: string`

    Tagged ID of the federation rule.

  - `applies_to_all_workspaces: boolean`

    When true, this rule is enabled for every workspace in the org (including ones created after the rule). `workspace_ids` is ignored at exchange time.

  - `archived_at: string or null`

    If set, this rule is archived and rejects token exchange.

    format: date-time

  - `archived_by_actor_id: string or null`

    Tagged ID (`user_`/`svac_`) of the actor that archived this rule.

  - `attributes: map[string] or null`

    CEL expressions extracting named values from claims. Not yet supported; always null.

  - `created_at: string`

    When this rule was created.

    format: date-time

  - `created_by_actor_id: string or null`

    Tagged ID (`user_`/`svac_`) of the actor that created this rule.

  - `description: string or null`

    Optional free-text description.

  - `issuer_id: string`

    Tagged ID of the issuer whose tokens this rule accepts.

  - `issuer_name: string or null`

    Issuer's display name at read time.

  - `match: FederationRuleMatch`

    Conditions the verified JWT must satisfy for this rule to apply. All populated matcher fields must pass.

    - `audience: optional string or null`

      Exact match against the `aud` claim (any element if array). When omitted, the JWT's `aud` must still equal Anthropic's expected audience for the issuer; setting this field overrides that default.

      maxLength: 1024

    - `claims: optional map[string] or null`

      Exact-match `{claim: value}` pairs against top-level claims. Only string-valued claims can be matched; use `condition` for non-string claims.

    - `condition: optional string or null`

      CEL expression over claims for logic the structural fields can't express. Must evaluate to a boolean and may reference only the `claims` variable; a constant-true expression (such as `true`) is rejected with 400.

      maxLength: 4096

    - `subject_prefix: optional string or null`

      Match the verified JWT `sub` claim. Exact match unless the value ends with `*`, in which case it is a prefix match. Example: `repo:my-org/my-repo:ref:refs/heads/main`.

      maxLength: 1024

  - `name: string`

    Admin-chosen slug identifier.

  - `oauth_scope: string`

    Space-separated OAuth scopes granted on the minted token.

  - `target: ServiceAccountTarget`

    What this rule targets. Check `type` before reading the other fields. Tokens minted via a rule whose target `type` is `service_account` act as that service account.

    - `type: "service_account"`

    - `service_account_id: string`

      Tagged ID of the service account to mint tokens for.

    - `service_account_name: optional string or null`

      Service account's display name at read time. Ignored on writes.

  - `token_lifetime_seconds: number`

    Lifetime in seconds of access tokens minted via this rule. Minted tokens are capped at `max(60, min(this value, 2 × remaining assertion validity))` seconds.

  - `updated_at: string`

    When this rule was last updated.

    format: date-time

  - `updated_by_actor_id: string or null`

    Tagged ID (`user_`/`svac_`) of the actor that last updated this rule.

  - `workspace_id: string or null`

    Legacy single-workspace binding. Prefer `workspace_ids` and the `/federation_rules/{federation_rule_id}/workspaces` sub-resource for managing workspace enablement.

  - `workspace_ids: array of string`

    Tagged IDs of the workspaces this rule is enabled for. May be empty for older rules that only carry the legacy `workspace_id` binding. Ignored at exchange time when `applies_to_all_workspaces` is true (the list may still be non-empty).

### Errors

Any method can also return the general [HTTP errors](https://platform.claude.com/docs/en/api/errors?sdk=http).

Each code below is the value of `error.details.error_code` in the response body.

- `sandbox_egress_restricted` (HTTP status 403)

  The request came from a Claude sandbox with restricted network access, which is not allowed to make this request. Send it from outside the sandbox, or from a sandbox with unrestricted network access.

### Example

```bash
curl https://api.anthropic.com/v1/organizations/federation_rules/$FEDERATION_RULE_ID/archive \
    -X POST \
    -H 'Content-Length: 0' \
    -H 'anthropic-version: 2026-10-21' \
    -H "Authorization: Bearer $ANTHROPIC_API_KEY"
```

#### Response (200)

```json
{
  "id": "fdrl_01SDCCSbTxrXDpWc1phhtcfK",
  "applies_to_all_workspaces": true,
  "archived_at": "2019-12-27T18:11:19.117Z",
  "archived_by_actor_id": "archived_by_actor_id",
  "attributes": {
    "foo": "string"
  },
  "created_at": "2024-10-30T23:58:27.427722Z",
  "created_by_actor_id": "created_by_actor_id",
  "description": "description",
  "issuer_id": "issuer_id",
  "issuer_name": "issuer_name",
  "match": {
    "audience": "audience",
    "claims": {
      "foo": "string"
    },
    "condition": "condition",
    "subject_prefix": "subject_prefix"
  },
  "name": "prod-deploy-pipeline",
  "oauth_scope": "oauth_scope",
  "target": {
    "service_account_id": "svac_01SDCCSbTxrXDpWc1phhtcfK",
    "type": "service_account",
    "service_account_name": "service_account_name"
  },
  "token_lifetime_seconds": 0,
  "type": "federation_rule",
  "updated_at": "2024-10-30T23:58:27.427722Z",
  "updated_by_actor_id": "updated_by_actor_id",
  "workspace_id": "workspace_id",
  "workspace_ids": [
    "string"
  ]
}
```

## Domain types

### Federation Rule

- `FederationRule object`

  Authorization rule binding an external OIDC identity to Anthropic.

  Evaluates the match conditions and mints an OAuth access token for the
  resolved target, scoped to a single workspace where the rule is enabled
  (chosen by the caller at exchange time when the rule is enabled for more
  than one). For rules enabled via `workspace_ids` or
  `applies_to_all_workspaces`, the target service account must be a member
  of that workspace (it is implicitly a member of the default workspace);
  rules carrying only the legacy `workspace_id` binding do not enforce
  this.

  - `type: "federation_rule"`

    default: federation_rule

  - `id: string`

    Tagged ID of the federation rule.

  - `applies_to_all_workspaces: boolean`

    When true, this rule is enabled for every workspace in the org (including ones created after the rule). `workspace_ids` is ignored at exchange time.

  - `archived_at: string or null`

    If set, this rule is archived and rejects token exchange.

    format: date-time

  - `archived_by_actor_id: string or null`

    Tagged ID (`user_`/`svac_`) of the actor that archived this rule.

  - `attributes: map[string] or null`

    CEL expressions extracting named values from claims. Not yet supported; always null.

  - `created_at: string`

    When this rule was created.

    format: date-time

  - `created_by_actor_id: string or null`

    Tagged ID (`user_`/`svac_`) of the actor that created this rule.

  - `description: string or null`

    Optional free-text description.

  - `issuer_id: string`

    Tagged ID of the issuer whose tokens this rule accepts.

  - `issuer_name: string or null`

    Issuer's display name at read time.

  - `match: FederationRuleMatch`

    Conditions the verified JWT must satisfy for this rule to apply. All populated matcher fields must pass.

    - `audience: optional string or null`

      Exact match against the `aud` claim (any element if array). When omitted, the JWT's `aud` must still equal Anthropic's expected audience for the issuer; setting this field overrides that default.

      maxLength: 1024

    - `claims: optional map[string] or null`

      Exact-match `{claim: value}` pairs against top-level claims. Only string-valued claims can be matched; use `condition` for non-string claims.

    - `condition: optional string or null`

      CEL expression over claims for logic the structural fields can't express. Must evaluate to a boolean and may reference only the `claims` variable; a constant-true expression (such as `true`) is rejected with 400.

      maxLength: 4096

    - `subject_prefix: optional string or null`

      Match the verified JWT `sub` claim. Exact match unless the value ends with `*`, in which case it is a prefix match. Example: `repo:my-org/my-repo:ref:refs/heads/main`.

      maxLength: 1024

  - `name: string`

    Admin-chosen slug identifier.

  - `oauth_scope: string`

    Space-separated OAuth scopes granted on the minted token.

  - `target: ServiceAccountTarget`

    What this rule targets. Check `type` before reading the other fields. Tokens minted via a rule whose target `type` is `service_account` act as that service account.

    - `type: "service_account"`

    - `service_account_id: string`

      Tagged ID of the service account to mint tokens for.

    - `service_account_name: optional string or null`

      Service account's display name at read time. Ignored on writes.

  - `token_lifetime_seconds: number`

    Lifetime in seconds of access tokens minted via this rule. Minted tokens are capped at `max(60, min(this value, 2 × remaining assertion validity))` seconds.

  - `updated_at: string`

    When this rule was last updated.

    format: date-time

  - `updated_by_actor_id: string or null`

    Tagged ID (`user_`/`svac_`) of the actor that last updated this rule.

  - `workspace_id: string or null`

    Legacy single-workspace binding. Prefer `workspace_ids` and the `/federation_rules/{federation_rule_id}/workspaces` sub-resource for managing workspace enablement.

  - `workspace_ids: array of string`

    Tagged IDs of the workspaces this rule is enabled for. May be empty for older rules that only carry the legacy `workspace_id` binding. Ignored at exchange time when `applies_to_all_workspaces` is true (the list may still be non-empty).

### Federation Rule Match

- `FederationRuleMatch object`

  Does the incoming JWT qualify?

  All populated fields must pass; omitted fields are skipped. At least one
  of `subject_prefix` (other than a wildcard-only value like `*`), `claims`,
  or `condition` is required; `audience` alone is not sufficient, and neither
  is an `iss` entry in `claims` that equals the issuer's own `issuer_url`,
  which narrows nothing.

  - `audience: optional string or null`

    Exact match against the `aud` claim (any element if array). When omitted, the JWT's `aud` must still equal Anthropic's expected audience for the issuer; setting this field overrides that default.

    maxLength: 1024

  - `claims: optional map[string] or null`

    Exact-match `{claim: value}` pairs against top-level claims. Only string-valued claims can be matched; use `condition` for non-string claims.

  - `condition: optional string or null`

    CEL expression over claims for logic the structural fields can't express. Must evaluate to a boolean and may reference only the `claims` variable; a constant-true expression (such as `true`) is rejected with 400.

    maxLength: 4096

  - `subject_prefix: optional string or null`

    Match the verified JWT `sub` claim. Exact match unless the value ends with `*`, in which case it is a prefix match. Example: `repo:my-org/my-repo:ref:refs/heads/main`.

    maxLength: 1024

### Federation Rule Workspace

- `FederationRuleWorkspace object`

  - `type: "federation_rule_workspace"`

    default: federation_rule_workspace

  - `created_at: string`

    When this workspace was enabled for the rule.

    format: date-time

  - `created_by_actor_id: string or null`

    Tagged ID (`user_...` or `svac_...`) of the actor that enabled this workspace for the rule, if known.

  - `federation_rule_id: string`

    Tagged ID of the federation rule.

  - `workspace_id: string`

    Tagged ID of the workspace this rule is enabled for.

  - `workspace_name: string or null`

    Workspace display name. Populated when listing; null in the enable response.

### Service Account Target

- `ServiceAccountTarget object`

  Bind to a fixed service account by ID.

  - `type: "service_account"`

  - `service_account_id: string`

    Tagged ID of the service account to mint tokens for.

  - `service_account_name: optional string or null`

    Service account's display name at read time. Ignored on writes.

## Rules › Workspaces

### Add Federation Rule Workspace

**POST** `/v1/organizations/federation_rules/{federation_rule_id}/workspaces`

**Requires an OAuth access token with the `org:admin` scope**, from `ant auth login --scope org:admin` or a workload identity federation rule; Admin API keys are not accepted. See [Manage WIF with the Admin API](https://platform.claude.com/docs/en/manage-claude/wif-admin-api?sdk=http).

Enable a federation rule for a workspace.

Idempotent; re-enabling returns the existing enablement. The rule and
workspace must both belong to your organization. Membership of the
rule's target service account in this workspace is not checked at
enablement: token exchange into this workspace is rejected unless the
target is a member (it is implicitly a member of the default workspace).
Archived rules are rejected with 400. With an OAuth token, you can
manage rules whose `oauth_scope` is `workspace:developer` or
`workspace:inference`. For other scopes, you may need a Console session. See
[Permissions and
constraints](https://platform.claude.com/docs/en/manage-claude/wif-admin-api?sdk=http#permissions-and-constraints).

#### Path parameters

- `federation_rule_id: string`

  ID of the federation rule.

#### Headers

- `"anthropic-version": optional string`

  The version of the Claude API you want to use.

  Read more about versioning and our version history [here](https://platform.claude.com/docs/en/api/versioning?sdk=http).

#### Body parameters

- `workspace_id: string`

  Tagged ID of the workspace to enable this rule for.

#### Returns

- `FederationRuleWorkspace object`

  - `type: "federation_rule_workspace"`

    default: federation_rule_workspace

  - `created_at: string`

    When this workspace was enabled for the rule.

    format: date-time

  - `created_by_actor_id: string or null`

    Tagged ID (`user_...` or `svac_...`) of the actor that enabled this workspace for the rule, if known.

  - `federation_rule_id: string`

    Tagged ID of the federation rule.

  - `workspace_id: string`

    Tagged ID of the workspace this rule is enabled for.

  - `workspace_name: string or null`

    Workspace display name. Populated when listing; null in the enable response.

#### Errors

Any method can also return the general [HTTP errors](https://platform.claude.com/docs/en/api/errors?sdk=http).

Each code below is the value of `error.details.error_code` in the response body.

- `sandbox_egress_restricted` (HTTP status 403)

  The request came from a Claude sandbox with restricted network access, which is not allowed to make this request. Send it from outside the sandbox, or from a sandbox with unrestricted network access.

#### Example

```bash
curl https://api.anthropic.com/v1/organizations/federation_rules/$FEDERATION_RULE_ID/workspaces \
    -H 'Content-Type: application/json' \
    -H 'anthropic-version: 2026-10-21' \
    -H "Authorization: Bearer $ANTHROPIC_API_KEY" \
    -d '{
          "workspace_id": "wrkspc_01AbCdEfGhJkLmNpQrStUvWx"
        }'
```

##### Response (200)

```json
{
  "created_at": "2024-10-30T23:58:27.427722Z",
  "created_by_actor_id": "created_by_actor_id",
  "federation_rule_id": "federation_rule_id",
  "type": "federation_rule_workspace",
  "workspace_id": "workspace_id",
  "workspace_name": "workspace_name"
}
```

### List Federation Rule Workspaces

**GET** `/v1/organizations/federation_rules/{federation_rule_id}/workspaces`

**Requires an OAuth access token with the `org:admin` scope**, from `ant auth login --scope org:admin` or a workload identity federation rule; Admin API keys are not accepted. See [Manage WIF with the Admin API](https://platform.claude.com/docs/en/manage-claude/wif-admin-api?sdk=http).

List workspaces where this federation rule is enabled.

Returns all workspace enablements in a single response; the `limit` and
`page` parameters are accepted but have no effect, and `next_page` is
always `null`. Returns explicit per-workspace enablements only; for
rules with `applies_to_all_workspaces` or a legacy single
`workspace_id`, check those fields on the rule itself.

#### Path parameters

- `federation_rule_id: string`

  ID of the federation rule.

#### Query parameters

- `limit: optional number`

  Number of results per page.

  default: 20, minimum: 1, maximum: 100

- `page: optional string`

  Opaque cursor from a previous response's `next_page`.

#### Headers

- `"anthropic-version": optional string`

  The version of the Claude API you want to use.

  Read more about versioning and our version history [here](https://platform.claude.com/docs/en/api/versioning?sdk=http).

#### Returns

- `data: array of FederationRuleWorkspace`

  - `type: "federation_rule_workspace"`

    default: federation_rule_workspace

  - `created_at: string`

    When this workspace was enabled for the rule.

    format: date-time

  - `created_by_actor_id: string or null`

    Tagged ID (`user_...` or `svac_...`) of the actor that enabled this workspace for the rule, if known.

  - `federation_rule_id: string`

    Tagged ID of the federation rule.

  - `workspace_id: string`

    Tagged ID of the workspace this rule is enabled for.

  - `workspace_name: string or null`

    Workspace display name. Populated when listing; null in the enable response.

- `next_page: string or null`

  Opaque cursor for the next page; null when there are no more results.

#### Example

```bash
curl https://api.anthropic.com/v1/organizations/federation_rules/$FEDERATION_RULE_ID/workspaces \
    -H 'anthropic-version: 2026-10-21' \
    -H "Authorization: Bearer $ANTHROPIC_API_KEY"
```

##### Response (200)

```json
{
  "data": [
    {
      "created_at": "2024-10-30T23:58:27.427722Z",
      "created_by_actor_id": "created_by_actor_id",
      "federation_rule_id": "federation_rule_id",
      "type": "federation_rule_workspace",
      "workspace_id": "workspace_id",
      "workspace_name": "workspace_name"
    }
  ],
  "next_page": "next_page"
}
```

### Remove Federation Rule Workspace

**DELETE** `/v1/organizations/federation_rules/{federation_rule_id}/workspaces/{workspace_id}`

**Requires an OAuth access token with the `org:admin` scope**, from `ant auth login --scope org:admin` or a workload identity federation rule; Admin API keys are not accepted. See [Manage WIF with the Admin API](https://platform.claude.com/docs/en/manage-claude/wif-admin-api?sdk=http).

Disable a federation rule for a workspace.

Idempotent; succeeds even if the enablement was already removed. With an
OAuth token, you can manage rules whose `oauth_scope` is
`workspace:developer` or `workspace:inference`. For other scopes, you may
need a Console session. See [Permissions and
constraints](https://platform.claude.com/docs/en/manage-claude/wif-admin-api?sdk=http#permissions-and-constraints).

#### Path parameters

- `federation_rule_id: string`

  ID of the federation rule.

- `workspace_id: string`

  ID of the workspace to disable for.

#### Headers

- `"anthropic-version": optional string`

  The version of the Claude API you want to use.

  Read more about versioning and our version history [here](https://platform.claude.com/docs/en/api/versioning?sdk=http).

#### Returns

- `type: "federation_rule_workspace_deleted"`

  default: federation_rule_workspace_deleted

- `federation_rule_id: string`

  Tagged ID of the federation rule.

- `workspace_id: string`

  Tagged ID of the workspace named in the delete request. Removal is idempotent.

#### Errors

Any method can also return the general [HTTP errors](https://platform.claude.com/docs/en/api/errors?sdk=http).

Each code below is the value of `error.details.error_code` in the response body.

- `sandbox_egress_restricted` (HTTP status 403)

  The request came from a Claude sandbox with restricted network access, which is not allowed to make this request. Send it from outside the sandbox, or from a sandbox with unrestricted network access.

#### Example

```bash
curl https://api.anthropic.com/v1/organizations/federation_rules/$FEDERATION_RULE_ID/workspaces/$WORKSPACE_ID \
    -X DELETE \
    -H 'anthropic-version: 2026-10-21' \
    -H "Authorization: Bearer $ANTHROPIC_API_KEY"
```

##### Response (200)

```json
{
  "federation_rule_id": "federation_rule_id",
  "type": "federation_rule_workspace_deleted",
  "workspace_id": "workspace_id"
}
```