---
title: Service Accounts
url: https://platform.claude.com/docs/en/api/organization/service_accounts
---

# Service Accounts

## Create Service Account

**POST** `/v1/organizations/service_accounts`

**Requires an OAuth access token with the `org:admin` scope**, from `ant auth login --scope org:admin` or a workload identity federation rule; Admin API keys are not accepted. See [Manage WIF with the Admin API](https://platform.claude.com/docs/en/manage-claude/wif-admin-api?sdk=http).

Create a service account.

A service account is a named workload identity that federation rules
target. `organization_role` is `developer` (default) or `admin`. A token
with `org:admin` scope can do only what the service account's roles allow.
To create an `admin`-role service account, you may need an interactive
credential (a user OAuth token or a Console session). See [Permissions and
constraints](https://platform.claude.com/docs/en/manage-claude/wif-admin-api?sdk=http#permissions-and-constraints).

### Headers

- `"anthropic-version": optional string`

  The version of the Claude API you want to use.

  Read more about versioning and our version history [here](https://platform.claude.com/docs/en/api/versioning?sdk=http).

### Body parameters

- `name: string`

  Slug identifier (lowercase, digits, hyphens). Unique within the organization; a duplicate name returns 409.

  minLength: 1, maxLength: 255

- `description: optional string or null`

  Optional free-text description.

  maxLength: 2000

- `organization_role: optional "admin" or "developer"`

  Org-level role. Defaults to `developer`.

  - `"admin"`

  - `"developer"`

### Returns

- `ServiceAccount object`

  Named non-human identity within the caller's organization.

  A service account is a pure identity: name + org. Authorization lives on
  whatever references it (federation rules).

  - `type: "service_account"`

    default: service_account

  - `id: string`

    Tagged ID of the service account.

  - `archived_at: string or null`

    If set, this service account is archived.

    format: date-time

  - `archived_by_actor_id: string or null`

    Tagged ID (`user_`/`svac_`) of the actor that archived this service account.

  - `created_at: string`

    When this service account was created.

    format: date-time

  - `created_by_actor_id: string or null`

    Tagged ID (`user_`/`svac_`) of the actor that created this service account.

  - `description: string or null`

    Optional free-text description.

  - `name: string`

    Admin-chosen slug identifier.

  - `organization_role: "admin" or "developer"`

    Org-level role. A token with `org:admin` scope can do only what the service account's roles allow. Rules granting `org:admin` are managed in the Console.

    - `"admin"`

    - `"developer"`

  - `updated_at: string`

    When this service account was last updated.

    format: date-time

  - `updated_by_actor_id: string or null`

    Tagged ID (`user_`/`svac_`) of the actor that last updated this service account.

### Errors

Any method can also return the general [HTTP errors](https://platform.claude.com/docs/en/api/errors?sdk=http).

Each code below is the value of `error.details.error_code` in the response body.

- `sandbox_egress_restricted` (HTTP status 403)

  The request came from a Claude sandbox with restricted network access, which is not allowed to make this request. Send it from outside the sandbox, or from a sandbox with unrestricted network access.

### Example

```bash
curl https://api.anthropic.com/v1/organizations/service_accounts \
    -H 'Content-Type: application/json' \
    -H 'anthropic-version: 2026-10-21' \
    -H "Authorization: Bearer $ANTHROPIC_API_KEY" \
    -d '{
          "name": "ci-deploy-bot"
        }'
```

#### Response (200)

```json
{
  "id": "svac_01SDCCSbTxrXDpWc1phhtcfK",
  "archived_at": "2019-12-27T18:11:19.117Z",
  "archived_by_actor_id": "archived_by_actor_id",
  "created_at": "2024-10-30T23:58:27.427722Z",
  "created_by_actor_id": "created_by_actor_id",
  "description": "description",
  "name": "ci-deploy-bot",
  "organization_role": "admin",
  "type": "service_account",
  "updated_at": "2024-10-30T23:58:27.427722Z",
  "updated_by_actor_id": "updated_by_actor_id"
}
```

## List Service Accounts

**GET** `/v1/organizations/service_accounts`

**Requires an OAuth access token with the `org:admin` scope**, from `ant auth login --scope org:admin` or a workload identity federation rule; Admin API keys are not accepted. See [Manage WIF with the Admin API](https://platform.claude.com/docs/en/manage-claude/wif-admin-api?sdk=http).

List service accounts in the caller's organization.

Results are ordered by creation time, newest first. Use `limit` and the
`next_page` cursor to paginate; set `include_archived=true` to include
archived service accounts.

### Query parameters

- `include_archived: optional boolean`

  Include archived resources. Defaults to false.

  default: false

- `limit: optional number`

  Number of results per page.

  default: 20, minimum: 1, maximum: 100

- `page: optional string`

  Opaque cursor from a previous response's `next_page`.

### Headers

- `"anthropic-version": optional string`

  The version of the Claude API you want to use.

  Read more about versioning and our version history [here](https://platform.claude.com/docs/en/api/versioning?sdk=http).

### Returns

- `data: array of ServiceAccount`

  - `type: "service_account"`

    default: service_account

  - `id: string`

    Tagged ID of the service account.

  - `archived_at: string or null`

    If set, this service account is archived.

    format: date-time

  - `archived_by_actor_id: string or null`

    Tagged ID (`user_`/`svac_`) of the actor that archived this service account.

  - `created_at: string`

    When this service account was created.

    format: date-time

  - `created_by_actor_id: string or null`

    Tagged ID (`user_`/`svac_`) of the actor that created this service account.

  - `description: string or null`

    Optional free-text description.

  - `name: string`

    Admin-chosen slug identifier.

  - `organization_role: "admin" or "developer"`

    Org-level role. A token with `org:admin` scope can do only what the service account's roles allow. Rules granting `org:admin` are managed in the Console.

    - `"admin"`

    - `"developer"`

  - `updated_at: string`

    When this service account was last updated.

    format: date-time

  - `updated_by_actor_id: string or null`

    Tagged ID (`user_`/`svac_`) of the actor that last updated this service account.

- `next_page: string or null`

  Opaque cursor for the next page, or null if no more results.

### Example

```bash
curl https://api.anthropic.com/v1/organizations/service_accounts \
    -H 'anthropic-version: 2026-10-21' \
    -H "Authorization: Bearer $ANTHROPIC_API_KEY"
```

#### Response (200)

```json
{
  "data": [
    {
      "id": "svac_01SDCCSbTxrXDpWc1phhtcfK",
      "archived_at": "2019-12-27T18:11:19.117Z",
      "archived_by_actor_id": "archived_by_actor_id",
      "created_at": "2024-10-30T23:58:27.427722Z",
      "created_by_actor_id": "created_by_actor_id",
      "description": "description",
      "name": "ci-deploy-bot",
      "organization_role": "admin",
      "type": "service_account",
      "updated_at": "2024-10-30T23:58:27.427722Z",
      "updated_by_actor_id": "updated_by_actor_id"
    }
  ],
  "next_page": "next_page"
}
```

## Get Service Account

**GET** `/v1/organizations/service_accounts/{service_account_id}`

**Requires an OAuth access token with the `org:admin` scope**, from `ant auth login --scope org:admin` or a workload identity federation rule; Admin API keys are not accepted. See [Manage WIF with the Admin API](https://platform.claude.com/docs/en/manage-claude/wif-admin-api?sdk=http).

Retrieve a service account by its ID (`svac_...`).

### Path parameters

- `service_account_id: string`

  ID of the service account.

### Headers

- `"anthropic-version": optional string`

  The version of the Claude API you want to use.

  Read more about versioning and our version history [here](https://platform.claude.com/docs/en/api/versioning?sdk=http).

### Returns

- `ServiceAccount object`

  Named non-human identity within the caller's organization.

  A service account is a pure identity: name + org. Authorization lives on
  whatever references it (federation rules).

  - `type: "service_account"`

    default: service_account

  - `id: string`

    Tagged ID of the service account.

  - `archived_at: string or null`

    If set, this service account is archived.

    format: date-time

  - `archived_by_actor_id: string or null`

    Tagged ID (`user_`/`svac_`) of the actor that archived this service account.

  - `created_at: string`

    When this service account was created.

    format: date-time

  - `created_by_actor_id: string or null`

    Tagged ID (`user_`/`svac_`) of the actor that created this service account.

  - `description: string or null`

    Optional free-text description.

  - `name: string`

    Admin-chosen slug identifier.

  - `organization_role: "admin" or "developer"`

    Org-level role. A token with `org:admin` scope can do only what the service account's roles allow. Rules granting `org:admin` are managed in the Console.

    - `"admin"`

    - `"developer"`

  - `updated_at: string`

    When this service account was last updated.

    format: date-time

  - `updated_by_actor_id: string or null`

    Tagged ID (`user_`/`svac_`) of the actor that last updated this service account.

### Example

```bash
curl https://api.anthropic.com/v1/organizations/service_accounts/$SERVICE_ACCOUNT_ID \
    -H 'anthropic-version: 2026-10-21' \
    -H "Authorization: Bearer $ANTHROPIC_API_KEY"
```

#### Response (200)

```json
{
  "id": "svac_01SDCCSbTxrXDpWc1phhtcfK",
  "archived_at": "2019-12-27T18:11:19.117Z",
  "archived_by_actor_id": "archived_by_actor_id",
  "created_at": "2024-10-30T23:58:27.427722Z",
  "created_by_actor_id": "created_by_actor_id",
  "description": "description",
  "name": "ci-deploy-bot",
  "organization_role": "admin",
  "type": "service_account",
  "updated_at": "2024-10-30T23:58:27.427722Z",
  "updated_by_actor_id": "updated_by_actor_id"
}
```

## Update Service Account

**POST** `/v1/organizations/service_accounts/{service_account_id}`

**Requires an OAuth access token with the `org:admin` scope**, from `ant auth login --scope org:admin` or a workload identity federation rule; Admin API keys are not accepted. See [Manage WIF with the Admin API](https://platform.claude.com/docs/en/manage-claude/wif-admin-api?sdk=http).

Update a service account.

Only `description` and `organization_role` are mutable; `name` cannot be
changed. Archived service accounts cannot be updated; this returns 400.
To set `organization_role` to `admin` (even when unchanged), you may need an
interactive credential (a user OAuth token or a Console session). See
[Permissions and
constraints](https://platform.claude.com/docs/en/manage-claude/wif-admin-api?sdk=http#permissions-and-constraints).

### Path parameters

- `service_account_id: string`

  ID of the service account to update.

### Headers

- `"anthropic-version": optional string`

  The version of the Claude API you want to use.

  Read more about versioning and our version history [here](https://platform.claude.com/docs/en/api/versioning?sdk=http).

### Body parameters

- `description: optional string or null`

  Replaces the description. Omit to leave unchanged; send `null` to clear (the field is stored as an empty string).

  maxLength: 2000

- `organization_role: optional "admin" or "developer" or null`

  Replaces the org-level role. Omit or send `null` to leave unchanged.

  - `"admin"`

  - `"developer"`

### Returns

- `ServiceAccount object`

  Named non-human identity within the caller's organization.

  A service account is a pure identity: name + org. Authorization lives on
  whatever references it (federation rules).

  - `type: "service_account"`

    default: service_account

  - `id: string`

    Tagged ID of the service account.

  - `archived_at: string or null`

    If set, this service account is archived.

    format: date-time

  - `archived_by_actor_id: string or null`

    Tagged ID (`user_`/`svac_`) of the actor that archived this service account.

  - `created_at: string`

    When this service account was created.

    format: date-time

  - `created_by_actor_id: string or null`

    Tagged ID (`user_`/`svac_`) of the actor that created this service account.

  - `description: string or null`

    Optional free-text description.

  - `name: string`

    Admin-chosen slug identifier.

  - `organization_role: "admin" or "developer"`

    Org-level role. A token with `org:admin` scope can do only what the service account's roles allow. Rules granting `org:admin` are managed in the Console.

    - `"admin"`

    - `"developer"`

  - `updated_at: string`

    When this service account was last updated.

    format: date-time

  - `updated_by_actor_id: string or null`

    Tagged ID (`user_`/`svac_`) of the actor that last updated this service account.

### Errors

Any method can also return the general [HTTP errors](https://platform.claude.com/docs/en/api/errors?sdk=http).

Each code below is the value of `error.details.error_code` in the response body.

- `sandbox_egress_restricted` (HTTP status 403)

  The request came from a Claude sandbox with restricted network access, which is not allowed to make this request. Send it from outside the sandbox, or from a sandbox with unrestricted network access.

### Example

```bash
curl https://api.anthropic.com/v1/organizations/service_accounts/$SERVICE_ACCOUNT_ID \
    -H 'Content-Type: application/json' \
    -H 'anthropic-version: 2026-10-21' \
    -H "Authorization: Bearer $ANTHROPIC_API_KEY" \
    -d '{}'
```

#### Response (200)

```json
{
  "id": "svac_01SDCCSbTxrXDpWc1phhtcfK",
  "archived_at": "2019-12-27T18:11:19.117Z",
  "archived_by_actor_id": "archived_by_actor_id",
  "created_at": "2024-10-30T23:58:27.427722Z",
  "created_by_actor_id": "created_by_actor_id",
  "description": "description",
  "name": "ci-deploy-bot",
  "organization_role": "admin",
  "type": "service_account",
  "updated_at": "2024-10-30T23:58:27.427722Z",
  "updated_by_actor_id": "updated_by_actor_id"
}
```

## Archive Service Account

**POST** `/v1/organizations/service_accounts/{service_account_id}/archive`

**Requires an OAuth access token with the `org:admin` scope**, from `ant auth login --scope org:admin` or a workload identity federation rule; Admin API keys are not accepted. See [Manage WIF with the Admin API](https://platform.claude.com/docs/en/manage-claude/wif-admin-api?sdk=http).

Archive a service account.

Idempotent; re-archiving returns the service account with its original
`archived_at`. Rejected with 400 if any live (non-archived) federation
rule still targets this service account, same as issuer archival; archive
those rules first or change their target to another service account.

### Path parameters

- `service_account_id: string`

  ID of the service account to archive.

### Headers

- `"anthropic-version": optional string`

  The version of the Claude API you want to use.

  Read more about versioning and our version history [here](https://platform.claude.com/docs/en/api/versioning?sdk=http).

### Returns

- `ServiceAccount object`

  Named non-human identity within the caller's organization.

  A service account is a pure identity: name + org. Authorization lives on
  whatever references it (federation rules).

  - `type: "service_account"`

    default: service_account

  - `id: string`

    Tagged ID of the service account.

  - `archived_at: string or null`

    If set, this service account is archived.

    format: date-time

  - `archived_by_actor_id: string or null`

    Tagged ID (`user_`/`svac_`) of the actor that archived this service account.

  - `created_at: string`

    When this service account was created.

    format: date-time

  - `created_by_actor_id: string or null`

    Tagged ID (`user_`/`svac_`) of the actor that created this service account.

  - `description: string or null`

    Optional free-text description.

  - `name: string`

    Admin-chosen slug identifier.

  - `organization_role: "admin" or "developer"`

    Org-level role. A token with `org:admin` scope can do only what the service account's roles allow. Rules granting `org:admin` are managed in the Console.

    - `"admin"`

    - `"developer"`

  - `updated_at: string`

    When this service account was last updated.

    format: date-time

  - `updated_by_actor_id: string or null`

    Tagged ID (`user_`/`svac_`) of the actor that last updated this service account.

### Errors

Any method can also return the general [HTTP errors](https://platform.claude.com/docs/en/api/errors?sdk=http).

Each code below is the value of `error.details.error_code` in the response body.

- `api_key_requester_unconfirmed` (HTTP status 403)

  The API could not confirm that this request came from your organization, so it refused a change to an API key. If you were updating an API key, the key did not change. If you were archiving a service account, it is archived, but some of its API keys are not. If you were removing a user, they are still a member, but they may be signed out and some of their API keys may be turned off. It is safe to send the same request again. If the error continues, contact Anthropic support and give them the `request_id` from this response.

- `sandbox_egress_restricted` (HTTP status 403)

  The request came from a Claude sandbox with restricted network access, which is not allowed to make this request. Send it from outside the sandbox, or from a sandbox with unrestricted network access.

### Example

```bash
curl https://api.anthropic.com/v1/organizations/service_accounts/$SERVICE_ACCOUNT_ID/archive \
    -X POST \
    -H 'Content-Length: 0' \
    -H 'anthropic-version: 2026-10-21' \
    -H "Authorization: Bearer $ANTHROPIC_API_KEY"
```

#### Response (200)

```json
{
  "id": "svac_01SDCCSbTxrXDpWc1phhtcfK",
  "archived_at": "2019-12-27T18:11:19.117Z",
  "archived_by_actor_id": "archived_by_actor_id",
  "created_at": "2024-10-30T23:58:27.427722Z",
  "created_by_actor_id": "created_by_actor_id",
  "description": "description",
  "name": "ci-deploy-bot",
  "organization_role": "admin",
  "type": "service_account",
  "updated_at": "2024-10-30T23:58:27.427722Z",
  "updated_by_actor_id": "updated_by_actor_id"
}
```

## Domain types

### Service Account

- `ServiceAccount object`

  Named non-human identity within the caller's organization.

  A service account is a pure identity: name + org. Authorization lives on
  whatever references it (federation rules).

  - `type: "service_account"`

    default: service_account

  - `id: string`

    Tagged ID of the service account.

  - `archived_at: string or null`

    If set, this service account is archived.

    format: date-time

  - `archived_by_actor_id: string or null`

    Tagged ID (`user_`/`svac_`) of the actor that archived this service account.

  - `created_at: string`

    When this service account was created.

    format: date-time

  - `created_by_actor_id: string or null`

    Tagged ID (`user_`/`svac_`) of the actor that created this service account.

  - `description: string or null`

    Optional free-text description.

  - `name: string`

    Admin-chosen slug identifier.

  - `organization_role: "admin" or "developer"`

    Org-level role. A token with `org:admin` scope can do only what the service account's roles allow. Rules granting `org:admin` are managed in the Console.

    - `"admin"`

    - `"developer"`

  - `updated_at: string`

    When this service account was last updated.

    format: date-time

  - `updated_by_actor_id: string or null`

    Tagged ID (`user_`/`svac_`) of the actor that last updated this service account.

### Service Account Workspace Member

- `ServiceAccountWorkspaceMember object`

  - `type: "service_account_workspace_member"`

    default: service_account_workspace_member

  - `created_by_actor_id: string or null`

    Tagged ID (`user_...`/`svac_...`) of the actor who created this membership.

  - `implicit: boolean or null`

    True when this is the implicit default-workspace membership every service account has when no explicit membership exists. Implicit memberships have role `workspace_user` and cannot be removed.

  - `service_account_id: string`

    Tagged service account ID (`svac_...`).

  - `workspace_id: string`

    Tagged workspace ID (`wrkspc_...`).

  - `workspace_role: WorkspaceRole`

    Role of the service account in this workspace. Service accounts cannot hold the `workspace_billing` role.

    - `"workspace_admin"`

    - `"workspace_billing"`

    - `"workspace_developer"`

    - `"workspace_restricted_developer"`

    - `"workspace_user"`

## Service Accounts › Workspaces

### Add Workspace To Service Account

**POST** `/v1/organizations/service_accounts/{service_account_id}/workspaces`

**Requires an OAuth access token with the `org:admin` scope**, from `ant auth login --scope org:admin` or a workload identity federation rule; Admin API keys are not accepted. See [Manage WIF with the Admin API](https://platform.claude.com/docs/en/manage-claude/wif-admin-api?sdk=http).

Add a service account to a workspace with the given `workspace_role`.

Mirror of `POST /workspaces/{workspace_id}/service_accounts`, addressed
from the service-account side; both create the same membership. If the
service account is already an explicit member of the workspace, its
`workspace_role` is replaced with the value supplied here. Archived
workspaces return 400. Archived service accounts cannot be added and are
rejected.

#### Path parameters

- `service_account_id: string`

  ID of the service account.

#### Headers

- `"anthropic-version": optional string`

  The version of the Claude API you want to use.

  Read more about versioning and our version history [here](https://platform.claude.com/docs/en/api/versioning?sdk=http).

#### Body parameters

- `workspace_id: string`

  Tagged workspace ID to add the service account to.

- `workspace_role: NoBillingWorkspaceRole`

  Role to assign to the service account in this workspace.

  - `"workspace_admin"`

  - `"workspace_developer"`

  - `"workspace_restricted_developer"`

  - `"workspace_user"`

#### Returns

- `ServiceAccountWorkspaceMember object`

  - `type: "service_account_workspace_member"`

    default: service_account_workspace_member

  - `created_by_actor_id: string or null`

    Tagged ID (`user_...`/`svac_...`) of the actor who created this membership.

  - `implicit: boolean or null`

    True when this is the implicit default-workspace membership every service account has when no explicit membership exists. Implicit memberships have role `workspace_user` and cannot be removed.

  - `service_account_id: string`

    Tagged service account ID (`svac_...`).

  - `workspace_id: string`

    Tagged workspace ID (`wrkspc_...`).

  - `workspace_role: WorkspaceRole`

    Role of the service account in this workspace. Service accounts cannot hold the `workspace_billing` role.

    - `"workspace_admin"`

    - `"workspace_billing"`

    - `"workspace_developer"`

    - `"workspace_restricted_developer"`

    - `"workspace_user"`

#### Errors

Any method can also return the general [HTTP errors](https://platform.claude.com/docs/en/api/errors?sdk=http).

Each code below is the value of `error.details.error_code` in the response body.

- `sandbox_egress_restricted` (HTTP status 403)

  The request came from a Claude sandbox with restricted network access, which is not allowed to make this request. Send it from outside the sandbox, or from a sandbox with unrestricted network access.

#### Example

```bash
curl https://api.anthropic.com/v1/organizations/service_accounts/$SERVICE_ACCOUNT_ID/workspaces \
    -H 'Content-Type: application/json' \
    -H 'anthropic-version: 2026-10-21' \
    -H "Authorization: Bearer $ANTHROPIC_API_KEY" \
    -d '{
          "workspace_id": "workspace_id",
          "workspace_role": "workspace_admin"
        }'
```

##### Response (200)

```json
{
  "created_by_actor_id": "created_by_actor_id",
  "implicit": true,
  "service_account_id": "service_account_id",
  "type": "service_account_workspace_member",
  "workspace_id": "workspace_id",
  "workspace_role": "workspace_admin"
}
```

### List Workspaces For Service Account

**GET** `/v1/organizations/service_accounts/{service_account_id}/workspaces`

**Requires an OAuth access token with the `org:admin` scope**, from `ant auth login --scope org:admin` or a workload identity federation rule; Admin API keys are not accepted. See [Manage WIF with the Admin API](https://platform.claude.com/docs/en/manage-claude/wif-admin-api?sdk=http).

List the workspaces a service account is a member of.

Each entry includes the service account's `workspace_role` in that
workspace. Use `limit` and the `next_page` cursor to paginate. When the
service account has no explicit default-workspace membership, the
implicit (`implicit: true`) membership is returned as the first entry on
the first page; with `limit=1` the first page may return up to 2 entries
(the implicit entry plus one explicit membership) so a pagination cursor
can be derived. Memberships are returned only while
the service account is active. Without a `page` cursor, an archived
service account returns an empty list. A `page` cursor that does not
match an active membership returns a 400 invalid-request error. A cursor
stops matching when the membership is removed, the workspace is deleted,
or the service account is archived. Restart pagination from the first
page to recover.

#### Path parameters

- `service_account_id: string`

  ID of the service account.

#### Query parameters

- `limit: optional number`

  Number of results per page.

  default: 20, minimum: 1, maximum: 100

- `page: optional string`

  Opaque cursor from a previous response's `next_page`.

#### Headers

- `"anthropic-version": optional string`

  The version of the Claude API you want to use.

  Read more about versioning and our version history [here](https://platform.claude.com/docs/en/api/versioning?sdk=http).

#### Returns

- `data: array of ServiceAccountWorkspaceMember`

  - `type: "service_account_workspace_member"`

    default: service_account_workspace_member

  - `created_by_actor_id: string or null`

    Tagged ID (`user_...`/`svac_...`) of the actor who created this membership.

  - `implicit: boolean or null`

    True when this is the implicit default-workspace membership every service account has when no explicit membership exists. Implicit memberships have role `workspace_user` and cannot be removed.

  - `service_account_id: string`

    Tagged service account ID (`svac_...`).

  - `workspace_id: string`

    Tagged workspace ID (`wrkspc_...`).

  - `workspace_role: WorkspaceRole`

    Role of the service account in this workspace. Service accounts cannot hold the `workspace_billing` role.

    - `"workspace_admin"`

    - `"workspace_billing"`

    - `"workspace_developer"`

    - `"workspace_restricted_developer"`

    - `"workspace_user"`

- `next_page: string or null`

  Opaque cursor for the next page, or null if no more results.

#### Example

```bash
curl https://api.anthropic.com/v1/organizations/service_accounts/$SERVICE_ACCOUNT_ID/workspaces \
    -H 'anthropic-version: 2026-10-21' \
    -H "Authorization: Bearer $ANTHROPIC_API_KEY"
```

##### Response (200)

```json
{
  "data": [
    {
      "created_by_actor_id": "created_by_actor_id",
      "implicit": true,
      "service_account_id": "service_account_id",
      "type": "service_account_workspace_member",
      "workspace_id": "workspace_id",
      "workspace_role": "workspace_admin"
    }
  ],
  "next_page": "next_page"
}
```

### Remove Workspace From Service Account

**DELETE** `/v1/organizations/service_accounts/{service_account_id}/workspaces/{workspace_id}`

**Requires an OAuth access token with the `org:admin` scope**, from `ant auth login --scope org:admin` or a workload identity federation rule; Admin API keys are not accepted. See [Manage WIF with the Admin API](https://platform.claude.com/docs/en/manage-claude/wif-admin-api?sdk=http).

Remove a service account from a workspace.

Mirror of `DELETE /workspaces/{workspace_id}/service_accounts/{service_account_id}`,
addressed from the service-account side. Removal is idempotent (returns
200 even if the membership was already removed). A DELETE against the
implicit default-workspace membership returns 200 but is a no-op and the
membership persists; deleting an explicit default-workspace row reverts
to the implicit `workspace_user` membership. Archived workspaces return
400.

#### Path parameters

- `service_account_id: string`

  ID of the service account.

- `workspace_id: string`

  ID of the workspace.

#### Headers

- `"anthropic-version": optional string`

  The version of the Claude API you want to use.

  Read more about versioning and our version history [here](https://platform.claude.com/docs/en/api/versioning?sdk=http).

#### Returns

- `type: "service_account_workspace_member_deleted"`

  default: service_account_workspace_member_deleted

- `service_account_id: string`

  Tagged service account ID (`svac_...`) named in the delete request. Removal is idempotent; see the endpoint description for the implicit-membership no-op.

- `workspace_id: string`

  Tagged workspace ID (`wrkspc_...`) named in the delete request.

#### Errors

Any method can also return the general [HTTP errors](https://platform.claude.com/docs/en/api/errors?sdk=http).

Each code below is the value of `error.details.error_code` in the response body.

- `sandbox_egress_restricted` (HTTP status 403)

  The request came from a Claude sandbox with restricted network access, which is not allowed to make this request. Send it from outside the sandbox, or from a sandbox with unrestricted network access.

#### Example

```bash
curl https://api.anthropic.com/v1/organizations/service_accounts/$SERVICE_ACCOUNT_ID/workspaces/$WORKSPACE_ID \
    -X DELETE \
    -H 'anthropic-version: 2026-10-21' \
    -H "Authorization: Bearer $ANTHROPIC_API_KEY"
```

##### Response (200)

```json
{
  "service_account_id": "service_account_id",
  "type": "service_account_workspace_member_deleted",
  "workspace_id": "workspace_id"
}
```