---
title: Service Accounts
url: https://platform.claude.com/docs/en/api/organization/workspaces/service_accounts
---

# Service Accounts

## List Service Account Workspace Members

**GET** `/v1/organizations/workspaces/{workspace_id}/service_accounts`

**Requires an OAuth access token with the `org:admin` scope**, from `ant auth login --scope org:admin` or a workload identity federation rule; Admin API keys are not accepted. See [Manage WIF with the Admin API](https://platform.claude.com/docs/en/manage-claude/wif-admin-api?sdk=http).

List the service accounts that are members of a workspace.

Each entry includes the service account's `workspace_role`. Use `limit`
and the `next_page` cursor to paginate. Archived workspaces return 400;
use `GET /service_accounts/{id}/workspaces` to audit memberships of an
archived workspace. The implicit default-workspace membership is not
included in this list. Memberships of archived service accounts are
omitted from the results.

### Path parameters

- `workspace_id: string`

  ID of the workspace.

### Query parameters

- `limit: optional number`

  Number of results per page.

  default: 20, minimum: 1, maximum: 100

- `page: optional string`

  Opaque cursor from a previous response's `next_page`.

### Headers

- `"anthropic-version": optional string`

  The version of the Claude API you want to use.

  Read more about versioning and our version history [here](https://platform.claude.com/docs/en/api/versioning?sdk=http).

### Returns

- `data: array of ServiceAccountWorkspaceMember`

  - `type: "service_account_workspace_member"`

    default: service_account_workspace_member

  - `created_by_actor_id: string or null`

    Tagged ID (`user_...`/`svac_...`) of the actor who created this membership.

  - `implicit: boolean or null`

    True when this is the implicit default-workspace membership every service account has when no explicit membership exists. Implicit memberships have role `workspace_user` and cannot be removed.

  - `service_account_id: string`

    Tagged service account ID (`svac_...`).

  - `workspace_id: string`

    Tagged workspace ID (`wrkspc_...`).

  - `workspace_role: WorkspaceRole`

    Role of the service account in this workspace. Service accounts cannot hold the `workspace_billing` role.

    - `"workspace_admin"`

    - `"workspace_billing"`

    - `"workspace_developer"`

    - `"workspace_restricted_developer"`

    - `"workspace_user"`

- `next_page: string or null`

  Opaque cursor for the next page, or null if no more results.

### Example

```bash
curl https://api.anthropic.com/v1/organizations/workspaces/$WORKSPACE_ID/service_accounts \
    -H 'anthropic-version: 2026-10-21' \
    -H "Authorization: Bearer $ANTHROPIC_API_KEY"
```

#### Response (200)

```json
{
  "data": [
    {
      "created_by_actor_id": "created_by_actor_id",
      "implicit": true,
      "service_account_id": "service_account_id",
      "type": "service_account_workspace_member",
      "workspace_id": "workspace_id",
      "workspace_role": "workspace_admin"
    }
  ],
  "next_page": "next_page"
}
```

## Create Service Account Workspace Member

**POST** `/v1/organizations/workspaces/{workspace_id}/service_accounts`

**Requires an OAuth access token with the `org:admin` scope**, from `ant auth login --scope org:admin` or a workload identity federation rule; Admin API keys are not accepted. See [Manage WIF with the Admin API](https://platform.claude.com/docs/en/manage-claude/wif-admin-api?sdk=http).

Add a service account to a workspace with the given `workspace_role`.

The role determines what the service account can do in the workspace and
which workspace-scoped permissions it can be granted when authenticating
through federation. Every service account is already an implicit
`workspace_user` member of the default workspace; adding it explicitly
assigns a chosen role. If the service account is already an explicit
member of the workspace, its `workspace_role` is replaced with the
value supplied here. Archived workspaces return 400. Archived service
accounts cannot be added and are rejected.

### Path parameters

- `workspace_id: string`

  ID of the workspace.

### Headers

- `"anthropic-version": optional string`

  The version of the Claude API you want to use.

  Read more about versioning and our version history [here](https://platform.claude.com/docs/en/api/versioning?sdk=http).

### Body parameters

- `service_account_id: string`

  Tagged service account ID to add.

- `workspace_role: NoBillingWorkspaceRole`

  Role to assign to the service account in this workspace.

  - `"workspace_admin"`

  - `"workspace_developer"`

  - `"workspace_restricted_developer"`

  - `"workspace_user"`

### Returns

- `ServiceAccountWorkspaceMember object`

  - `type: "service_account_workspace_member"`

    default: service_account_workspace_member

  - `created_by_actor_id: string or null`

    Tagged ID (`user_...`/`svac_...`) of the actor who created this membership.

  - `implicit: boolean or null`

    True when this is the implicit default-workspace membership every service account has when no explicit membership exists. Implicit memberships have role `workspace_user` and cannot be removed.

  - `service_account_id: string`

    Tagged service account ID (`svac_...`).

  - `workspace_id: string`

    Tagged workspace ID (`wrkspc_...`).

  - `workspace_role: WorkspaceRole`

    Role of the service account in this workspace. Service accounts cannot hold the `workspace_billing` role.

    - `"workspace_admin"`

    - `"workspace_billing"`

    - `"workspace_developer"`

    - `"workspace_restricted_developer"`

    - `"workspace_user"`

### Errors

Any method can also return the general [HTTP errors](https://platform.claude.com/docs/en/api/errors?sdk=http).

Each code below is the value of `error.details.error_code` in the response body.

- `sandbox_egress_restricted` (HTTP status 403)

  The request came from a Claude sandbox with restricted network access, which is not allowed to make this request. Send it from outside the sandbox, or from a sandbox with unrestricted network access.

### Example

```bash
curl https://api.anthropic.com/v1/organizations/workspaces/$WORKSPACE_ID/service_accounts \
    -H 'Content-Type: application/json' \
    -H 'anthropic-version: 2026-10-21' \
    -H "Authorization: Bearer $ANTHROPIC_API_KEY" \
    -d '{
          "service_account_id": "svac_01SDCCSbTxrXDpWc1phhtcfK",
          "workspace_role": "workspace_admin"
        }'
```

#### Response (200)

```json
{
  "created_by_actor_id": "created_by_actor_id",
  "implicit": true,
  "service_account_id": "service_account_id",
  "type": "service_account_workspace_member",
  "workspace_id": "workspace_id",
  "workspace_role": "workspace_admin"
}
```

## Get Service Account Workspace Member

**GET** `/v1/organizations/workspaces/{workspace_id}/service_accounts/{service_account_id}`

**Requires an OAuth access token with the `org:admin` scope**, from `ant auth login --scope org:admin` or a workload identity federation rule; Admin API keys are not accepted. See [Manage WIF with the Admin API](https://platform.claude.com/docs/en/manage-claude/wif-admin-api?sdk=http).

Retrieve a service account's membership in a workspace.

Returns the membership record, including the service account's
`workspace_role` in this workspace. Archived workspaces return 400. For
the default workspace, returns the implicit (`implicit: true`)
membership when no explicit membership exists; an explicitly added
membership is returned with its assigned role. An archived service
account returns 404.

### Path parameters

- `workspace_id: string`

  ID of the workspace.

- `service_account_id: string`

  ID of the service account.

### Headers

- `"anthropic-version": optional string`

  The version of the Claude API you want to use.

  Read more about versioning and our version history [here](https://platform.claude.com/docs/en/api/versioning?sdk=http).

### Returns

- `ServiceAccountWorkspaceMember object`

  - `type: "service_account_workspace_member"`

    default: service_account_workspace_member

  - `created_by_actor_id: string or null`

    Tagged ID (`user_...`/`svac_...`) of the actor who created this membership.

  - `implicit: boolean or null`

    True when this is the implicit default-workspace membership every service account has when no explicit membership exists. Implicit memberships have role `workspace_user` and cannot be removed.

  - `service_account_id: string`

    Tagged service account ID (`svac_...`).

  - `workspace_id: string`

    Tagged workspace ID (`wrkspc_...`).

  - `workspace_role: WorkspaceRole`

    Role of the service account in this workspace. Service accounts cannot hold the `workspace_billing` role.

    - `"workspace_admin"`

    - `"workspace_billing"`

    - `"workspace_developer"`

    - `"workspace_restricted_developer"`

    - `"workspace_user"`

### Example

```bash
curl https://api.anthropic.com/v1/organizations/workspaces/$WORKSPACE_ID/service_accounts/$SERVICE_ACCOUNT_ID \
    -H 'anthropic-version: 2026-10-21' \
    -H "Authorization: Bearer $ANTHROPIC_API_KEY"
```

#### Response (200)

```json
{
  "created_by_actor_id": "created_by_actor_id",
  "implicit": true,
  "service_account_id": "service_account_id",
  "type": "service_account_workspace_member",
  "workspace_id": "workspace_id",
  "workspace_role": "workspace_admin"
}
```

## Update Service Account Workspace Member

**POST** `/v1/organizations/workspaces/{workspace_id}/service_accounts/{service_account_id}`

**Requires an OAuth access token with the `org:admin` scope**, from `ant auth login --scope org:admin` or a workload identity federation rule; Admin API keys are not accepted. See [Manage WIF with the Admin API](https://platform.claude.com/docs/en/manage-claude/wif-admin-api?sdk=http).

Change a service account's role in a workspace.

The new `workspace_role` replaces the current one. Only explicit
memberships can be updated; to set a role on the implicit
default-workspace membership, add the service account explicitly with
`POST /workspaces/{workspace_id}/service_accounts`. Archived workspaces
return 400. Archived service accounts cannot be updated and are
rejected.

### Path parameters

- `workspace_id: string`

  ID of the workspace.

- `service_account_id: string`

  ID of the service account.

### Headers

- `"anthropic-version": optional string`

  The version of the Claude API you want to use.

  Read more about versioning and our version history [here](https://platform.claude.com/docs/en/api/versioning?sdk=http).

### Body parameters

- `workspace_role: NoBillingWorkspaceRole`

  New role for the service account in this workspace.

  - `"workspace_admin"`

  - `"workspace_developer"`

  - `"workspace_restricted_developer"`

  - `"workspace_user"`

### Returns

- `ServiceAccountWorkspaceMember object`

  - `type: "service_account_workspace_member"`

    default: service_account_workspace_member

  - `created_by_actor_id: string or null`

    Tagged ID (`user_...`/`svac_...`) of the actor who created this membership.

  - `implicit: boolean or null`

    True when this is the implicit default-workspace membership every service account has when no explicit membership exists. Implicit memberships have role `workspace_user` and cannot be removed.

  - `service_account_id: string`

    Tagged service account ID (`svac_...`).

  - `workspace_id: string`

    Tagged workspace ID (`wrkspc_...`).

  - `workspace_role: WorkspaceRole`

    Role of the service account in this workspace. Service accounts cannot hold the `workspace_billing` role.

    - `"workspace_admin"`

    - `"workspace_billing"`

    - `"workspace_developer"`

    - `"workspace_restricted_developer"`

    - `"workspace_user"`

### Errors

Any method can also return the general [HTTP errors](https://platform.claude.com/docs/en/api/errors?sdk=http).

Each code below is the value of `error.details.error_code` in the response body.

- `sandbox_egress_restricted` (HTTP status 403)

  The request came from a Claude sandbox with restricted network access, which is not allowed to make this request. Send it from outside the sandbox, or from a sandbox with unrestricted network access.

### Example

```bash
curl https://api.anthropic.com/v1/organizations/workspaces/$WORKSPACE_ID/service_accounts/$SERVICE_ACCOUNT_ID \
    -H 'Content-Type: application/json' \
    -H 'anthropic-version: 2026-10-21' \
    -H "Authorization: Bearer $ANTHROPIC_API_KEY" \
    -d '{
          "workspace_role": "workspace_admin"
        }'
```

#### Response (200)

```json
{
  "created_by_actor_id": "created_by_actor_id",
  "implicit": true,
  "service_account_id": "service_account_id",
  "type": "service_account_workspace_member",
  "workspace_id": "workspace_id",
  "workspace_role": "workspace_admin"
}
```

## Delete Service Account Workspace Member

**DELETE** `/v1/organizations/workspaces/{workspace_id}/service_accounts/{service_account_id}`

**Requires an OAuth access token with the `org:admin` scope**, from `ant auth login --scope org:admin` or a workload identity federation rule; Admin API keys are not accepted. See [Manage WIF with the Admin API](https://platform.claude.com/docs/en/manage-claude/wif-admin-api?sdk=http).

Remove a service account from a workspace.

Removal is idempotent (returns 200 even if the membership was already
removed). A DELETE against the implicit default-workspace membership
returns 200 but is a no-op and the membership persists; deleting an
explicit default-workspace row reverts to the implicit `workspace_user`
membership. Archived workspaces return 400.

### Path parameters

- `workspace_id: string`

  ID of the workspace.

- `service_account_id: string`

  ID of the service account.

### Headers

- `"anthropic-version": optional string`

  The version of the Claude API you want to use.

  Read more about versioning and our version history [here](https://platform.claude.com/docs/en/api/versioning?sdk=http).

### Returns

- `type: "service_account_workspace_member_deleted"`

  default: service_account_workspace_member_deleted

- `service_account_id: string`

  Tagged service account ID (`svac_...`) named in the delete request. Removal is idempotent; see the endpoint description for the implicit-membership no-op.

- `workspace_id: string`

  Tagged workspace ID (`wrkspc_...`) named in the delete request.

### Errors

Any method can also return the general [HTTP errors](https://platform.claude.com/docs/en/api/errors?sdk=http).

Each code below is the value of `error.details.error_code` in the response body.

- `sandbox_egress_restricted` (HTTP status 403)

  The request came from a Claude sandbox with restricted network access, which is not allowed to make this request. Send it from outside the sandbox, or from a sandbox with unrestricted network access.

### Example

```bash
curl https://api.anthropic.com/v1/organizations/workspaces/$WORKSPACE_ID/service_accounts/$SERVICE_ACCOUNT_ID \
    -X DELETE \
    -H 'anthropic-version: 2026-10-21' \
    -H "Authorization: Bearer $ANTHROPIC_API_KEY"
```

#### Response (200)

```json
{
  "service_account_id": "service_account_id",
  "type": "service_account_workspace_member_deleted",
  "workspace_id": "workspace_id"
}
```

## Domain types

### Service Account Remove Response

- `ServiceAccountRemoveResponse object`

  - `type: "service_account_workspace_member_deleted"`

    default: service_account_workspace_member_deleted

  - `service_account_id: string`

    Tagged service account ID (`svac_...`) named in the delete request. Removal is idempotent; see the endpoint description for the implicit-membership no-op.

  - `workspace_id: string`

    Tagged workspace ID (`wrkspc_...`) named in the delete request.