---
title: Set Plugin Installation Setting
url: https://platform.claude.com/docs/en/api/organization/plugins/installation_settings/update
---

# Set Plugin Installation Setting

**POST** `/v1/organizations/plugins/{plugin_id}/installation_settings/{target}`

Set or change an organization-owned Plugin's installation setting for the whole
organization or for one RBAC Group.

Writing the value a target already holds of its own changes nothing.

A member-owned Plugin has shares instead of installation settings, so this path
returns 404 for one.

Send a Plugin's installation-setting writes one at a time. If several writes for the
same Plugin arrive at the same time, the server handles them one after another and
can answer some of them with `503` instead of applying them. That `503` carries
`x-should-retry: true`, and the write is safe to repeat: wait a second or two, then
send it again.

**Accepted credentials:** an Admin API key with the `write:plugins` scope.

**Rate limit:** 60 requests per minute per organization, shared by all Plugins API requests that create, change, or delete something.

The `anthropic-beta: ce-plugins-2026-09-01` header is accepted but not required. A request without it must send `anthropic-version`. The Plugins API is available to Claude Enterprise organizations only. It is not available to Claude Platform (Claude Console) organizations, or to organizations with HIPAA readiness enabled.

## Path parameters

- `plugin_id: string`

  ID of the Plugin (prefixed `plugin_`).

- `target: string`

  The target whose setting is written: the literal `organization` for the Plugin's organization-wide setting, or an RBAC Group's ID (prefixed `rbac_group_`) for that group's own setting. Writing the `organization` target stops the Plugin from inheriting its marketplace's default, even when the value written equals that default.

## Headers

- `"anthropic-version": optional string`

  The version of the Claude API you want to use.

  Read more about versioning and our version history [here](https://platform.claude.com/docs/en/api/versioning?sdk=http).

## Body parameters

- `installation_preference: PluginInstallationPreference`

  The installation setting the target is to hold for this Plugin: one of `required`, `auto_install`, `available`, `not_available`.

  - `"auto_install"`

  - `"available"`

  - `"not_available"`

  - `"required"`

## Returns

- `PluginInstallationSetting object`

  The installation setting an organization-owned Plugin holds for one
  target. It has no ID of its own: it is addressed by the Plugin's ID and the
  target.

  - `type: "plugin_installation_setting"`

    Always `plugin_installation_setting`.

    default: plugin_installation_setting

  - `created_at: string`

    When the target was first given a setting for this Plugin.

    format: date-time

  - `installation_preference: PluginInstallationPreference`

    The setting the target holds for this Plugin. One of `required`, `auto_install`, `available`, `not_available`; a value this API does not yet name is returned as stored.

    - `"auto_install"`

    - `"available"`

    - `"not_available"`

    - `"required"`

  - `plugin_id: string`

    The Plugin's ID.

  - `target: PluginInstallationTarget`

    Whose setting this is: `organization` (the Plugin's own organization-wide setting) or `rbac_group` (one RBAC Group's own setting).

    - `PluginTargetOrganization object`

      - `type: "organization"`

        Every member of the organization.

        default: organization

    - `PluginTargetRBACGroup object`

      - `type: "rbac_group"`

        An RBAC Group.

        default: rbac_group

      - `rbac_group_id: string`

        The RBAC Group's ID.

  - `updated_at: string`

    When its setting last changed.

    format: date-time

## Errors

Any method can also return the general [HTTP errors](https://platform.claude.com/docs/en/api/errors?sdk=http).

Each code below is the value of `error.details.error_code` in the response body.

- `sandbox_egress_restricted` (HTTP status 403)

  The request came from a Claude sandbox with restricted network access, which is not allowed to make this request. Send it from outside the sandbox, or from a sandbox with unrestricted network access.

## Example

```bash
curl https://api.anthropic.com/v1/organizations/plugins/$PLUGIN_ID/installation_settings/$TARGET \
    -H 'Content-Type: application/json' \
    -H 'anthropic-version: 2026-10-21' \
    -H "Authorization: Bearer $ANTHROPIC_API_KEY" \
    -d '{
          "installation_preference": "required"
        }'
```

### Response (200)

```json
{
  "created_at": "2026-03-14T09:26:53.589793Z",
  "installation_preference": "auto_install",
  "plugin_id": "plugin_01JyHfbRkZvD1gW7oTqXc3Ne",
  "target": {
    "type": "organization"
  },
  "type": "plugin_installation_setting",
  "updated_at": "2026-03-14T09:26:53.589793Z"
}
```