---
title: Set Workspace Rate Limits
url: https://platform.claude.com/docs/en/api/organization/workspaces/rate_limits/update
---

# Set Workspace Rate Limits

**POST** `/v1/organizations/workspaces/{workspace_id}/rate_limits/{rate_limit_id}`

Set or clear rate-limit overrides for one rate-limit group in a workspace.

Only the limiter types named in `limits` change: an integer `value` sets
that type's override and `null` clears it. Types not named keep their
current value. A value above the organization's own limit is stored, but
the organization limit still applies, so the lower of the two is
enforced.

Returns the targeted group's entry with this request applied, in the shape
`GET /v1/organizations/workspaces/{workspace_id}/rate_limits` returns.
Changes take effect within about an hour.

## Path parameters

- `workspace_id: string`

  The ID of the workspace.

- `rate_limit_id: string`

  The `id` of the organization's rate-limit entry to set overrides for.

## Headers

- `"anthropic-version": optional string`

  The version of the Claude API you want to use.

  Read more about versioning and our version history [here](https://platform.claude.com/docs/en/api/versioning?sdk=http).

## Body parameters

- `limits: array of WorkspaceRateLimitUpdateValue`

  Limits to set or clear. Unspecified limit types are unchanged.

  minItems: 1, maxItems: 16

  - `type: WorkspaceRateLimitType`

    Rate limiter type. `input_tokens_per_minute` counts every input token, cache reads included. `input_tokens_per_minute_cache_aware` does not count cache reads, and on current models the organization's input-token limit usually has this type. A workspace limit of either type applies alongside the organization's limit, not in place of it. Because cache reads count toward an `input_tokens_per_minute` limit, it can reject requests that read mostly from the cache while the organization's limit still has room.

    - `"fast_itpmca"`

    - `"fast_otpm"`

    - `"input_tokens_per_minute"`

    - `"input_tokens_per_minute_cache_aware"`

    - `"output_tokens_per_minute"`

    - `"requests_per_minute"`

    - `"tokens_per_day"`

    - `"tokens_per_minute"`

    - `"tool_uses_per_second"`

  - `value: number or null`

    New limit value. Set to null to clear the workspace override and fall back to the organization limit.

    minimum: 0, maximum: 9007199254740991

## Returns

- `WorkspaceRateLimit object`

  - `type: "workspace_rate_limit"`

    Object type. Always `workspace_rate_limit` for workspace rate-limit entries.

    default: workspace_rate_limit

  - `group: OrganizationRateLimitModelGroup or OrganizationRateLimitBatchGroup or OrganizationRateLimitTokenCountGroup or 3 more`

    The rate-limit group this entry's limits apply to.

    - `OrganizationRateLimitModelGroup object`

      - `type: "model_group"`

        Always `model_group`: a family of models.

        default: model_group

      - `id: string`

        Opaque identifier of the rate-limit group (for example, `rlg_01VPTCmyiu5ZLsWkcxYG2pY8`). It is the same in every organization and never changes, unlike the entry's own identifier, which differs per organization.

      - `display_name: string`

        Human-readable name of the model group (for example, `Claude Sonnet 4.x`). For display only; it may change.

    - `OrganizationRateLimitBatchGroup object`

      - `type: "batch"`

        Always `batch`: the Message Batches API.

        default: batch

      - `id: string`

        Opaque identifier of the rate-limit group (for example, `rlg_01VPTCmyiu5ZLsWkcxYG2pY8`). It is the same in every organization and never changes, unlike the entry's own identifier, which differs per organization.

    - `OrganizationRateLimitTokenCountGroup object`

      - `type: "token_count"`

        Always `token_count`: the Token Count API.

        default: token_count

      - `id: string`

        Opaque identifier of the rate-limit group (for example, `rlg_01VPTCmyiu5ZLsWkcxYG2pY8`). It is the same in every organization and never changes, unlike the entry's own identifier, which differs per organization.

    - `OrganizationRateLimitFilesGroup object`

      - `type: "files"`

        Always `files`: the Files API.

        default: files

      - `id: string`

        Opaque identifier of the rate-limit group (for example, `rlg_01VPTCmyiu5ZLsWkcxYG2pY8`). It is the same in every organization and never changes, unlike the entry's own identifier, which differs per organization.

    - `OrganizationRateLimitSkillsGroup object`

      - `type: "skills"`

        Always `skills`: the Skills API.

        default: skills

      - `id: string`

        Opaque identifier of the rate-limit group (for example, `rlg_01VPTCmyiu5ZLsWkcxYG2pY8`). It is the same in every organization and never changes, unlike the entry's own identifier, which differs per organization.

    - `OrganizationRateLimitWebSearchGroup object`

      - `type: "web_search"`

        Always `web_search`: the Messages API web search tool.

        default: web_search

      - `id: string`

        Opaque identifier of the rate-limit group (for example, `rlg_01VPTCmyiu5ZLsWkcxYG2pY8`). It is the same in every organization and never changes, unlike the entry's own identifier, which differs per organization.

  - `limits: array of WorkspaceRateLimitValue`

    The workspace's limiter values for this group. By default only the limiter types with a workspace-level override are listed. With `include_inherited` set to `true`, the limiter types the workspace inherits from the organization are listed too, each marked by `source`.

    - `type: string`

      The limiter type (for example, `requests_per_minute` or `input_tokens_per_minute_cache_aware`).

    - `org_limit: number or null`

      The organization-level value for the same limiter type, for reference. `null` when the organization has no limit configured for this limiter type.

    - `source: WorkspaceRateLimitWorkspaceSource or WorkspaceRateLimitOrganizationSource`

      Where `value` comes from. `organization` values are listed only when `include_inherited` is `true`, and then `value` equals `org_limit`.

      - `WorkspaceRateLimitWorkspaceSource object`

        - `type: "workspace"`

          Always `workspace`: a workspace-level override is stored.

          default: workspace

      - `WorkspaceRateLimitOrganizationSource object`

        - `type: "organization"`

          Always `organization`: no workspace-level override is stored, so the organization's value applies.

          default: organization

    - `value: number`

      The workspace's value for this limiter type: the workspace-level override when `source.type` is `workspace`, otherwise the organization's value.

  - `models: array of string or null`

    Model names this entry's limits apply to, including aliases. `null` when `group.type` is not `"model_group"`. The list covers the models this workspace has access to, so it can differ between workspaces.

  - `rate_limit_id: string`

    The `id` of the organization's RateLimit entry this entry applies to.

  - `workspace_id: string`

    ID of the Workspace this entry applies to.

## Errors

Any method can also return the general [HTTP errors](https://platform.claude.com/docs/en/api/errors?sdk=http).

Each code below is the value of `error.details.error_code` in the response body.

- `sandbox_egress_restricted` (HTTP status 403)

  The request came from a Claude sandbox with restricted network access, which is not allowed to make this request. Send it from outside the sandbox, or from a sandbox with unrestricted network access.

## Example

```bash
curl https://api.anthropic.com/v1/organizations/workspaces/$WORKSPACE_ID/rate_limits/$RATE_LIMIT_ID \
    -H 'Content-Type: application/json' \
    -H 'anthropic-version: 2026-10-21' \
    -H "Authorization: Bearer $ANTHROPIC_API_KEY" \
    -d '{
          "limits": [
            {
              "type": "fast_itpmca",
              "value": 0
            }
          ]
        }'
```

### Response (200)

```json
{
  "group": {
    "id": "id",
    "display_name": "display_name",
    "type": "model_group"
  },
  "limits": [
    {
      "org_limit": 0,
      "source": {
        "type": "workspace"
      },
      "type": "type",
      "value": 0
    }
  ],
  "models": [
    "string"
  ],
  "rate_limit_id": "rate_limit_id",
  "type": "workspace_rate_limit",
  "workspace_id": "workspace_id"
}
```

## Example (Claude Platform on AWS)

```bash
curl https://aws-external-anthropic.$AWS_REGION.api.aws/v1/organizations/workspaces/$WORKSPACE_ID/rate_limits/$RATE_LIMIT_ID \
    -H 'Content-Type: application/json' \
    -H 'anthropic-version: 2026-10-21' \
    --aws-sigv4 "aws:amz:$AWS_REGION:aws-external-anthropic" \
    --user "$AWS_ACCESS_KEY_ID:$AWS_SECRET_ACCESS_KEY" \
    -H "x-amz-security-token: $AWS_SESSION_TOKEN" \
    -H "anthropic-workspace-id: $ANTHROPIC_AWS_WORKSPACE_ID" \
    -d '{
          "limits": [
            {
              "type": "fast_itpmca",
              "value": 0
            }
          ]
        }'
```