---
title: Shares
url: https://platform.claude.com/docs/en/api/organization/plugins/shares
---

# Shares

## List Plugin Shares

**GET** `/v1/organizations/plugins/{plugin_id}/shares`

List the shares the owner of a member-owned Plugin has given — to every member of
the organization, to an RBAC Group, or to one member — most recently granted first.

Shares are read-only in this API: members give and withdraw them in claude.ai. The
Plugin's `owner` gave each share listed. An organization-owned Plugin has installation
settings instead of shares, so this path returns 404 for one.

**Accepted credentials:** an Admin API key with the `read:plugins` or `read:org_audit` scope, or a Compliance Access Key with the `read:compliance_org_data` scope. That scope is accepted only while the Compliance API is enabled.

**Rate limit:** 300 requests per minute for the organization the key was created in (the parent organization, if the key has no organization of its own), shared by all Plugins API `GET` and validation requests.

The `anthropic-beta: ce-plugins-2026-09-01` header is accepted but not required. A request without it must send `anthropic-version`. The Plugins API is available to Claude Enterprise organizations only. It is not available to Claude Platform (Claude Console) organizations, or to organizations with HIPAA readiness enabled.

### Path parameters

- `plugin_id: string`

  ID of the Plugin (prefixed `plugin_`).

### Query parameters

- `limit: optional number`

  Number of items to return per page.

  Defaults to `20`. Ranges from `1` to `100`.

  default: 20, minimum: 1, maximum: 100

- `organization_id: optional string`

  For a `read:org_audit` or `read:compliance_org_data` key created for all of a parent organization's linked organizations: a child organization of that parent to read instead of the organization the key was created in, given as the organization's UUID or its `org_`-prefixed ID. A value that is neither returns a 400; an organization that is not a child of the key's parent, or where the Plugins API is not available, returns a 404. Any other key may pass only its own organization's ID here; another organization returns a 404. A key with no organization of its own must always pass `organization_id`.

- `page: optional string`

  Optionally set to the `next_page` token from the previous response.

  maxLength: 2048

- `target_type: optional "organization" or "organization_member" or "rbac_group"`

  Only shares with this kind of target: `organization` (every member), `rbac_group` (one RBAC Group), or `organization_member` (one member).

  - `"organization"`

  - `"organization_member"`

  - `"rbac_group"`

### Headers

- `"anthropic-version": optional string`

  The version of the Claude API you want to use.

  Read more about versioning and our version history [here](https://platform.claude.com/docs/en/api/versioning?sdk=http).

### Returns

- `data: array of PluginShare`

  - `type: "plugin_share"`

    Always `plugin_share`.

    default: plugin_share

  - `granted_at: string`

    When the share was given; a share whose role is later changed in claude.ai is re-granted and carries the time of that change.

    format: date-time

  - `plugin_id: string`

    The Plugin's ID.

  - `target: PluginShareTarget`

    Who the Plugin is shared with: `organization` (every member), `rbac_group` (one RBAC Group), or `organization_member` (one member).

    - `PluginTargetOrganization object`

      - `type: "organization"`

        Every member of the organization.

        default: organization

    - `PluginTargetRBACGroup object`

      - `type: "rbac_group"`

        An RBAC Group.

        default: rbac_group

      - `rbac_group_id: string`

        The RBAC Group's ID.

    - `PluginTargetOrganizationMember object`

      - `type: "organization_member"`

        One member of the organization.

        default: organization_member

      - `user_id: string`

        The member's User ID.

- `next_page: string or null`

  Token to provide in as `page` in the subsequent request to retrieve the next page of data.

### Example

```bash
curl https://api.anthropic.com/v1/organizations/plugins/$PLUGIN_ID/shares \
    -H 'anthropic-version: 2026-10-21' \
    -H "Authorization: Bearer $ANTHROPIC_API_KEY"
```

#### Response (200)

```json
{
  "data": [
    {
      "granted_at": "2026-03-14T09:26:53.589793Z",
      "plugin_id": "plugin_01JyHfbRkZvD1gW7oTqXc3Ne",
      "target": {
        "type": "organization"
      },
      "type": "plugin_share"
    }
  ],
  "next_page": "page_MjAyNi0wOS0xNlQxNDowNTowOVo"
}
```

## Domain types

### Plugin Share

- `PluginShare object`

  One share the owner of a member-owned Plugin has given. Shares are
  read-only in this API and have no ID of their own. The Plugin's `owner` is
  the member who gave the share.

  - `type: "plugin_share"`

    Always `plugin_share`.

    default: plugin_share

  - `granted_at: string`

    When the share was given; a share whose role is later changed in claude.ai is re-granted and carries the time of that change.

    format: date-time

  - `plugin_id: string`

    The Plugin's ID.

  - `target: PluginShareTarget`

    Who the Plugin is shared with: `organization` (every member), `rbac_group` (one RBAC Group), or `organization_member` (one member).

    - `PluginTargetOrganization object`

      - `type: "organization"`

        Every member of the organization.

        default: organization

    - `PluginTargetRBACGroup object`

      - `type: "rbac_group"`

        An RBAC Group.

        default: rbac_group

      - `rbac_group_id: string`

        The RBAC Group's ID.

    - `PluginTargetOrganizationMember object`

      - `type: "organization_member"`

        One member of the organization.

        default: organization_member

      - `user_id: string`

        The member's User ID.