---
title: Skills
url: https://platform.claude.com/docs/en/api/organization/analytics/skills
---

# Skills

## Get Skill Usage

**GET** `/v1/organizations/analytics/skills`

Get per-skill usage for a given day, with cursor-based pagination.

Returns skill usage metrics for the organization, sorted by skill name.
Use `group_by[]` to break usage out per member, per RBAC group, or per
product surface, and `filter[]` to scope results; the parameter
descriptions list the supported dimensions. Available to organizations
on a Claude Enterprise plan. Requires an API key with the
`read:analytics` scope.

### Query parameters

- `date: optional string`

  UTC date in YYYY-MM-DD format. The day to get skill usage for. Data is typically available with a 1-day lag (varies by query; the error for a too-recent date names the latest available day) and may be revised by a few percent over the following days. No earlier than 2026-01-01.

  format: date

- `ending_date: optional string`

  UTC date in YYYY-MM-DD format. End of the date range (exclusive); only valid with `starting_date`. Data is typically available with a 1-day lag (varies by query; the error for a too-recent date names the latest available day), so this can be at most today — which is also the default when omitted, resolved once when the first page is served and reused for the rest of the pagination sequence. At most 366 days after `starting_date`.

  format: date

- `"filter[]": optional array of string`

  Filters as `dimension:value`, e.g. `filter[]=rbac_group_id:{id}`. Repeat the param for OR within a dimension and across dimensions for AND. Supported dimensions on this endpoint: `product`, `rbac_group_id`, `share_status`, `skill_name`, `user_id`. Value forms: `product` is one of `chat_cowork_unified`, `chat`, `claude_code`, `cowork`, or `office_agent`; `rbac_group_id` takes the tagged id (`rbac_group_...`, as emitted in responses and by the spend-limits API) or a bare group UUID, and matches users who held the group at any point during each covered UTC day (time-of-usage attribution); `share_status` is one of `organization`, `private`, or `public`; `skill_name` matches case-insensitively; `user_id` takes a tagged user id (`user_...`), as emitted in responses. An unsupported dimension returns 400. At most 100 entries. `chat_cowork_unified` is accepted as a `product` value only where Chat and Cowork unified is available.

  maxItems: 100

- `"group_by[]": optional array of AnalyticsSkillGroupBy`

  Dimensions to break results out by (e.g. `group_by[]=user_id`). Supported on this endpoint: `product`, `rbac_group_id`, `user_id`. Grouped rows carry the requested dimension values as additional fields and paginate like ungrouped responses via `next_page`; an unsupported dimension returns 400. `rbac_group_id` attributes a user to every group they held at any point during each covered UTC day, so grouped rows are not an exclusive partition and can sum above org-level totals. At most 100 entries.

  maxItems: 100

  - `"product"`

  - `"rbac_group_id"`

  - `"user_id"`

- `limit: optional number`

  Number of results per page (1-1000, default 100).

  minimum: 1, maximum: 1000

- `order: optional AnalyticsOrder`

  Sort direction: `asc` or `desc`. Defaults to `asc` for the endpoint's sort column and to `desc` when `order_by` names a metric (a top-N ranking). Applies to `order_by`, or to the endpoint's default sort field when `order_by` is omitted.

  - `"asc"`

  - `"desc"`

- `order_by: optional string`

  Sort field. Supported on this endpoint: `skill_name`, `attributed_list_price`, `distinct_user_count`, `estimated_overage_spend`, `invocation_count`. An unsupported value returns 400. The default is `skill_name`. Sending it, or `order` without `order_by`, returns 400 if the request also has `group_by[]` or a filter on `product`, `rbac_group_id`, or `user_id`.

- `page: optional string`

  Opaque cursor from a previous response's `next_page` field.

- `starting_date: optional string`

  UTC date in YYYY-MM-DD format. Start of a date range (inclusive). Enables rollup mode: one row per entity aggregated over the whole range — addable counters are summed across days, and a distinct count is never summed where summing could double-count (a field's range value is recomputed exactly over the window, approximate with typical error under 2%, null, or — for the creation-event counts, whose per-day values cannot overlap — a per-day sum that is itself exact; each field's own description says which). Use either `date` or `starting_date`, not both. Data is typically available with a 1-day lag (varies by query; the error for a too-recent date names the latest available day) and may be revised by a few percent over the following days. No earlier than 2026-01-01.

  format: date

### Headers

- `"anthropic-version": optional string`

  The version of the Claude API you want to use.

  Read more about versioning and our version history [here](https://platform.claude.com/docs/en/api/versioning?sdk=http).

### Returns

- `data: array of AnalyticsSkillActivity`

  - `attributed_list_price: string or null`

    List-price (rate-card) value of the member requests attributed to this skill, as a decimal string in the minor unit of `currency` (cents for USD), from Claude Code, Cowork, and Office Agent request-level attribution — the value of requests that involved the skill, not the skill's incremental cost. Unlike `estimated_overage_spend` this reflects usage value regardless of how it was funded — seat-covered usage counts — but it is undiscounted and does not tie to billed spend or the organization's spend reporting. claude.ai chat usage carries no request-level attribution and contributes nothing: the field is null on `chat` product rows and on `office_agent` product cuts dated before 2026-06-18 (the Office Agent attribution data-start), and on ungrouped rows it covers the Claude Code + Cowork + Office Agent share only (null when no attributable usage exists). Also null under the same conditions as `estimated_overage_spend` (spend reporting not enabled for this organization, `office_agent` product cuts before the 2026-06-18 data-start). "0" means attributable usage existed but none was attributed to this skill. Addable across days: date-range rollup mode returns the window's sum. On `group_by[]` and `filter[]` shapes both amounts can total below the ungrouped value for the same skill over the same date or range: spend attributed to a member–skill pair with no counted usage on that day is excluded from those cuts.

  - `chat_metrics: AnalyticsSkillChatMetrics`

    Claude.ai activity metrics for a single skill on a given day.

    - `distinct_conversation_skill_used_count: number or null`

      Number of distinct conversations in which the skill was used. A skill counts as used only when it is explicitly activated — the model (or the user, via the skill's slash command) invokes it, reading its instructions into context as part of that activation. Skills that are merely installed or listed as available, or whose content reaches the context without an activation (preloaded, hook-injected, or read as a plain file), are not counted. Approximate (typical error <2%) in date-range mode. Null on aggregated rows where a distinct count cannot be computed.

  - `claude_code_metrics: AnalyticsSkillClaudeCodeMetrics`

    Claude Code activity metrics for a single skill on a given day.

    - `distinct_session_skill_used_count: number or null`

      Number of distinct Claude Code sessions in which the skill was used. A skill counts as used only when it is explicitly activated — the model (or the user, via the skill's slash command) invokes it, reading its instructions into context as part of that activation. Skills that are merely installed or listed as available, or whose content reaches the context without an activation (preloaded, hook-injected, or read as a plain file), are not counted. Approximate (typical error <2%) in date-range mode. Null on aggregated rows where a distinct count cannot be computed.

  - `cowork_metrics: AnalyticsSkillCoworkMetrics`

    Cowork activity metrics for a single skill on a given day.

    - `distinct_session_skill_used_count: number or null`

      Number of distinct Cowork sessions in which the skill was used. A skill counts as used only when it is explicitly activated — the model (or the user, via the skill's slash command) invokes it, reading its instructions into context as part of that activation. Skills that are merely installed or listed as available, or whose content reaches the context without an activation (preloaded, hook-injected, or read as a plain file), are not counted. Approximate (typical error <2%) in date-range mode. Null on aggregated rows where a distinct count cannot be computed.

  - `currency: string or null`

    Currency for this row's monetary fields (`estimated_overage_spend` and `attributed_list_price`), as an uppercase ISO-4217 code. Always "USD" when either amount is populated; null whenever both amounts are null.

  - `distinct_user_count: number`

    Number of distinct users who used the skill on the requested day, or, in date-range mode, over the requested window — recomputed as an exact distinct count over the window, never a sum of per-day values. A skill counts as used only when it is explicitly activated — the model (or the user, via the skill's slash command) invokes it, reading its instructions into context as part of that activation. Skills that are merely installed or listed as available, or whose content reaches the context without an activation (preloaded, hook-injected, or read as a plain file), are not counted.

  - `enable_count: number or null`

    Distinct accounts that enabled this skill on the requested day (claude.ai only — the skill analog of plugin `install_count`). The count is org-wide: null when enable reporting is not enabled for this organization, or when the request scopes to `user_id` / `rbac_group_id` / `product` via `group_by[]` or `filter[]` (an org-wide count would be misleading on per-cut rows). A distinct count, not an event count: summing across days double-counts members who enable the skill on more than one day, so it is also null in date-range rollup mode (`starting_date`/`ending_date`).

  - `estimated_overage_spend: string or null`

    Estimated overage spend attributed to this skill, as a decimal string in the minor unit of `currency` (cents for USD; "1250" is $12.50, fractional cents possible) — an allocation of each member's daily post-discount, pre-credit metered overage spend (the same cost basis as the organization's spend reporting and the Cost & Usage API, so per-skill figures are directly comparable; spend with no skill attribution — including any member-day without skill invocations — is not represented, so skill rows sum to at most those totals) across the skills the member used. Overage only: usage covered by included seat allowances bills nothing and allocates $0 here — see `attributed_list_price` for the funding-independent usage-value companion. Claude Code, Cowork, and Office Agent spend use request-level skill attribution; claude.ai chat spend is approximated proportionally to skill-invoking messages. An estimate, not a billing number — and the cost of the requests/messages that involved the skill, not the skill's incremental cost (the same request would still have cost something without the skill active). "0" means no overage spend was attributed; null when spend reporting is not enabled for this organization, on `office_agent` product cuts dated before 2026-06-18 (the Office Agent attribution data-start). Addable across days: date-range rollup mode (`starting_date`/`ending_date`) returns the window's sum. With `group_by[]=user_id` each row carries the user's own attributed spend. On `group_by[]` and `filter[]` shapes both amounts can total below the ungrouped value for the same skill over the same date or range: spend attributed to a member–skill pair with no counted usage on that day is excluded from those cuts.

  - `invocation_count: number or null`

    Total number of times this skill was invoked on the requested day (the skill analog of plugin `invocation_count`). Unlike `distinct_user_count` — which answers '\# of users' — this is the true '# of uses'. A skill counts as used only when it is explicitly activated — the model (or the user, via the skill's slash command) invokes it, reading its instructions into context as part of that activation. Skills that are merely installed or listed as available, or whose content reaches the context without an activation (preloaded, hook-injected, or read as a plain file), are not counted. Null when invocation reporting is not enabled for this organization. Sum across a date range for total uses in the window — date-range rollup mode (`starting_date`/`ending_date`) returns this sum directly.

  - `office_metrics: AnalyticsSkillOfficeMetrics`

    Office Agent activity metrics for a single skill on a given day, broken out by Office product.

    - `excel: AnalyticsSkillOfficeProductMetrics`

      Office Agent activity metrics for a single skill on a given day within one Office product.

      - `distinct_session_skill_used_count: number or null`

        Number of distinct Office Agent sessions in which the skill was used. A skill counts as used only when it is explicitly activated — the model (or the user, via the skill's slash command) invokes it, reading its instructions into context as part of that activation. Skills that are merely installed or listed as available, or whose content reaches the context without an activation (preloaded, hook-injected, or read as a plain file), are not counted. Approximate (typical error <2%) in date-range mode. Null on aggregated rows where a distinct count cannot be computed.

    - `outlook: AnalyticsSkillOfficeProductMetrics`

      Office Agent activity metrics for a single skill on a given day within one Office product.

    - `powerpoint: AnalyticsSkillOfficeProductMetrics`

      Office Agent activity metrics for a single skill on a given day within one Office product.

    - `word: AnalyticsSkillOfficeProductMetrics`

      Office Agent activity metrics for a single skill on a given day within one Office product.

  - `plugin_id: string or null`

    ID of the plugin that the skill came from, as the Plugins API returns it. Null if that isn't known, and for Anthropic's plugins.

  - `share_status: "organization" or "private" or "public" or null`

    Skill share status (claude.ai only): one of `private`, `organization`, or `public`. Null for skills used only in Claude Code or Office (no per-skill share-status concept) and when share-status reporting is not yet available for the organization. Filterable via `filter[]=share_status:{value}`.

    - `"organization"`

    - `"private"`

    - `"public"`

  - `skill_display_name: string or null`

    Human-readable display name for rows whose `skill_name` is an opaque skill id (user/organization skill types and plugin-delivered skills, whose user-defined names usage reports generally withhold). Organization-shared skills and skills delivered by the organization's own plugins (its plugin marketplaces and its library) resolve; plugin skill names are shown without their 'plugin:' prefix. The literal 'unknown' bucket row gets a fixed 'Unknown skill' label. For a member's own skill (private or personal-plugin) it is null, except when the skill's owner used it from Claude Code or Cowork in the requested period: then it shows the name that client reported at the time. Apart from that, the names of members' own skills are not disclosed to analytics-key holders. Also null for Anthropic-provided plugin skills (not resolved), for an organization skill or plugin whose name can no longer be found (for example, one since deleted), when `skill_name` is already a display name, or when display-name resolution is not enabled for this organization.

  - `skill_name: string`

    Name of the skill

  - `chat_cowork_unified_metrics: optional AnalyticsSkillChatCoworkUnifiedMetrics or null`

    Skill use recorded while members had Chat and Cowork unified (Cowork's features inside claude.ai chat) turned on, split into chat conversations and Cowork sessions. A count is null in date-range mode where it cannot be computed. Omitted from the response where Chat and Cowork unified is not available.

    - `chat: AnalyticsSkillChatCoworkUnifiedChatMetrics`

      A skill's use in chat conversations recorded while members had
      Chat and Cowork unified turned on.

      - `distinct_conversation_skill_used_count: number or null`

        Same measure as `chat_metrics.distinct_conversation_skill_used_count`, for activity recorded while members had Chat and Cowork unified turned on. Approximate (typical error <2%) in date-range mode. Null on aggregated rows where a distinct count cannot be computed.

    - `sessions: AnalyticsSkillChatCoworkUnifiedSessionsMetrics`

      A skill's use in Cowork sessions recorded while members had Chat
      and Cowork unified turned on.

      - `distinct_session_skill_used_count: number or null`

        Same measure as `cowork_metrics.distinct_session_skill_used_count`, for activity recorded while members had Chat and Cowork unified turned on. Approximate (typical error <2%) in date-range mode. Null on aggregated rows where a distinct count cannot be computed.

  - `product: optional string or null`

    Product that produced this row's activity: one of `chat`, `claude_code`, `cowork`, `office_agent`, or `chat_cowork_unified` (Chat and Cowork unified). These are the canonical Cost & Usage product names; an `office_agent` row's per-surface breakdown is in its `office_metrics`. On `/plugins` only `cowork`, `claude_code` and `chat_cowork_unified` occur (the only surfaces with plugin attribution); on `/artifacts` only `chat`, `claude_code`, `cowork` and `chat_cowork_unified` occur (the surfaces that create artifacts); `/apps/chat/projects` does not support the product dimension (a `product` entry in `group_by[]` or `filter[]` there is rejected). Present only when the request grouped by `product`.

  - `rbac_group_id: optional string or null`

    Tagged RBAC group identifier (`rbac_group_...`), matching the spend-limits API spelling. Present only when the request grouped by `rbac_group_id`.

  - `rbac_group_name: optional string or null`

    Resolved RBAC group display name, alongside `rbac_group_id` when name resolution is available. Null if the group has been deleted or its name could not be resolved; `rbac_group_id` remains the stable key.

  - `user_id: optional string or null`

    Tagged user identifier (e.g. `user_...`). Present only when the request grouped by `user_id`.

- `next_page: string or null`

  Opaque cursor for the next page, or null if no more results

### Example

```bash
curl https://api.anthropic.com/v1/organizations/analytics/skills \
    -H 'anthropic-version: 2026-10-21' \
    -H "Authorization: Bearer $ANTHROPIC_API_KEY"
```

#### Response (200)

```json
{
  "data": [
    {
      "attributed_list_price": "attributed_list_price",
      "chat_metrics": {
        "distinct_conversation_skill_used_count": 0
      },
      "claude_code_metrics": {
        "distinct_session_skill_used_count": 0
      },
      "cowork_metrics": {
        "distinct_session_skill_used_count": 0
      },
      "currency": "currency",
      "distinct_user_count": 0,
      "enable_count": 0,
      "estimated_overage_spend": "estimated_overage_spend",
      "invocation_count": 0,
      "office_metrics": {
        "excel": {
          "distinct_session_skill_used_count": 0
        },
        "outlook": {
          "distinct_session_skill_used_count": 0
        },
        "powerpoint": {
          "distinct_session_skill_used_count": 0
        },
        "word": {
          "distinct_session_skill_used_count": 0
        }
      },
      "plugin_id": "plugin_id",
      "share_status": "organization",
      "skill_display_name": "skill_display_name",
      "skill_name": "skill_name",
      "chat_cowork_unified_metrics": {
        "chat": {
          "distinct_conversation_skill_used_count": 0
        },
        "sessions": {
          "distinct_session_skill_used_count": 0
        }
      },
      "product": "product",
      "rbac_group_id": "rbac_group_id",
      "rbac_group_name": "rbac_group_name",
      "user_id": "user_id"
    }
  ],
  "next_page": "next_page"
}
```