---
title: Spend Limits
url: https://platform.claude.com/docs/en/api/organization/spend_limits
---

# Spend Limits

## Domain types

### Spend Limit

- `SpendLimit object`

  A configured spend limit: a cap on metered spend for one scope and period.

  - `type: "spend_limit"`

    Object type. Always `spend_limit`.

    default: spend_limit

  - `id: string`

    Unique tagged ID of the spend limit (`spl_...`).

  - `amount: string or null`

    Limit amount as a non-negative integer decimal string in the minor unit of `currency` (cents for USD): "50000" is $500.00. `null` means no numeric cap is configured at this scope — see the effective report for whether a limit applies.

  - `auto_raise: SpendLimitAutoRaise or null`

    Read-only. The automatic raise on this limit, or `null` if it has none. Only a Claude Enterprise member's per-user limit can have one. The raise is set when the member's spend-limit increase request is approved automatically, and Anthropic reverts the limit some time after the raise's `expires_at`. Setting the limit to a different amount before the revert, through this API or in claude.ai, ends the raise for good: this field becomes `null` and the limit is not reverted, even if a later write sets the raised amount again. Setting the same amount leaves the raise in place, and the limit still reverts. A later period's automatic approval can start a new raise on the same limit.

    - `expires_at: string`

      RFC 3339 datetime at which the raise expires: the start of the limit's next period. The limit keeps the raised amount until Anthropic reverts it some time later, so this can be in the past.

      format: date-time

    - `reverts_to: SpendLimitAutoRaiseRevertsTo`

      What the revert does: restore the member's earlier per-user amount, or remove this limit so an inherited one applies again.

      - `SpendLimitAutoRaiseRevertsToAmount object`

        The member had a per-user limit before the raise. The revert restores
        this amount.

        - `type: "amount"`

          Always `amount` for this variant.

          default: amount

        - `amount: string`

          The per-user limit the member had before the raise, as a non-negative integer decimal string in the minor unit of the limit's `currency`.

      - `SpendLimitAutoRaiseRevertsToInherited object`

        The member had no per-user limit for this period before the raise. The
        revert removes this limit, and any inherited limit applies again.

        - `type: "inherited"`

          Always `inherited` for this variant.

          default: inherited

    - `spend_limit_increase_request_id: string`

      Tagged ID (`slir_...`) of the spend-limit increase request whose automatic approval set this limit.

  - `created_at: string`

    RFC 3339 datetime at which the spend limit was created.

    format: date-time

  - `currency: string`

    ISO 4217 code of the organization's billing currency; the unit for `amount`.

  - `is_enabled: boolean`

    Read-only. `false` when extra usage is switched off for this organization (`organization` limit); `amount` is kept and applies again when it's switched back on. Always `true` for other limits.

  - `period: SpendLimitPeriod`

    Length of the window the limit resets over. `amount` caps spend within each period.

    - `"daily"`

    - `"monthly"`

    - `"weekly"`

  - `scope: SpendLimitUserScope or SpendLimitSeatTierScope or SpendLimitRBACGroupScope or 4 more`

    What the limit applies to. A tagged union on `type`; each variant carries the identifier for its scope.

    - `SpendLimitUserScope object`

      Scope selecting a single member of the organization.

      - `type: "user"`

        Scope type. Always `user` for this scope.

        default: user

      - `user_id: string`

        Tagged ID of the member the spend limit applies to.

    - `SpendLimitSeatTierScope object`

      - `type: "seat_tier"`

        default: seat_tier

      - `seat_tier: string`

    - `SpendLimitRBACGroupScope object`

      - `type: "rbac_group"`

        default: rbac_group

      - `rbac_group_id: string`

    - `SpendLimitOrganizationServiceScope object`

      - `type: "organization_service"`

        default: organization_service

      - `service: string`

    - `SpendLimitOrganizationScope object`

      - `type: "organization"`

        default: organization

    - `SpendLimitWorkspaceScope object`

      Scope selecting one workspace of a Claude Console organization.

      - `type: "workspace"`

        Scope type. Always `workspace` for this scope.

        default: workspace

      - `workspace_id: string`

        Tagged ID of the workspace the spend limit applies to.

    - `SpendLimitUsageTierScope object`

      Scope of the monthly spend cap Anthropic sets for a Claude Console
      organization from its usage tier, or a higher cap Anthropic granted the
      organization. Read-only; its `created_at` and `updated_at` are the
      organization's creation time, so `amount` can change while `updated_at` stays
      the same.

      - `type: "usage_tier"`

        Scope type. Always `usage_tier` for this scope.

        default: usage_tier

  - `updated_at: string`

    RFC 3339 datetime at which the spend limit was last modified.

    format: date-time

### Spend Limit Auto Raise

- `SpendLimitAutoRaise object`

  An automatic raise on a per-user limit, set when a member's spend-limit
  increase request was approved automatically. Anthropic reverts the limit
  some time after `expires_at`, unless it is set to a different amount
  first.

  - `expires_at: string`

    RFC 3339 datetime at which the raise expires: the start of the limit's next period. The limit keeps the raised amount until Anthropic reverts it some time later, so this can be in the past.

    format: date-time

  - `reverts_to: SpendLimitAutoRaiseRevertsTo`

    What the revert does: restore the member's earlier per-user amount, or remove this limit so an inherited one applies again.

    - `SpendLimitAutoRaiseRevertsToAmount object`

      The member had a per-user limit before the raise. The revert restores
      this amount.

      - `type: "amount"`

        Always `amount` for this variant.

        default: amount

      - `amount: string`

        The per-user limit the member had before the raise, as a non-negative integer decimal string in the minor unit of the limit's `currency`.

    - `SpendLimitAutoRaiseRevertsToInherited object`

      The member had no per-user limit for this period before the raise. The
      revert removes this limit, and any inherited limit applies again.

      - `type: "inherited"`

        Always `inherited` for this variant.

        default: inherited

  - `spend_limit_increase_request_id: string`

    Tagged ID (`slir_...`) of the spend-limit increase request whose automatic approval set this limit.

### Spend Limit Auto Raise Reverts To

- `SpendLimitAutoRaiseRevertsTo = SpendLimitAutoRaiseRevertsToAmount or SpendLimitAutoRaiseRevertsToInherited`

  What the revert does: restore the member's earlier per-user amount, or remove this limit so an inherited one applies again.

  - `SpendLimitAutoRaiseRevertsToAmount object`

    The member had a per-user limit before the raise. The revert restores
    this amount.

    - `type: "amount"`

      Always `amount` for this variant.

      default: amount

    - `amount: string`

      The per-user limit the member had before the raise, as a non-negative integer decimal string in the minor unit of the limit's `currency`.

  - `SpendLimitAutoRaiseRevertsToInherited object`

    The member had no per-user limit for this period before the raise. The
    revert removes this limit, and any inherited limit applies again.

    - `type: "inherited"`

      Always `inherited` for this variant.

      default: inherited

### Spend Limit Auto Raise Reverts To Amount

- `SpendLimitAutoRaiseRevertsToAmount object`

  The member had a per-user limit before the raise. The revert restores
  this amount.

  - `type: "amount"`

    Always `amount` for this variant.

    default: amount

  - `amount: string`

    The per-user limit the member had before the raise, as a non-negative integer decimal string in the minor unit of the limit's `currency`.

### Spend Limit Auto Raise Reverts To Inherited

- `SpendLimitAutoRaiseRevertsToInherited object`

  The member had no per-user limit for this period before the raise. The
  revert removes this limit, and any inherited limit applies again.

  - `type: "inherited"`

    Always `inherited` for this variant.

    default: inherited

### Spend Limit Organization Scope

- `SpendLimitOrganizationScope object`

  - `type: "organization"`

    default: organization

### Spend Limit Organization Service Scope

- `SpendLimitOrganizationServiceScope object`

  - `type: "organization_service"`

    default: organization_service

  - `service: string`

### Spend Limit Period

- `SpendLimitPeriod = "daily" or "monthly" or "weekly"`

  - `"daily"`

  - `"monthly"`

  - `"weekly"`

### Spend Limit RBAC Group Scope

- `SpendLimitRBACGroupScope object`

  - `type: "rbac_group"`

    default: rbac_group

  - `rbac_group_id: string`

### Spend Limit Scoped API Key Actor

- `SpendLimitScopedAPIKeyActor object`

  A scoped Admin API key acting on behalf of the organization.

  - `type: "scoped_api_key_actor"`

    default: scoped_api_key_actor

  - `scoped_api_key_id: string`

### Spend Limit Seat Tier Scope

- `SpendLimitSeatTierScope object`

  - `type: "seat_tier"`

    default: seat_tier

  - `seat_tier: string`

### Spend Limit Usage Tier Scope

- `SpendLimitUsageTierScope object`

  Scope of the monthly spend cap Anthropic sets for a Claude Console
  organization from its usage tier, or a higher cap Anthropic granted the
  organization. Read-only; its `created_at` and `updated_at` are the
  organization's creation time, so `amount` can change while `updated_at` stays
  the same.

  - `type: "usage_tier"`

    Scope type. Always `usage_tier` for this scope.

    default: usage_tier

### Spend Limit User Actor

- `SpendLimitUserActor object`

  A user within the organization. `name` and `email_address` are
  null when the underlying account is unavailable or has been deleted;
  `deleted` is true only for deleted accounts.

  - `type: "user_actor"`

    Actor type. Always `user_actor`.

    default: user_actor

  - `deleted: boolean`

    True only when the underlying account has been deleted.

    default: false

  - `email_address: string or null`

    The user's email address. Null when the account is unavailable or has been deleted.

  - `name: string or null`

    The user's current display name. Null when the account is unavailable, has been deleted, or has no name set.

  - `user_id: string`

    Tagged ID of the user.

### Spend Limit User Scope

- `SpendLimitUserScope object`

  Scope selecting a single member of the organization.

  - `type: "user"`

    Scope type. Always `user` for this scope.

    default: user

  - `user_id: string`

    Tagged ID of the member the spend limit applies to.

### Spend Limit Workspace Scope

- `SpendLimitWorkspaceScope object`

  Scope selecting one workspace of a Claude Console organization.

  - `type: "workspace"`

    Scope type. Always `workspace` for this scope.

    default: workspace

  - `workspace_id: string`

    Tagged ID of the workspace the spend limit applies to.

### Spend Summary

- `SpendSummary object`

  Per-member effective-limit report row (`GET /spend_limits/effective`).

  - `actor: SpendLimitUserActor or SpendLimitScopedAPIKeyActor`

    - `SpendLimitUserActor object`

      A user within the organization. `name` and `email_address` are
      null when the underlying account is unavailable or has been deleted;
      `deleted` is true only for deleted accounts.

      - `type: "user_actor"`

        Actor type. Always `user_actor`.

        default: user_actor

      - `deleted: boolean`

        True only when the underlying account has been deleted.

        default: false

      - `email_address: string or null`

        The user's email address. Null when the account is unavailable or has been deleted.

      - `name: string or null`

        The user's current display name. Null when the account is unavailable, has been deleted, or has no name set.

      - `user_id: string`

        Tagged ID of the user.

    - `SpendLimitScopedAPIKeyActor object`

      A scoped Admin API key acting on behalf of the organization.

      - `type: "scoped_api_key_actor"`

        default: scoped_api_key_actor

      - `scoped_api_key_id: string`

  - `amount: string or null`

    Effective limit amount as a non-negative integer decimal string in the minor unit of `currency` (cents for USD). `null` means no limit applies for this row's `period` — each period resolves independently, so another period may still cap this member.

  - `auto_raise: SpendLimitAutoRaise or null`

    The `auto_raise` of the limit that `spend_limit_id` identifies: `null` unless `source` is the member's own per-user limit (type `user`) and that limit has an automatic raise.

    - `expires_at: string`

      RFC 3339 datetime at which the raise expires: the start of the limit's next period. The limit keeps the raised amount until Anthropic reverts it some time later, so this can be in the past.

      format: date-time

    - `reverts_to: SpendLimitAutoRaiseRevertsTo`

      What the revert does: restore the member's earlier per-user amount, or remove this limit so an inherited one applies again.

      - `SpendLimitAutoRaiseRevertsToAmount object`

        The member had a per-user limit before the raise. The revert restores
        this amount.

        - `type: "amount"`

          Always `amount` for this variant.

          default: amount

        - `amount: string`

          The per-user limit the member had before the raise, as a non-negative integer decimal string in the minor unit of the limit's `currency`.

      - `SpendLimitAutoRaiseRevertsToInherited object`

        The member had no per-user limit for this period before the raise. The
        revert removes this limit, and any inherited limit applies again.

        - `type: "inherited"`

          Always `inherited` for this variant.

          default: inherited

    - `spend_limit_increase_request_id: string`

      Tagged ID (`slir_...`) of the spend-limit increase request whose automatic approval set this limit.

  - `currency: string`

    ISO 4217 code of the organization's billing currency; the unit for `amount` and `period_to_date_spend`.

  - `period: SpendLimitPeriod`

    Period this row's effective limit and spend are reported for.

    - `"daily"`

    - `"monthly"`

    - `"weekly"`

  - `period_to_date_spend: string`

    The member's spend so far in the current period, as a non-negative decimal string in the minor unit of `currency` (cents for USD). May carry fractional minor units up to three decimal places (e.g. `"12050.5"`) — metered usage is not rounded to whole cents. Reads as `"0"` when the spend reading is temporarily unavailable.

  - `scope: SpendLimitUserScope or SpendLimitSeatTierScope or SpendLimitRBACGroupScope or 4 more`

    - `SpendLimitUserScope object`

      Scope selecting a single member of the organization.

      - `type: "user"`

        Scope type. Always `user` for this scope.

        default: user

      - `user_id: string`

        Tagged ID of the member the spend limit applies to.

    - `SpendLimitSeatTierScope object`

      - `type: "seat_tier"`

        default: seat_tier

      - `seat_tier: string`

    - `SpendLimitRBACGroupScope object`

      - `type: "rbac_group"`

        default: rbac_group

      - `rbac_group_id: string`

    - `SpendLimitOrganizationServiceScope object`

      - `type: "organization_service"`

        default: organization_service

      - `service: string`

    - `SpendLimitOrganizationScope object`

      - `type: "organization"`

        default: organization

    - `SpendLimitWorkspaceScope object`

      Scope selecting one workspace of a Claude Console organization.

      - `type: "workspace"`

        Scope type. Always `workspace` for this scope.

        default: workspace

      - `workspace_id: string`

        Tagged ID of the workspace the spend limit applies to.

    - `SpendLimitUsageTierScope object`

      Scope of the monthly spend cap Anthropic sets for a Claude Console
      organization from its usage tier, or a higher cap Anthropic granted the
      organization. Read-only; its `created_at` and `updated_at` are the
      organization's creation time, so `amount` can change while `updated_at` stays
      the same.

      - `type: "usage_tier"`

        Scope type. Always `usage_tier` for this scope.

        default: usage_tier

  - `source: SpendLimitUserScope or SpendLimitSeatTierScope or SpendLimitRBACGroupScope or 4 more`

    - `SpendLimitUserScope object`

      Scope selecting a single member of the organization.

    - `SpendLimitSeatTierScope object`

    - `SpendLimitRBACGroupScope object`

    - `SpendLimitOrganizationServiceScope object`

    - `SpendLimitOrganizationScope object`

    - `SpendLimitWorkspaceScope object`

      Scope selecting one workspace of a Claude Console organization.

    - `SpendLimitUsageTierScope object`

      Scope of the monthly spend cap Anthropic sets for a Claude Console
      organization from its usage tier, or a higher cap Anthropic granted the
      organization. Read-only; its `created_at` and `updated_at` are the
      organization's creation time, so `amount` can change while `updated_at` stays
      the same.

  - `spend_limit_id: string`

## Spend Limits › Effective

### List Effective Spend Limits

**GET** `/v1/organizations/spend_limits/effective`

List each member's effective spend limit and period-to-date spend.

Returns one row per (member, period) the member resolves a spend limit
for, with the `source` scope the spend limit was inherited from.
Paginates by member, so a member's periods never split across pages.
Supported for Claude Enterprise organizations only, not for Claude Console
organizations.

#### Query parameters

- `limit: optional number`

  Maximum number of members per page. A member's period rows never split across pages, so a page may carry more rows than this. Defaults to `20`.

  default: 20, minimum: 1, maximum: 1000

- `page: optional string`

  Opaque cursor from a previous response's `next_page` field.

- `"period[]": optional array of SpendLimitPeriod`

  Restrict the report to these limit periods. Omit to return one row per period each member resolves a spend limit for.

  maxItems: 3

  - `"daily"`

  - `"monthly"`

  - `"weekly"`

- `"user_ids[]": optional array of string`

  Restrict the report to these members, by tagged user ID (`user_...`). At most 100 entries.

  maxItems: 100

#### Headers

- `"anthropic-version": optional string`

  The version of the Claude API you want to use.

  Read more about versioning and our version history [here](https://platform.claude.com/docs/en/api/versioning?sdk=http).

#### Returns

- `data: array of SpendSummary`

  - `actor: SpendLimitUserActor or SpendLimitScopedAPIKeyActor`

    - `SpendLimitUserActor object`

      A user within the organization. `name` and `email_address` are
      null when the underlying account is unavailable or has been deleted;
      `deleted` is true only for deleted accounts.

      - `type: "user_actor"`

        Actor type. Always `user_actor`.

        default: user_actor

      - `deleted: boolean`

        True only when the underlying account has been deleted.

        default: false

      - `email_address: string or null`

        The user's email address. Null when the account is unavailable or has been deleted.

      - `name: string or null`

        The user's current display name. Null when the account is unavailable, has been deleted, or has no name set.

      - `user_id: string`

        Tagged ID of the user.

    - `SpendLimitScopedAPIKeyActor object`

      A scoped Admin API key acting on behalf of the organization.

      - `type: "scoped_api_key_actor"`

        default: scoped_api_key_actor

      - `scoped_api_key_id: string`

  - `amount: string or null`

    Effective limit amount as a non-negative integer decimal string in the minor unit of `currency` (cents for USD). `null` means no limit applies for this row's `period` — each period resolves independently, so another period may still cap this member.

  - `auto_raise: SpendLimitAutoRaise or null`

    The `auto_raise` of the limit that `spend_limit_id` identifies: `null` unless `source` is the member's own per-user limit (type `user`) and that limit has an automatic raise.

    - `expires_at: string`

      RFC 3339 datetime at which the raise expires: the start of the limit's next period. The limit keeps the raised amount until Anthropic reverts it some time later, so this can be in the past.

      format: date-time

    - `reverts_to: SpendLimitAutoRaiseRevertsTo`

      What the revert does: restore the member's earlier per-user amount, or remove this limit so an inherited one applies again.

      - `SpendLimitAutoRaiseRevertsToAmount object`

        The member had a per-user limit before the raise. The revert restores
        this amount.

        - `type: "amount"`

          Always `amount` for this variant.

          default: amount

        - `amount: string`

          The per-user limit the member had before the raise, as a non-negative integer decimal string in the minor unit of the limit's `currency`.

      - `SpendLimitAutoRaiseRevertsToInherited object`

        The member had no per-user limit for this period before the raise. The
        revert removes this limit, and any inherited limit applies again.

        - `type: "inherited"`

          Always `inherited` for this variant.

          default: inherited

    - `spend_limit_increase_request_id: string`

      Tagged ID (`slir_...`) of the spend-limit increase request whose automatic approval set this limit.

  - `currency: string`

    ISO 4217 code of the organization's billing currency; the unit for `amount` and `period_to_date_spend`.

  - `period: SpendLimitPeriod`

    Period this row's effective limit and spend are reported for.

    - `"daily"`

    - `"monthly"`

    - `"weekly"`

  - `period_to_date_spend: string`

    The member's spend so far in the current period, as a non-negative decimal string in the minor unit of `currency` (cents for USD). May carry fractional minor units up to three decimal places (e.g. `"12050.5"`) — metered usage is not rounded to whole cents. Reads as `"0"` when the spend reading is temporarily unavailable.

  - `scope: SpendLimitUserScope or SpendLimitSeatTierScope or SpendLimitRBACGroupScope or 4 more`

    - `SpendLimitUserScope object`

      Scope selecting a single member of the organization.

      - `type: "user"`

        Scope type. Always `user` for this scope.

        default: user

      - `user_id: string`

        Tagged ID of the member the spend limit applies to.

    - `SpendLimitSeatTierScope object`

      - `type: "seat_tier"`

        default: seat_tier

      - `seat_tier: string`

    - `SpendLimitRBACGroupScope object`

      - `type: "rbac_group"`

        default: rbac_group

      - `rbac_group_id: string`

    - `SpendLimitOrganizationServiceScope object`

      - `type: "organization_service"`

        default: organization_service

      - `service: string`

    - `SpendLimitOrganizationScope object`

      - `type: "organization"`

        default: organization

    - `SpendLimitWorkspaceScope object`

      Scope selecting one workspace of a Claude Console organization.

      - `type: "workspace"`

        Scope type. Always `workspace` for this scope.

        default: workspace

      - `workspace_id: string`

        Tagged ID of the workspace the spend limit applies to.

    - `SpendLimitUsageTierScope object`

      Scope of the monthly spend cap Anthropic sets for a Claude Console
      organization from its usage tier, or a higher cap Anthropic granted the
      organization. Read-only; its `created_at` and `updated_at` are the
      organization's creation time, so `amount` can change while `updated_at` stays
      the same.

      - `type: "usage_tier"`

        Scope type. Always `usage_tier` for this scope.

        default: usage_tier

  - `source: SpendLimitUserScope or SpendLimitSeatTierScope or SpendLimitRBACGroupScope or 4 more`

    - `SpendLimitUserScope object`

      Scope selecting a single member of the organization.

    - `SpendLimitSeatTierScope object`

    - `SpendLimitRBACGroupScope object`

    - `SpendLimitOrganizationServiceScope object`

    - `SpendLimitOrganizationScope object`

    - `SpendLimitWorkspaceScope object`

      Scope selecting one workspace of a Claude Console organization.

    - `SpendLimitUsageTierScope object`

      Scope of the monthly spend cap Anthropic sets for a Claude Console
      organization from its usage tier, or a higher cap Anthropic granted the
      organization. Read-only; its `created_at` and `updated_at` are the
      organization's creation time, so `amount` can change while `updated_at` stays
      the same.

  - `spend_limit_id: string`

- `next_page: string or null`

#### Errors

Any method can also return the general [HTTP errors](https://platform.claude.com/docs/en/api/errors?sdk=http).

Each code below is the value of `error.details.error_code` in the response body.

- `organization_type_not_supported` (HTTP status 400)

  The endpoint does not support the organization's type. Each endpoint's description says which organization types it supports.

#### Example

```bash
curl https://api.anthropic.com/v1/organizations/spend_limits/effective \
    -H 'anthropic-version: 2026-10-21' \
    -H "Authorization: Bearer $ANTHROPIC_API_KEY"
```

##### Response (200)

```json
{
  "data": [
    {
      "actor": {
        "deleted": true,
        "email_address": "email_address",
        "name": "name",
        "type": "user_actor",
        "user_id": "user_01WxYzAbCdEfGhJkMnPqRsTu"
      },
      "amount": "50000",
      "auto_raise": {
        "expires_at": "2019-12-27T18:11:19.117Z",
        "reverts_to": {
          "amount": "50000",
          "type": "amount"
        },
        "spend_limit_increase_request_id": "spend_limit_increase_request_id"
      },
      "currency": "USD",
      "period": "daily",
      "period_to_date_spend": "12050.5",
      "scope": {
        "type": "user",
        "user_id": "user_01WxYzAbCdEfGhJkMnPqRsTu"
      },
      "source": {
        "type": "user",
        "user_id": "user_01WxYzAbCdEfGhJkMnPqRsTu"
      },
      "spend_limit_id": "spend_limit_id"
    }
  ],
  "next_page": "next_page"
}
```

## Spend Limits › Increase Requests

### List Spend Limit Increase Requests

**GET** `/v1/organizations/spend_limit_increase_requests`

List spend limit increase requests, most recent first.

Pending requests include a live `spend_summary` for the requester.
Requests whose requester is no longer a member are excluded.

#### Query parameters

- `"actor_ids[]": optional array of string`

  Filter by requester, as `user_...` tagged IDs.

- `limit: optional number`

  default: 20, minimum: 1, maximum: 1000

- `page: optional string`

  Opaque cursor from a previous response's `next_page`.

- `"status[]": optional array of SpendLimitIncreaseRequestStatus`

  Filter by status. Omit to return all.

  - `"approved"`

  - `"denied"`

  - `"pending"`

#### Headers

- `"anthropic-version": optional string`

  The version of the Claude API you want to use.

  Read more about versioning and our version history [here](https://platform.claude.com/docs/en/api/versioning?sdk=http).

#### Returns

- `data: array of SpendLimitIncreaseRequest`

  - `type: "spend_limit_increase_request"`

    default: spend_limit_increase_request

  - `id: string`

  - `actor: SpendLimitIncreaseRequestActor`

    Who submitted the increase request.

    - `SpendLimitUserActor object`

      A user within the organization. `name` and `email_address` are
      null when the underlying account is unavailable or has been deleted;
      `deleted` is true only for deleted accounts.

      - `type: "user_actor"`

        Actor type. Always `user_actor`.

        default: user_actor

      - `deleted: boolean`

        True only when the underlying account has been deleted.

        default: false

      - `email_address: string or null`

        The user's email address. Null when the account is unavailable or has been deleted.

      - `name: string or null`

        The user's current display name. Null when the account is unavailable, has been deleted, or has no name set.

      - `user_id: string`

        Tagged ID of the user.

    - `SpendLimitScopedAPIKeyActor object`

      A scoped Admin API key acting on behalf of the organization.

      - `type: "scoped_api_key_actor"`

        default: scoped_api_key_actor

      - `scoped_api_key_id: string`

  - `created_at: string`

    format: date-time

  - `period: SpendLimitPeriod`

    - `"daily"`

    - `"monthly"`

    - `"weekly"`

  - `resolution: SpendLimitIncreaseRequestResolution or null`

    How the request was resolved, or `null` while it is pending.

    - `SpendLimitIncreaseRequestDecisionResolution object`

      The request was resolved in some way other than automatic approval: an
      approve or deny call to this API, an admin's action in claude.ai, or an
      action by Anthropic.

      - `type: "decision"`

        Always `decision` for this variant.

        default: decision

    - `SpendLimitIncreaseRequestAutoApprovalResolution object`

      The request was approved automatically under the organization's
      auto-approval setting. The member's per-user limit for the request's
      `period` was raised by a fixed amount for the rest of that period. While
      the raise is in place, that limit's `auto_raise` field says when it
      expires.

      - `type: "auto_approval"`

        Always `auto_approval` for this variant.

        default: auto_approval

      - `amount: string`

        The per-user limit the approval set, as a non-negative integer decimal string in the minor unit of `currency`.

      - `currency: string`

        ISO 4217 code of the currency of `amount` and `increase_amount`.

      - `increase_amount: string`

        What the approval added to the limit that stopped the member, as a non-negative integer decimal string in the minor unit of `currency`.

  - `resolved_at: string or null`

    format: date-time

  - `resolved_by: SpendLimitIncreaseRequestResolvedBy or null`

    Who approved or denied the increase request.

    - `SpendLimitUserActor object`

      A user within the organization. `name` and `email_address` are
      null when the underlying account is unavailable or has been deleted;
      `deleted` is true only for deleted accounts.

    - `SpendLimitScopedAPIKeyActor object`

      A scoped Admin API key acting on behalf of the organization.

  - `spend_summary: SpendSummary or null`

    Per-member effective-limit report row (`GET /spend_limits/effective`).

    - `actor: SpendLimitUserActor or SpendLimitScopedAPIKeyActor`

      - `SpendLimitUserActor object`

        A user within the organization. `name` and `email_address` are
        null when the underlying account is unavailable or has been deleted;
        `deleted` is true only for deleted accounts.

      - `SpendLimitScopedAPIKeyActor object`

        A scoped Admin API key acting on behalf of the organization.

    - `amount: string or null`

      Effective limit amount as a non-negative integer decimal string in the minor unit of `currency` (cents for USD). `null` means no limit applies for this row's `period` — each period resolves independently, so another period may still cap this member.

    - `auto_raise: SpendLimitAutoRaise or null`

      The `auto_raise` of the limit that `spend_limit_id` identifies: `null` unless `source` is the member's own per-user limit (type `user`) and that limit has an automatic raise.

      - `expires_at: string`

        RFC 3339 datetime at which the raise expires: the start of the limit's next period. The limit keeps the raised amount until Anthropic reverts it some time later, so this can be in the past.

        format: date-time

      - `reverts_to: SpendLimitAutoRaiseRevertsTo`

        What the revert does: restore the member's earlier per-user amount, or remove this limit so an inherited one applies again.

        - `SpendLimitAutoRaiseRevertsToAmount object`

          The member had a per-user limit before the raise. The revert restores
          this amount.

          - `type: "amount"`

            Always `amount` for this variant.

            default: amount

          - `amount: string`

            The per-user limit the member had before the raise, as a non-negative integer decimal string in the minor unit of the limit's `currency`.

        - `SpendLimitAutoRaiseRevertsToInherited object`

          The member had no per-user limit for this period before the raise. The
          revert removes this limit, and any inherited limit applies again.

          - `type: "inherited"`

            Always `inherited` for this variant.

            default: inherited

      - `spend_limit_increase_request_id: string`

        Tagged ID (`slir_...`) of the spend-limit increase request whose automatic approval set this limit.

    - `currency: string`

      ISO 4217 code of the organization's billing currency; the unit for `amount` and `period_to_date_spend`.

    - `period: SpendLimitPeriod`

      Period this row's effective limit and spend are reported for.

    - `period_to_date_spend: string`

      The member's spend so far in the current period, as a non-negative decimal string in the minor unit of `currency` (cents for USD). May carry fractional minor units up to three decimal places (e.g. `"12050.5"`) — metered usage is not rounded to whole cents. Reads as `"0"` when the spend reading is temporarily unavailable.

    - `scope: SpendLimitUserScope or SpendLimitSeatTierScope or SpendLimitRBACGroupScope or 4 more`

      - `SpendLimitUserScope object`

        Scope selecting a single member of the organization.

        - `type: "user"`

          Scope type. Always `user` for this scope.

          default: user

        - `user_id: string`

          Tagged ID of the member the spend limit applies to.

      - `SpendLimitSeatTierScope object`

        - `type: "seat_tier"`

          default: seat_tier

        - `seat_tier: string`

      - `SpendLimitRBACGroupScope object`

        - `type: "rbac_group"`

          default: rbac_group

        - `rbac_group_id: string`

      - `SpendLimitOrganizationServiceScope object`

        - `type: "organization_service"`

          default: organization_service

        - `service: string`

      - `SpendLimitOrganizationScope object`

        - `type: "organization"`

          default: organization

      - `SpendLimitWorkspaceScope object`

        Scope selecting one workspace of a Claude Console organization.

        - `type: "workspace"`

          Scope type. Always `workspace` for this scope.

          default: workspace

        - `workspace_id: string`

          Tagged ID of the workspace the spend limit applies to.

      - `SpendLimitUsageTierScope object`

        Scope of the monthly spend cap Anthropic sets for a Claude Console
        organization from its usage tier, or a higher cap Anthropic granted the
        organization. Read-only; its `created_at` and `updated_at` are the
        organization's creation time, so `amount` can change while `updated_at` stays
        the same.

        - `type: "usage_tier"`

          Scope type. Always `usage_tier` for this scope.

          default: usage_tier

    - `source: SpendLimitUserScope or SpendLimitSeatTierScope or SpendLimitRBACGroupScope or 4 more`

      - `SpendLimitUserScope object`

        Scope selecting a single member of the organization.

      - `SpendLimitSeatTierScope object`

      - `SpendLimitRBACGroupScope object`

      - `SpendLimitOrganizationServiceScope object`

      - `SpendLimitOrganizationScope object`

      - `SpendLimitWorkspaceScope object`

        Scope selecting one workspace of a Claude Console organization.

      - `SpendLimitUsageTierScope object`

        Scope of the monthly spend cap Anthropic sets for a Claude Console
        organization from its usage tier, or a higher cap Anthropic granted the
        organization. Read-only; its `created_at` and `updated_at` are the
        organization's creation time, so `amount` can change while `updated_at` stays
        the same.

    - `spend_limit_id: string`

  - `status: SpendLimitIncreaseRequestStatus`

    - `"approved"`

    - `"denied"`

    - `"pending"`

- `next_page: string or null`

#### Example

```bash
curl https://api.anthropic.com/v1/organizations/spend_limit_increase_requests \
    -H 'anthropic-version: 2026-10-21' \
    -H "Authorization: Bearer $ANTHROPIC_API_KEY"
```

##### Response (200)

```json
{
  "data": [
    {
      "id": "id",
      "actor": {
        "deleted": true,
        "email_address": "email_address",
        "name": "name",
        "type": "user_actor",
        "user_id": "user_01WxYzAbCdEfGhJkMnPqRsTu"
      },
      "created_at": "2019-12-27T18:11:19.117Z",
      "period": "daily",
      "resolution": {
        "type": "decision"
      },
      "resolved_at": "2019-12-27T18:11:19.117Z",
      "resolved_by": {
        "deleted": true,
        "email_address": "email_address",
        "name": "name",
        "type": "user_actor",
        "user_id": "user_01WxYzAbCdEfGhJkMnPqRsTu"
      },
      "spend_summary": {
        "actor": {
          "deleted": true,
          "email_address": "email_address",
          "name": "name",
          "type": "user_actor",
          "user_id": "user_01WxYzAbCdEfGhJkMnPqRsTu"
        },
        "amount": "50000",
        "auto_raise": {
          "expires_at": "2019-12-27T18:11:19.117Z",
          "reverts_to": {
            "amount": "50000",
            "type": "amount"
          },
          "spend_limit_increase_request_id": "spend_limit_increase_request_id"
        },
        "currency": "USD",
        "period": "daily",
        "period_to_date_spend": "12050.5",
        "scope": {
          "type": "user",
          "user_id": "user_01WxYzAbCdEfGhJkMnPqRsTu"
        },
        "source": {
          "type": "user",
          "user_id": "user_01WxYzAbCdEfGhJkMnPqRsTu"
        },
        "spend_limit_id": "spend_limit_id"
      },
      "status": "approved",
      "type": "spend_limit_increase_request"
    }
  ],
  "next_page": "next_page"
}
```

### Get Spend Limit Increase Request

**GET** `/v1/organizations/spend_limit_increase_requests/{spend_limit_increase_request_id}`

Retrieve a spend limit increase request.

While `pending`, the response includes a live `spend_summary` for the
requester at the request's period.

#### Path parameters

- `spend_limit_increase_request_id: string`

  ID of the spend limit increase request.

#### Headers

- `"anthropic-version": optional string`

  The version of the Claude API you want to use.

  Read more about versioning and our version history [here](https://platform.claude.com/docs/en/api/versioning?sdk=http).

#### Returns

- `SpendLimitIncreaseRequest object`

  - `type: "spend_limit_increase_request"`

    default: spend_limit_increase_request

  - `id: string`

  - `actor: SpendLimitIncreaseRequestActor`

    Who submitted the increase request.

    - `SpendLimitUserActor object`

      A user within the organization. `name` and `email_address` are
      null when the underlying account is unavailable or has been deleted;
      `deleted` is true only for deleted accounts.

      - `type: "user_actor"`

        Actor type. Always `user_actor`.

        default: user_actor

      - `deleted: boolean`

        True only when the underlying account has been deleted.

        default: false

      - `email_address: string or null`

        The user's email address. Null when the account is unavailable or has been deleted.

      - `name: string or null`

        The user's current display name. Null when the account is unavailable, has been deleted, or has no name set.

      - `user_id: string`

        Tagged ID of the user.

    - `SpendLimitScopedAPIKeyActor object`

      A scoped Admin API key acting on behalf of the organization.

      - `type: "scoped_api_key_actor"`

        default: scoped_api_key_actor

      - `scoped_api_key_id: string`

  - `created_at: string`

    format: date-time

  - `period: SpendLimitPeriod`

    - `"daily"`

    - `"monthly"`

    - `"weekly"`

  - `resolution: SpendLimitIncreaseRequestResolution or null`

    How the request was resolved, or `null` while it is pending.

    - `SpendLimitIncreaseRequestDecisionResolution object`

      The request was resolved in some way other than automatic approval: an
      approve or deny call to this API, an admin's action in claude.ai, or an
      action by Anthropic.

      - `type: "decision"`

        Always `decision` for this variant.

        default: decision

    - `SpendLimitIncreaseRequestAutoApprovalResolution object`

      The request was approved automatically under the organization's
      auto-approval setting. The member's per-user limit for the request's
      `period` was raised by a fixed amount for the rest of that period. While
      the raise is in place, that limit's `auto_raise` field says when it
      expires.

      - `type: "auto_approval"`

        Always `auto_approval` for this variant.

        default: auto_approval

      - `amount: string`

        The per-user limit the approval set, as a non-negative integer decimal string in the minor unit of `currency`.

      - `currency: string`

        ISO 4217 code of the currency of `amount` and `increase_amount`.

      - `increase_amount: string`

        What the approval added to the limit that stopped the member, as a non-negative integer decimal string in the minor unit of `currency`.

  - `resolved_at: string or null`

    format: date-time

  - `resolved_by: SpendLimitIncreaseRequestResolvedBy or null`

    Who approved or denied the increase request.

    - `SpendLimitUserActor object`

      A user within the organization. `name` and `email_address` are
      null when the underlying account is unavailable or has been deleted;
      `deleted` is true only for deleted accounts.

    - `SpendLimitScopedAPIKeyActor object`

      A scoped Admin API key acting on behalf of the organization.

  - `spend_summary: SpendSummary or null`

    Per-member effective-limit report row (`GET /spend_limits/effective`).

    - `actor: SpendLimitUserActor or SpendLimitScopedAPIKeyActor`

      - `SpendLimitUserActor object`

        A user within the organization. `name` and `email_address` are
        null when the underlying account is unavailable or has been deleted;
        `deleted` is true only for deleted accounts.

      - `SpendLimitScopedAPIKeyActor object`

        A scoped Admin API key acting on behalf of the organization.

    - `amount: string or null`

      Effective limit amount as a non-negative integer decimal string in the minor unit of `currency` (cents for USD). `null` means no limit applies for this row's `period` — each period resolves independently, so another period may still cap this member.

    - `auto_raise: SpendLimitAutoRaise or null`

      The `auto_raise` of the limit that `spend_limit_id` identifies: `null` unless `source` is the member's own per-user limit (type `user`) and that limit has an automatic raise.

      - `expires_at: string`

        RFC 3339 datetime at which the raise expires: the start of the limit's next period. The limit keeps the raised amount until Anthropic reverts it some time later, so this can be in the past.

        format: date-time

      - `reverts_to: SpendLimitAutoRaiseRevertsTo`

        What the revert does: restore the member's earlier per-user amount, or remove this limit so an inherited one applies again.

        - `SpendLimitAutoRaiseRevertsToAmount object`

          The member had a per-user limit before the raise. The revert restores
          this amount.

          - `type: "amount"`

            Always `amount` for this variant.

            default: amount

          - `amount: string`

            The per-user limit the member had before the raise, as a non-negative integer decimal string in the minor unit of the limit's `currency`.

        - `SpendLimitAutoRaiseRevertsToInherited object`

          The member had no per-user limit for this period before the raise. The
          revert removes this limit, and any inherited limit applies again.

          - `type: "inherited"`

            Always `inherited` for this variant.

            default: inherited

      - `spend_limit_increase_request_id: string`

        Tagged ID (`slir_...`) of the spend-limit increase request whose automatic approval set this limit.

    - `currency: string`

      ISO 4217 code of the organization's billing currency; the unit for `amount` and `period_to_date_spend`.

    - `period: SpendLimitPeriod`

      Period this row's effective limit and spend are reported for.

    - `period_to_date_spend: string`

      The member's spend so far in the current period, as a non-negative decimal string in the minor unit of `currency` (cents for USD). May carry fractional minor units up to three decimal places (e.g. `"12050.5"`) — metered usage is not rounded to whole cents. Reads as `"0"` when the spend reading is temporarily unavailable.

    - `scope: SpendLimitUserScope or SpendLimitSeatTierScope or SpendLimitRBACGroupScope or 4 more`

      - `SpendLimitUserScope object`

        Scope selecting a single member of the organization.

        - `type: "user"`

          Scope type. Always `user` for this scope.

          default: user

        - `user_id: string`

          Tagged ID of the member the spend limit applies to.

      - `SpendLimitSeatTierScope object`

        - `type: "seat_tier"`

          default: seat_tier

        - `seat_tier: string`

      - `SpendLimitRBACGroupScope object`

        - `type: "rbac_group"`

          default: rbac_group

        - `rbac_group_id: string`

      - `SpendLimitOrganizationServiceScope object`

        - `type: "organization_service"`

          default: organization_service

        - `service: string`

      - `SpendLimitOrganizationScope object`

        - `type: "organization"`

          default: organization

      - `SpendLimitWorkspaceScope object`

        Scope selecting one workspace of a Claude Console organization.

        - `type: "workspace"`

          Scope type. Always `workspace` for this scope.

          default: workspace

        - `workspace_id: string`

          Tagged ID of the workspace the spend limit applies to.

      - `SpendLimitUsageTierScope object`

        Scope of the monthly spend cap Anthropic sets for a Claude Console
        organization from its usage tier, or a higher cap Anthropic granted the
        organization. Read-only; its `created_at` and `updated_at` are the
        organization's creation time, so `amount` can change while `updated_at` stays
        the same.

        - `type: "usage_tier"`

          Scope type. Always `usage_tier` for this scope.

          default: usage_tier

    - `source: SpendLimitUserScope or SpendLimitSeatTierScope or SpendLimitRBACGroupScope or 4 more`

      - `SpendLimitUserScope object`

        Scope selecting a single member of the organization.

      - `SpendLimitSeatTierScope object`

      - `SpendLimitRBACGroupScope object`

      - `SpendLimitOrganizationServiceScope object`

      - `SpendLimitOrganizationScope object`

      - `SpendLimitWorkspaceScope object`

        Scope selecting one workspace of a Claude Console organization.

      - `SpendLimitUsageTierScope object`

        Scope of the monthly spend cap Anthropic sets for a Claude Console
        organization from its usage tier, or a higher cap Anthropic granted the
        organization. Read-only; its `created_at` and `updated_at` are the
        organization's creation time, so `amount` can change while `updated_at` stays
        the same.

    - `spend_limit_id: string`

  - `status: SpendLimitIncreaseRequestStatus`

    - `"approved"`

    - `"denied"`

    - `"pending"`

#### Example

```bash
curl https://api.anthropic.com/v1/organizations/spend_limit_increase_requests/$SPEND_LIMIT_INCREASE_REQUEST_ID \
    -H 'anthropic-version: 2026-10-21' \
    -H "Authorization: Bearer $ANTHROPIC_API_KEY"
```

##### Response (200)

```json
{
  "id": "id",
  "actor": {
    "deleted": true,
    "email_address": "email_address",
    "name": "name",
    "type": "user_actor",
    "user_id": "user_01WxYzAbCdEfGhJkMnPqRsTu"
  },
  "created_at": "2019-12-27T18:11:19.117Z",
  "period": "daily",
  "resolution": {
    "type": "decision"
  },
  "resolved_at": "2019-12-27T18:11:19.117Z",
  "resolved_by": {
    "deleted": true,
    "email_address": "email_address",
    "name": "name",
    "type": "user_actor",
    "user_id": "user_01WxYzAbCdEfGhJkMnPqRsTu"
  },
  "spend_summary": {
    "actor": {
      "deleted": true,
      "email_address": "email_address",
      "name": "name",
      "type": "user_actor",
      "user_id": "user_01WxYzAbCdEfGhJkMnPqRsTu"
    },
    "amount": "50000",
    "auto_raise": {
      "expires_at": "2019-12-27T18:11:19.117Z",
      "reverts_to": {
        "amount": "50000",
        "type": "amount"
      },
      "spend_limit_increase_request_id": "spend_limit_increase_request_id"
    },
    "currency": "USD",
    "period": "daily",
    "period_to_date_spend": "12050.5",
    "scope": {
      "type": "user",
      "user_id": "user_01WxYzAbCdEfGhJkMnPqRsTu"
    },
    "source": {
      "type": "user",
      "user_id": "user_01WxYzAbCdEfGhJkMnPqRsTu"
    },
    "spend_limit_id": "spend_limit_id"
  },
  "status": "approved",
  "type": "spend_limit_increase_request"
}
```

### Approve Spend Limit Increase Request

**POST** `/v1/organizations/spend_limit_increase_requests/{spend_limit_increase_request_id}/approve`

Approve a pending spend limit increase request.

Writes a per-user spend limit at `amount` for the requester and
transitions the request to `approved`. `period` defaults to the period
the member was blocked on. Anthropic emails the requester unless
`suppress_notification` is set.

#### Path parameters

- `spend_limit_increase_request_id: string`

  ID of the spend limit increase request.

#### Headers

- `"anthropic-version": optional string`

  The version of the Claude API you want to use.

  Read more about versioning and our version history [here](https://platform.claude.com/docs/en/api/versioning?sdk=http).

#### Body parameters

- `amount: string`

  New per-user spend limit as a non-negative integer decimal string (minor units).

- `period: optional SpendLimitPeriod or null`

  - `"daily"`

  - `"monthly"`

  - `"weekly"`

- `suppress_notification: optional boolean`

#### Returns

- `type: "spend_limit_increase_request"`

  default: spend_limit_increase_request

- `id: string`

- `actor: SpendLimitIncreaseRequestActor`

  Who submitted the increase request.

  - `SpendLimitUserActor object`

    A user within the organization. `name` and `email_address` are
    null when the underlying account is unavailable or has been deleted;
    `deleted` is true only for deleted accounts.

    - `type: "user_actor"`

      Actor type. Always `user_actor`.

      default: user_actor

    - `deleted: boolean`

      True only when the underlying account has been deleted.

      default: false

    - `email_address: string or null`

      The user's email address. Null when the account is unavailable or has been deleted.

    - `name: string or null`

      The user's current display name. Null when the account is unavailable, has been deleted, or has no name set.

    - `user_id: string`

      Tagged ID of the user.

  - `SpendLimitScopedAPIKeyActor object`

    A scoped Admin API key acting on behalf of the organization.

    - `type: "scoped_api_key_actor"`

      default: scoped_api_key_actor

    - `scoped_api_key_id: string`

- `created_at: string`

  format: date-time

- `period: SpendLimitPeriod`

  - `"daily"`

  - `"monthly"`

  - `"weekly"`

- `resolution: SpendLimitIncreaseRequestResolution or null`

  How the request was resolved, or `null` while it is pending.

  - `SpendLimitIncreaseRequestDecisionResolution object`

    The request was resolved in some way other than automatic approval: an
    approve or deny call to this API, an admin's action in claude.ai, or an
    action by Anthropic.

    - `type: "decision"`

      Always `decision` for this variant.

      default: decision

  - `SpendLimitIncreaseRequestAutoApprovalResolution object`

    The request was approved automatically under the organization's
    auto-approval setting. The member's per-user limit for the request's
    `period` was raised by a fixed amount for the rest of that period. While
    the raise is in place, that limit's `auto_raise` field says when it
    expires.

    - `type: "auto_approval"`

      Always `auto_approval` for this variant.

      default: auto_approval

    - `amount: string`

      The per-user limit the approval set, as a non-negative integer decimal string in the minor unit of `currency`.

    - `currency: string`

      ISO 4217 code of the currency of `amount` and `increase_amount`.

    - `increase_amount: string`

      What the approval added to the limit that stopped the member, as a non-negative integer decimal string in the minor unit of `currency`.

- `resolved_at: string or null`

  format: date-time

- `resolved_by: SpendLimitIncreaseRequestResolvedBy or null`

  Who approved or denied the increase request.

  - `SpendLimitUserActor object`

    A user within the organization. `name` and `email_address` are
    null when the underlying account is unavailable or has been deleted;
    `deleted` is true only for deleted accounts.

  - `SpendLimitScopedAPIKeyActor object`

    A scoped Admin API key acting on behalf of the organization.

- `spend_limit: SpendLimit or null`

  A configured spend limit: a cap on metered spend for one scope and period.

  - `type: "spend_limit"`

    Object type. Always `spend_limit`.

    default: spend_limit

  - `id: string`

    Unique tagged ID of the spend limit (`spl_...`).

  - `amount: string or null`

    Limit amount as a non-negative integer decimal string in the minor unit of `currency` (cents for USD): "50000" is $500.00. `null` means no numeric cap is configured at this scope — see the effective report for whether a limit applies.

  - `auto_raise: SpendLimitAutoRaise or null`

    Read-only. The automatic raise on this limit, or `null` if it has none. Only a Claude Enterprise member's per-user limit can have one. The raise is set when the member's spend-limit increase request is approved automatically, and Anthropic reverts the limit some time after the raise's `expires_at`. Setting the limit to a different amount before the revert, through this API or in claude.ai, ends the raise for good: this field becomes `null` and the limit is not reverted, even if a later write sets the raised amount again. Setting the same amount leaves the raise in place, and the limit still reverts. A later period's automatic approval can start a new raise on the same limit.

    - `expires_at: string`

      RFC 3339 datetime at which the raise expires: the start of the limit's next period. The limit keeps the raised amount until Anthropic reverts it some time later, so this can be in the past.

      format: date-time

    - `reverts_to: SpendLimitAutoRaiseRevertsTo`

      What the revert does: restore the member's earlier per-user amount, or remove this limit so an inherited one applies again.

      - `SpendLimitAutoRaiseRevertsToAmount object`

        The member had a per-user limit before the raise. The revert restores
        this amount.

        - `type: "amount"`

          Always `amount` for this variant.

          default: amount

        - `amount: string`

          The per-user limit the member had before the raise, as a non-negative integer decimal string in the minor unit of the limit's `currency`.

      - `SpendLimitAutoRaiseRevertsToInherited object`

        The member had no per-user limit for this period before the raise. The
        revert removes this limit, and any inherited limit applies again.

        - `type: "inherited"`

          Always `inherited` for this variant.

          default: inherited

    - `spend_limit_increase_request_id: string`

      Tagged ID (`slir_...`) of the spend-limit increase request whose automatic approval set this limit.

  - `created_at: string`

    RFC 3339 datetime at which the spend limit was created.

    format: date-time

  - `currency: string`

    ISO 4217 code of the organization's billing currency; the unit for `amount`.

  - `is_enabled: boolean`

    Read-only. `false` when extra usage is switched off for this organization (`organization` limit); `amount` is kept and applies again when it's switched back on. Always `true` for other limits.

  - `period: SpendLimitPeriod`

    Length of the window the limit resets over. `amount` caps spend within each period.

  - `scope: SpendLimitUserScope or SpendLimitSeatTierScope or SpendLimitRBACGroupScope or 4 more`

    What the limit applies to. A tagged union on `type`; each variant carries the identifier for its scope.

    - `SpendLimitUserScope object`

      Scope selecting a single member of the organization.

      - `type: "user"`

        Scope type. Always `user` for this scope.

        default: user

      - `user_id: string`

        Tagged ID of the member the spend limit applies to.

    - `SpendLimitSeatTierScope object`

      - `type: "seat_tier"`

        default: seat_tier

      - `seat_tier: string`

    - `SpendLimitRBACGroupScope object`

      - `type: "rbac_group"`

        default: rbac_group

      - `rbac_group_id: string`

    - `SpendLimitOrganizationServiceScope object`

      - `type: "organization_service"`

        default: organization_service

      - `service: string`

    - `SpendLimitOrganizationScope object`

      - `type: "organization"`

        default: organization

    - `SpendLimitWorkspaceScope object`

      Scope selecting one workspace of a Claude Console organization.

      - `type: "workspace"`

        Scope type. Always `workspace` for this scope.

        default: workspace

      - `workspace_id: string`

        Tagged ID of the workspace the spend limit applies to.

    - `SpendLimitUsageTierScope object`

      Scope of the monthly spend cap Anthropic sets for a Claude Console
      organization from its usage tier, or a higher cap Anthropic granted the
      organization. Read-only; its `created_at` and `updated_at` are the
      organization's creation time, so `amount` can change while `updated_at` stays
      the same.

      - `type: "usage_tier"`

        Scope type. Always `usage_tier` for this scope.

        default: usage_tier

  - `updated_at: string`

    RFC 3339 datetime at which the spend limit was last modified.

    format: date-time

- `spend_summary: SpendSummary or null`

  Per-member effective-limit report row (`GET /spend_limits/effective`).

  - `actor: SpendLimitUserActor or SpendLimitScopedAPIKeyActor`

    - `SpendLimitUserActor object`

      A user within the organization. `name` and `email_address` are
      null when the underlying account is unavailable or has been deleted;
      `deleted` is true only for deleted accounts.

    - `SpendLimitScopedAPIKeyActor object`

      A scoped Admin API key acting on behalf of the organization.

  - `amount: string or null`

    Effective limit amount as a non-negative integer decimal string in the minor unit of `currency` (cents for USD). `null` means no limit applies for this row's `period` — each period resolves independently, so another period may still cap this member.

  - `auto_raise: SpendLimitAutoRaise or null`

    The `auto_raise` of the limit that `spend_limit_id` identifies: `null` unless `source` is the member's own per-user limit (type `user`) and that limit has an automatic raise.

  - `currency: string`

    ISO 4217 code of the organization's billing currency; the unit for `amount` and `period_to_date_spend`.

  - `period: SpendLimitPeriod`

    Period this row's effective limit and spend are reported for.

  - `period_to_date_spend: string`

    The member's spend so far in the current period, as a non-negative decimal string in the minor unit of `currency` (cents for USD). May carry fractional minor units up to three decimal places (e.g. `"12050.5"`) — metered usage is not rounded to whole cents. Reads as `"0"` when the spend reading is temporarily unavailable.

  - `scope: SpendLimitUserScope or SpendLimitSeatTierScope or SpendLimitRBACGroupScope or 4 more`

    - `SpendLimitUserScope object`

      Scope selecting a single member of the organization.

    - `SpendLimitSeatTierScope object`

    - `SpendLimitRBACGroupScope object`

    - `SpendLimitOrganizationServiceScope object`

    - `SpendLimitOrganizationScope object`

    - `SpendLimitWorkspaceScope object`

      Scope selecting one workspace of a Claude Console organization.

    - `SpendLimitUsageTierScope object`

      Scope of the monthly spend cap Anthropic sets for a Claude Console
      organization from its usage tier, or a higher cap Anthropic granted the
      organization. Read-only; its `created_at` and `updated_at` are the
      organization's creation time, so `amount` can change while `updated_at` stays
      the same.

  - `source: SpendLimitUserScope or SpendLimitSeatTierScope or SpendLimitRBACGroupScope or 4 more`

    - `SpendLimitUserScope object`

      Scope selecting a single member of the organization.

    - `SpendLimitSeatTierScope object`

    - `SpendLimitRBACGroupScope object`

    - `SpendLimitOrganizationServiceScope object`

    - `SpendLimitOrganizationScope object`

    - `SpendLimitWorkspaceScope object`

      Scope selecting one workspace of a Claude Console organization.

    - `SpendLimitUsageTierScope object`

      Scope of the monthly spend cap Anthropic sets for a Claude Console
      organization from its usage tier, or a higher cap Anthropic granted the
      organization. Read-only; its `created_at` and `updated_at` are the
      organization's creation time, so `amount` can change while `updated_at` stays
      the same.

  - `spend_limit_id: string`

- `status: SpendLimitIncreaseRequestStatus`

  - `"approved"`

  - `"denied"`

  - `"pending"`

#### Errors

Any method can also return the general [HTTP errors](https://platform.claude.com/docs/en/api/errors?sdk=http).

Each code below is the value of `error.details.error_code` in the response body.

- `sandbox_egress_restricted` (HTTP status 403)

  The request came from a Claude sandbox with restricted network access, which is not allowed to make this request. Send it from outside the sandbox, or from a sandbox with unrestricted network access.

#### Example

```bash
curl https://api.anthropic.com/v1/organizations/spend_limit_increase_requests/$SPEND_LIMIT_INCREASE_REQUEST_ID/approve \
    -H 'Content-Type: application/json' \
    -H 'anthropic-version: 2026-10-21' \
    -H "Authorization: Bearer $ANTHROPIC_API_KEY" \
    -d '{
          "amount": "50000",
          "period": "monthly"
        }'
```

##### Response (200)

```json
{
  "id": "id",
  "actor": {
    "deleted": true,
    "email_address": "email_address",
    "name": "name",
    "type": "user_actor",
    "user_id": "user_01WxYzAbCdEfGhJkMnPqRsTu"
  },
  "created_at": "2019-12-27T18:11:19.117Z",
  "period": "daily",
  "resolution": {
    "type": "decision"
  },
  "resolved_at": "2019-12-27T18:11:19.117Z",
  "resolved_by": {
    "deleted": true,
    "email_address": "email_address",
    "name": "name",
    "type": "user_actor",
    "user_id": "user_01WxYzAbCdEfGhJkMnPqRsTu"
  },
  "spend_limit": {
    "id": "id",
    "amount": "50000",
    "auto_raise": {
      "expires_at": "2019-12-27T18:11:19.117Z",
      "reverts_to": {
        "amount": "50000",
        "type": "amount"
      },
      "spend_limit_increase_request_id": "spend_limit_increase_request_id"
    },
    "created_at": "2019-12-27T18:11:19.117Z",
    "currency": "USD",
    "is_enabled": true,
    "period": "daily",
    "scope": {
      "type": "user",
      "user_id": "user_01WxYzAbCdEfGhJkMnPqRsTu"
    },
    "type": "spend_limit",
    "updated_at": "2019-12-27T18:11:19.117Z"
  },
  "spend_summary": {
    "actor": {
      "deleted": true,
      "email_address": "email_address",
      "name": "name",
      "type": "user_actor",
      "user_id": "user_01WxYzAbCdEfGhJkMnPqRsTu"
    },
    "amount": "50000",
    "auto_raise": {
      "expires_at": "2019-12-27T18:11:19.117Z",
      "reverts_to": {
        "amount": "50000",
        "type": "amount"
      },
      "spend_limit_increase_request_id": "spend_limit_increase_request_id"
    },
    "currency": "USD",
    "period": "daily",
    "period_to_date_spend": "12050.5",
    "scope": {
      "type": "user",
      "user_id": "user_01WxYzAbCdEfGhJkMnPqRsTu"
    },
    "source": {
      "type": "user",
      "user_id": "user_01WxYzAbCdEfGhJkMnPqRsTu"
    },
    "spend_limit_id": "spend_limit_id"
  },
  "status": "approved",
  "type": "spend_limit_increase_request"
}
```

### Deny Spend Limit Increase Request

**POST** `/v1/organizations/spend_limit_increase_requests/{spend_limit_increase_request_id}/deny`

Deny a pending spend limit increase request.

Idempotent on `denied`; denying an already-`approved` request returns
400. Anthropic emails the requester unless `suppress_notification` is set.

#### Path parameters

- `spend_limit_increase_request_id: string`

  ID of the spend limit increase request.

#### Headers

- `"anthropic-version": optional string`

  The version of the Claude API you want to use.

  Read more about versioning and our version history [here](https://platform.claude.com/docs/en/api/versioning?sdk=http).

#### Body parameters

- `suppress_notification: optional boolean`

#### Returns

- `SpendLimitIncreaseRequest object`

  - `type: "spend_limit_increase_request"`

    default: spend_limit_increase_request

  - `id: string`

  - `actor: SpendLimitIncreaseRequestActor`

    Who submitted the increase request.

    - `SpendLimitUserActor object`

      A user within the organization. `name` and `email_address` are
      null when the underlying account is unavailable or has been deleted;
      `deleted` is true only for deleted accounts.

      - `type: "user_actor"`

        Actor type. Always `user_actor`.

        default: user_actor

      - `deleted: boolean`

        True only when the underlying account has been deleted.

        default: false

      - `email_address: string or null`

        The user's email address. Null when the account is unavailable or has been deleted.

      - `name: string or null`

        The user's current display name. Null when the account is unavailable, has been deleted, or has no name set.

      - `user_id: string`

        Tagged ID of the user.

    - `SpendLimitScopedAPIKeyActor object`

      A scoped Admin API key acting on behalf of the organization.

      - `type: "scoped_api_key_actor"`

        default: scoped_api_key_actor

      - `scoped_api_key_id: string`

  - `created_at: string`

    format: date-time

  - `period: SpendLimitPeriod`

    - `"daily"`

    - `"monthly"`

    - `"weekly"`

  - `resolution: SpendLimitIncreaseRequestResolution or null`

    How the request was resolved, or `null` while it is pending.

    - `SpendLimitIncreaseRequestDecisionResolution object`

      The request was resolved in some way other than automatic approval: an
      approve or deny call to this API, an admin's action in claude.ai, or an
      action by Anthropic.

      - `type: "decision"`

        Always `decision` for this variant.

        default: decision

    - `SpendLimitIncreaseRequestAutoApprovalResolution object`

      The request was approved automatically under the organization's
      auto-approval setting. The member's per-user limit for the request's
      `period` was raised by a fixed amount for the rest of that period. While
      the raise is in place, that limit's `auto_raise` field says when it
      expires.

      - `type: "auto_approval"`

        Always `auto_approval` for this variant.

        default: auto_approval

      - `amount: string`

        The per-user limit the approval set, as a non-negative integer decimal string in the minor unit of `currency`.

      - `currency: string`

        ISO 4217 code of the currency of `amount` and `increase_amount`.

      - `increase_amount: string`

        What the approval added to the limit that stopped the member, as a non-negative integer decimal string in the minor unit of `currency`.

  - `resolved_at: string or null`

    format: date-time

  - `resolved_by: SpendLimitIncreaseRequestResolvedBy or null`

    Who approved or denied the increase request.

    - `SpendLimitUserActor object`

      A user within the organization. `name` and `email_address` are
      null when the underlying account is unavailable or has been deleted;
      `deleted` is true only for deleted accounts.

    - `SpendLimitScopedAPIKeyActor object`

      A scoped Admin API key acting on behalf of the organization.

  - `spend_summary: SpendSummary or null`

    Per-member effective-limit report row (`GET /spend_limits/effective`).

    - `actor: SpendLimitUserActor or SpendLimitScopedAPIKeyActor`

      - `SpendLimitUserActor object`

        A user within the organization. `name` and `email_address` are
        null when the underlying account is unavailable or has been deleted;
        `deleted` is true only for deleted accounts.

      - `SpendLimitScopedAPIKeyActor object`

        A scoped Admin API key acting on behalf of the organization.

    - `amount: string or null`

      Effective limit amount as a non-negative integer decimal string in the minor unit of `currency` (cents for USD). `null` means no limit applies for this row's `period` — each period resolves independently, so another period may still cap this member.

    - `auto_raise: SpendLimitAutoRaise or null`

      The `auto_raise` of the limit that `spend_limit_id` identifies: `null` unless `source` is the member's own per-user limit (type `user`) and that limit has an automatic raise.

      - `expires_at: string`

        RFC 3339 datetime at which the raise expires: the start of the limit's next period. The limit keeps the raised amount until Anthropic reverts it some time later, so this can be in the past.

        format: date-time

      - `reverts_to: SpendLimitAutoRaiseRevertsTo`

        What the revert does: restore the member's earlier per-user amount, or remove this limit so an inherited one applies again.

        - `SpendLimitAutoRaiseRevertsToAmount object`

          The member had a per-user limit before the raise. The revert restores
          this amount.

          - `type: "amount"`

            Always `amount` for this variant.

            default: amount

          - `amount: string`

            The per-user limit the member had before the raise, as a non-negative integer decimal string in the minor unit of the limit's `currency`.

        - `SpendLimitAutoRaiseRevertsToInherited object`

          The member had no per-user limit for this period before the raise. The
          revert removes this limit, and any inherited limit applies again.

          - `type: "inherited"`

            Always `inherited` for this variant.

            default: inherited

      - `spend_limit_increase_request_id: string`

        Tagged ID (`slir_...`) of the spend-limit increase request whose automatic approval set this limit.

    - `currency: string`

      ISO 4217 code of the organization's billing currency; the unit for `amount` and `period_to_date_spend`.

    - `period: SpendLimitPeriod`

      Period this row's effective limit and spend are reported for.

    - `period_to_date_spend: string`

      The member's spend so far in the current period, as a non-negative decimal string in the minor unit of `currency` (cents for USD). May carry fractional minor units up to three decimal places (e.g. `"12050.5"`) — metered usage is not rounded to whole cents. Reads as `"0"` when the spend reading is temporarily unavailable.

    - `scope: SpendLimitUserScope or SpendLimitSeatTierScope or SpendLimitRBACGroupScope or 4 more`

      - `SpendLimitUserScope object`

        Scope selecting a single member of the organization.

        - `type: "user"`

          Scope type. Always `user` for this scope.

          default: user

        - `user_id: string`

          Tagged ID of the member the spend limit applies to.

      - `SpendLimitSeatTierScope object`

        - `type: "seat_tier"`

          default: seat_tier

        - `seat_tier: string`

      - `SpendLimitRBACGroupScope object`

        - `type: "rbac_group"`

          default: rbac_group

        - `rbac_group_id: string`

      - `SpendLimitOrganizationServiceScope object`

        - `type: "organization_service"`

          default: organization_service

        - `service: string`

      - `SpendLimitOrganizationScope object`

        - `type: "organization"`

          default: organization

      - `SpendLimitWorkspaceScope object`

        Scope selecting one workspace of a Claude Console organization.

        - `type: "workspace"`

          Scope type. Always `workspace` for this scope.

          default: workspace

        - `workspace_id: string`

          Tagged ID of the workspace the spend limit applies to.

      - `SpendLimitUsageTierScope object`

        Scope of the monthly spend cap Anthropic sets for a Claude Console
        organization from its usage tier, or a higher cap Anthropic granted the
        organization. Read-only; its `created_at` and `updated_at` are the
        organization's creation time, so `amount` can change while `updated_at` stays
        the same.

        - `type: "usage_tier"`

          Scope type. Always `usage_tier` for this scope.

          default: usage_tier

    - `source: SpendLimitUserScope or SpendLimitSeatTierScope or SpendLimitRBACGroupScope or 4 more`

      - `SpendLimitUserScope object`

        Scope selecting a single member of the organization.

      - `SpendLimitSeatTierScope object`

      - `SpendLimitRBACGroupScope object`

      - `SpendLimitOrganizationServiceScope object`

      - `SpendLimitOrganizationScope object`

      - `SpendLimitWorkspaceScope object`

        Scope selecting one workspace of a Claude Console organization.

      - `SpendLimitUsageTierScope object`

        Scope of the monthly spend cap Anthropic sets for a Claude Console
        organization from its usage tier, or a higher cap Anthropic granted the
        organization. Read-only; its `created_at` and `updated_at` are the
        organization's creation time, so `amount` can change while `updated_at` stays
        the same.

    - `spend_limit_id: string`

  - `status: SpendLimitIncreaseRequestStatus`

    - `"approved"`

    - `"denied"`

    - `"pending"`

#### Errors

Any method can also return the general [HTTP errors](https://platform.claude.com/docs/en/api/errors?sdk=http).

Each code below is the value of `error.details.error_code` in the response body.

- `sandbox_egress_restricted` (HTTP status 403)

  The request came from a Claude sandbox with restricted network access, which is not allowed to make this request. Send it from outside the sandbox, or from a sandbox with unrestricted network access.

#### Example

```bash
curl https://api.anthropic.com/v1/organizations/spend_limit_increase_requests/$SPEND_LIMIT_INCREASE_REQUEST_ID/deny \
    -H 'Content-Type: application/json' \
    -H 'anthropic-version: 2026-10-21' \
    -H "Authorization: Bearer $ANTHROPIC_API_KEY" \
    -d '{}'
```

##### Response (200)

```json
{
  "id": "id",
  "actor": {
    "deleted": true,
    "email_address": "email_address",
    "name": "name",
    "type": "user_actor",
    "user_id": "user_01WxYzAbCdEfGhJkMnPqRsTu"
  },
  "created_at": "2019-12-27T18:11:19.117Z",
  "period": "daily",
  "resolution": {
    "type": "decision"
  },
  "resolved_at": "2019-12-27T18:11:19.117Z",
  "resolved_by": {
    "deleted": true,
    "email_address": "email_address",
    "name": "name",
    "type": "user_actor",
    "user_id": "user_01WxYzAbCdEfGhJkMnPqRsTu"
  },
  "spend_summary": {
    "actor": {
      "deleted": true,
      "email_address": "email_address",
      "name": "name",
      "type": "user_actor",
      "user_id": "user_01WxYzAbCdEfGhJkMnPqRsTu"
    },
    "amount": "50000",
    "auto_raise": {
      "expires_at": "2019-12-27T18:11:19.117Z",
      "reverts_to": {
        "amount": "50000",
        "type": "amount"
      },
      "spend_limit_increase_request_id": "spend_limit_increase_request_id"
    },
    "currency": "USD",
    "period": "daily",
    "period_to_date_spend": "12050.5",
    "scope": {
      "type": "user",
      "user_id": "user_01WxYzAbCdEfGhJkMnPqRsTu"
    },
    "source": {
      "type": "user",
      "user_id": "user_01WxYzAbCdEfGhJkMnPqRsTu"
    },
    "spend_limit_id": "spend_limit_id"
  },
  "status": "approved",
  "type": "spend_limit_increase_request"
}
```