---
title: Summaries
url: https://platform.claude.com/docs/en/api/organization/analytics/summaries
---

# Summaries

## Get Activity Summaries

**GET** `/v1/organizations/analytics/summaries`

Get organization-wide activity summaries for a date range.

Returns one entry per day from `starting_date` (inclusive) to `ending_date`
(exclusive) in `data`, the same `data` / `next_page` envelope as the other
analytics list endpoints; the series is currently returned in full, so
`next_page` is always null.
Data is typically available with a 1-day lag and may be revised by a few
percent over the following days: when `ending_date` is omitted it
defaults to the most recent available day + 1, so the last entry covers
the most recent available day. The series can be scoped to an RBAC group
via `filter[]=rbac_group_id:{id}`. Available to organizations on a Claude
Enterprise plan. Requires an API key with the `read:analytics` scope.

### Query parameters

- `starting_date: string`

  UTC date in YYYY-MM-DD format. Start of the date range (inclusive). Data is typically available with a 1-day lag (varies by query; the error for a too-recent date names the latest available day) and may be revised by a few percent over the following days. No earlier than 2026-01-01.

  format: date

- `ending_date: optional string`

  UTC date in YYYY-MM-DD format. End of the date range (exclusive). Data is typically available with a 1-day lag, so this can be at most today — which is also the default when omitted, making the last entry cover the most recent available day. Data may be revised by a few percent over the following days. The range may span at most 366 days.

  format: date

- `"filter[]": optional array of string`

  Filters as `dimension:value`. Only `rbac_group_id` is supported (e.g. `filter[]=rbac_group_id:{id}`); repeat the param to OR across groups. Scopes the whole day series to members of the matching group(s), re-aggregated from member-level activity — org-wide seat/invite fields and the adoption rates derived from them are null on scoped rows. `rbac_group_id` accepts the tagged id (`rbac_group_...`, as emitted in responses and by the spend-limits API) or a bare group UUID, and matches users who held the group at any point during each UTC day (time-of-usage attribution). At most 100 entries.

  maxItems: 100

- `limit: optional number`

  Number of results per page (1-1000, default 100). The day series (at most 366 entries) is currently returned in full in a single page, so `limit` does not yet shorten it.

  minimum: 1, maximum: 1000

- `page: optional string`

  Opaque cursor from a previous response's `next_page` field. `next_page` is currently always null, so there is never a cursor to send.

### Headers

- `"anthropic-version": optional string`

  The version of the Claude API you want to use.

  Read more about versioning and our version history [here](https://platform.claude.com/docs/en/api/versioning?sdk=http).

### Returns

- `data: array of AnalyticsSingleDayActivitySummary`

  One entry per day in the requested range, ascending by date.

  - `assigned_seat_count: number or null`

    Number of seats currently assigned to members. Null when the response is scoped to an RBAC group — seat assignment is org-wide and has no per-group analogue.

  - `cowork_daily_active_user_count: number`

    Number of users with Cowork activity on the requested day

  - `cowork_monthly_active_user_count: number`

    Number of users with Cowork activity in the 30-day rolling window

  - `cowork_weekly_active_user_count: number`

    Number of users with Cowork activity in the 7-day rolling window

  - `daily_active_user_count: number`

    Number of users with token consumption on the requested day

  - `daily_adoption_rate: number or null`

    Percentage of assigned seats with activity on the requested day (`DAU / assigned_seat_count * 100`). Null when the response is scoped to an RBAC group.

  - `ending_at: string`

    End of the aggregation period (exclusive), UTC midnight in RFC 3339 format (e.g. `2026-01-16T00:00:00Z`).

    format: date-time

  - `monthly_active_user_count: number`

    Number of users with token consumption in the 30-day rolling window

  - `monthly_adoption_rate: number or null`

    Percentage of assigned seats with activity in the 30-day rolling window (`MAU / assigned_seat_count * 100`). Null when the response is scoped to an RBAC group.

  - `pending_invite_count: number or null`

    Number of pending invitations to join the organization. Null when the response is scoped to an RBAC group.

  - `starting_at: string`

    Start of the aggregation period (inclusive), UTC midnight in RFC 3339 format (e.g. `2026-01-15T00:00:00Z`).

    format: date-time

  - `weekly_active_user_count: number`

    Number of users with token consumption in the 7-day rolling window

  - `weekly_adoption_rate: number or null`

    Percentage of assigned seats with activity in the 7-day rolling window (`WAU / assigned_seat_count * 100`). Null when the response is scoped to an RBAC group.

  - `chat_cowork_unified_daily_active_user_count: optional number or null`

    Number of users with activity in Chat and Cowork unified on the requested day. Omitted from the response where Chat and Cowork unified is not available.

  - `chat_cowork_unified_monthly_active_user_count: optional number or null`

    Number of users with activity in Chat and Cowork unified in the 28-day rolling window (30 days when the request filters by `rbac_group_id`). Omitted from the response where Chat and Cowork unified is not available.

  - `chat_cowork_unified_weekly_active_user_count: optional number or null`

    Number of users with activity in Chat and Cowork unified in the 7-day rolling window. Omitted from the response where Chat and Cowork unified is not available.

  - `chat_daily_active_user_count: optional number or null`

    Number of users with claude.ai (chat) activity on the requested day. Omitted from the response while the per-product breakdown is not enabled for this organization.

  - `chat_monthly_active_user_count: optional number or null`

    Number of users with claude.ai (chat) activity in the 30-day rolling window. Omitted from the response while the per-product breakdown is not enabled for this organization.

  - `chat_weekly_active_user_count: optional number or null`

    Number of users with claude.ai (chat) activity in the 7-day rolling window. Omitted from the response while the per-product breakdown is not enabled for this organization.

  - `claude_code_daily_active_user_count: optional number or null`

    Number of users with Claude Code activity on the requested day. Omitted from the response while the per-product breakdown is not enabled for this organization.

  - `claude_code_monthly_active_user_count: optional number or null`

    Number of users with Claude Code activity in the 30-day rolling window. Omitted from the response while the per-product breakdown is not enabled for this organization.

  - `claude_code_weekly_active_user_count: optional number or null`

    Number of users with Claude Code activity in the 7-day rolling window. Omitted from the response while the per-product breakdown is not enabled for this organization.

  - `claude_design_daily_active_user_count: optional number or null`

    Number of users with Claude Design activity on the requested day. Omitted from the response while the per-product breakdown is not enabled for this organization.

  - `claude_design_monthly_active_user_count: optional number or null`

    Number of users with Claude Design activity in the 30-day rolling window. Omitted from the response while the per-product breakdown is not enabled for this organization.

  - `claude_design_weekly_active_user_count: optional number or null`

    Number of users with Claude Design activity in the 7-day rolling window. Omitted from the response while the per-product breakdown is not enabled for this organization.

  - `claude_tag_daily_active_user_count: optional number or null`

    Number of Slack users active in Claude Tag on the requested day. Counts distinct Slack users, including users who have not linked a Claude account, so it can exceed `daily_active_user_count` and `assigned_seat_count`. Null on a day with no measured value, when Claude Tag data cannot be read for the request, and when the response is scoped to an RBAC group, because an unlinked user belongs to no group. Omitted from the response on deployments that do not offer Claude Tag reporting.

  - `claude_tag_monthly_active_user_count: optional number or null`

    Number of Slack users active in Claude Tag in the 28-day rolling window. Counts distinct Slack users, including users who have not linked a Claude account, so it can exceed `daily_active_user_count` and `assigned_seat_count`. Null on a day with no measured value, when Claude Tag data cannot be read for the request, and when the response is scoped to an RBAC group, because an unlinked user belongs to no group. Omitted from the response on deployments that do not offer Claude Tag reporting.

  - `claude_tag_weekly_active_user_count: optional number or null`

    Number of Slack users active in Claude Tag in the 7-day rolling window. Counts distinct Slack users, including users who have not linked a Claude account, so it can exceed `daily_active_user_count` and `assigned_seat_count`. Null on a day with no measured value, when Claude Tag data cannot be read for the request, and when the response is scoped to an RBAC group, because an unlinked user belongs to no group. Omitted from the response on deployments that do not offer Claude Tag reporting.

  - `office_agent_daily_active_user_count: optional number or null`

    Number of users with Claude in Office activity on the requested day. Omitted from the response while the per-product breakdown is not enabled for this organization.

  - `office_agent_monthly_active_user_count: optional number or null`

    Number of users with Claude in Office activity in the 30-day rolling window. Omitted from the response while the per-product breakdown is not enabled for this organization.

  - `office_agent_weekly_active_user_count: optional number or null`

    Number of users with Claude in Office activity in the 7-day rolling window. Omitted from the response while the per-product breakdown is not enabled for this organization.

  - `science_daily_active_user_count: optional number or null`

    Number of users with Claude Science activity on the requested day. Omitted from the response while the per-product breakdown is not enabled for this organization.

  - `science_entitled_user_count: optional number or null`

    Number of users with a Claude Science seat entitlement (per-seat RBAC) at the time of the daily snapshot. The funnel top; independent of the org-level Claude Science toggle. Null when the response is scoped to an RBAC group — entitlement is org-wide and has no per-group analogue. Omitted from the response while the per-product breakdown is not enabled for this organization.

  - `science_monthly_active_user_count: optional number or null`

    Number of users with Claude Science activity in the 30-day rolling window. Omitted from the response while the per-product breakdown is not enabled for this organization.

  - `science_weekly_active_user_count: optional number or null`

    Number of users with Claude Science activity in the 7-day rolling window. Omitted from the response while the per-product breakdown is not enabled for this organization.

- `next_page: string or null`

  Opaque cursor for the next page, or null if no more results. Currently always null: the day series is returned in full.

### Example

```bash
curl -G https://api.anthropic.com/v1/organizations/analytics/summaries \
    -H 'anthropic-version: 2026-10-21' \
    -H "Authorization: Bearer $ANTHROPIC_API_KEY" \
    -d 'starting_date=2026-09-01'
```

#### Response (200)

```json
{
  "data": [
    {
      "assigned_seat_count": 0,
      "cowork_daily_active_user_count": 0,
      "cowork_monthly_active_user_count": 0,
      "cowork_weekly_active_user_count": 0,
      "daily_active_user_count": 0,
      "daily_adoption_rate": 0,
      "ending_at": "2019-12-27T18:11:19.117Z",
      "monthly_active_user_count": 0,
      "monthly_adoption_rate": 0,
      "pending_invite_count": 0,
      "starting_at": "2019-12-27T18:11:19.117Z",
      "weekly_active_user_count": 0,
      "weekly_adoption_rate": 0,
      "chat_cowork_unified_daily_active_user_count": 0,
      "chat_cowork_unified_monthly_active_user_count": 0,
      "chat_cowork_unified_weekly_active_user_count": 0,
      "chat_daily_active_user_count": 0,
      "chat_monthly_active_user_count": 0,
      "chat_weekly_active_user_count": 0,
      "claude_code_daily_active_user_count": 0,
      "claude_code_monthly_active_user_count": 0,
      "claude_code_weekly_active_user_count": 0,
      "claude_design_daily_active_user_count": 0,
      "claude_design_monthly_active_user_count": 0,
      "claude_design_weekly_active_user_count": 0,
      "claude_tag_daily_active_user_count": 0,
      "claude_tag_monthly_active_user_count": 0,
      "claude_tag_weekly_active_user_count": 0,
      "office_agent_daily_active_user_count": 0,
      "office_agent_monthly_active_user_count": 0,
      "office_agent_weekly_active_user_count": 0,
      "science_daily_active_user_count": 0,
      "science_entitled_user_count": 0,
      "science_monthly_active_user_count": 0,
      "science_weekly_active_user_count": 0
    }
  ],
  "next_page": "next_page"
}
```