---
title: Telemetry Destinations
url: https://platform.claude.com/docs/en/api/organization/telemetry_destinations
---

# Telemetry Destinations

## Create a Telemetry Destination

**POST** `/v1/organizations/telemetry_destinations`

Register an OpenTelemetry destination for the organization.

The destination starts in state `enabled`. An organization can have at most 10 destinations, including disabled ones.

See the [OpenTelemetry export guide](https://platform.claude.com/docs/en/manage-claude/opentelemetry/api?sdk=http#add-a-destination) to learn more about adding a destination.

### Headers

- `"anthropic-version": optional string`

  The version of the Claude API you want to use.

  Read more about versioning and our version history [here](https://platform.claude.com/docs/en/api/versioning?sdk=http).

### Body parameters

- `endpoint_url: string`

  The base URL of your collector's OTLP/HTTP endpoint, for example `https://gateway.example.com`.

  The URL must use `https` and a hostname, not an IP address. The port, if given, must be 443. The URL must not contain a query string, a fragment, or a username and password. At most 2,048 characters.

  A path prefix, such as `/otlp`, is allowed. Don't include the per-signal path (`/v1/traces`), because the API appends it on delivery. If your collector takes traces on another path, also set `traces.endpoint_url`.

  minLength: 1, maxLength: 2048

- `workspaces: TelemetryDestinationWorkspacesParams`

  Which of the organization's workspaces the destination covers.

  - `TelemetryDestinationWorkspacesAllParams object`

    Cover every workspace of the organization. Doesn't take `workspace_ids`.

    An update that sets `all` empties the destination's workspace list.

    - `type: "all"`

  - `TelemetryDestinationWorkspacesIncludeParams object`

    Cover only the workspaces on the list.

    - `type: "include"`

    - `workspace_ids: optional array of string`

      The IDs of the workspaces on the destination's list (`wrkspc_...`). At most 100 per request.

      On create, these workspaces become the destination's list. If you leave `workspace_ids` out, the list starts empty. If the API refuses one of the IDs, it doesn't create the destination.

      On update, `workspace_ids` replaces the whole list. A workspace that stays on the list keeps its entry and its `created_at`. An empty array empties the list. If you leave `workspace_ids` out and the type stays the same, the list doesn't change. If you leave it out and the type changes, the new list starts empty. After a change to `include` without `workspace_ids`, the destination doesn't cover any workspace until one is added. After a change to `exclude` without `workspace_ids`, it covers every workspace.

      An ID sent more than once is added once. An archived workspace can't be added to a list. An update can keep an archived workspace that is already on the list.

  - `TelemetryDestinationWorkspacesExcludeParams object`

    Cover every workspace of the organization except the workspaces on the list.

    - `type: "exclude"`

    - `workspace_ids: optional array of string`

      The IDs of the workspaces on the destination's list (`wrkspc_...`). At most 100 per request.

      On create, these workspaces become the destination's list. If you leave `workspace_ids` out, the list starts empty. If the API refuses one of the IDs, it doesn't create the destination.

      On update, `workspace_ids` replaces the whole list. A workspace that stays on the list keeps its entry and its `created_at`. An empty array empties the list. If you leave `workspace_ids` out and the type stays the same, the list doesn't change. If you leave it out and the type changes, the new list starts empty. After a change to `include` without `workspace_ids`, the destination doesn't cover any workspace until one is added. After a change to `exclude` without `workspace_ids`, it covers every workspace.

      An ID sent more than once is added once. An archived workspace can't be added to a list. An update can keep an archived workspace that is already on the list.

- `display_name: optional string or null`

  Human-readable name for the destination. Optional. 1 to 255 characters.

- `headers: optional map[string]`

  Request headers that the API sends with every delivery, typically your collector's authentication header (for example `authorization`).

  The API never returns the values. Reads show only `header_names`.

  At most 20 headers. Names are at most 128 characters. Two names can't differ only in case. Values are printable ASCII, at most 4,096 characters, and can't begin or end with a space. Names and values together are at most 16,384 bytes.

  Reserved names are rejected, for example `host`, `cookie`, `user-agent`, and names that start with `content-`, `proxy-`, `x-forwarded-`, or `anthropic-`. For this check, `_` in a name counts as `-`.

- `traces: optional TelemetryDestinationTracesParams or null`

  The settings for the traces that the destination receives. If you leave it out, every setting takes its default.

  - `content_mode: optional TelemetryDestinationContentMode or null`

    What the exported spans contain. Defaults to `metadata_only` on create.

    On update, `null` sets `metadata_only`.

    - `"metadata_only"`

      The spans contain identifiers, timing, status, token counts, and similar metadata. They don't contain prompt text, completion text, or tool inputs and outputs.

    - `"content"`

      The spans contain the same metadata as `metadata_only`, plus message and tool content.

      An organization with a data-handling restriction, such as under HIPAA, can't choose this mode. The API exports only metadata for such an organization, even to a destination that already has `content`.

  - `enabled: optional boolean`

    Whether the destination receives traces. Defaults to true on create. It cannot be null.

  - `endpoint_url: optional string or null`

    The full URL of your collector's traces endpoint, for a collector that takes traces on a path other than `/v1/traces`. The API posts traces to it exactly as given and appends nothing.

    The same rules as for the destination's `endpoint_url` apply, except that any path is allowed. It must have the same scheme, host, and port as the destination's `endpoint_url`. At most 2,048 characters.

    On create, `null` is the same as leaving it out. On update, `null` removes it. The API then posts traces to the destination's `endpoint_url` with `/v1/traces` appended. A change of this URL alone keeps the registered headers.

    maxLength: 2048

  - `max_content_bytes: optional number or null`

    The most bytes of content that one exported span can contain, from 1 up to the API's maximum. `null` sets no bound, so only the API's maximum applies.

    On create, leaving it out is the same as `null`. The error for a value above the maximum states the maximum.

    format: int32

### Returns

- `TelemetryDestination object`

  An OpenTelemetry destination: an OTLP/HTTP endpoint, the request headers sent with every delivery to it, what the exported spans contain, and which workspaces it covers. A destination belongs to an organization. A workspace's spans go to every enabled destination that covers it.

  - `type: "telemetry_destination"`

  - `id: string`

    The unique ID of the destination (`tdst_...`).

  - `created_at: string`

    Time the destination was created.

    format: date-time

  - `delivery_health: TelemetryDestinationDeliveryHealth`

    The most recent delivery results for this destination.

    - `traces: TelemetryDestinationSignalDeliveryHealth`

      The most recent results of the deliveries of spans to this destination.

      - `last_error: string or null`

        A message that describes the most recent failed delivery to the destination, or `null` if no delivery has failed yet.

        Examples are `temporary DNS failure`, `TLS failure`, `timeout`, `connection failure`, `invalid address`, `HTTP error (status 503)`, and `redirect (status 301)`. The message is `invalid address` both for a hostname that doesn't exist and for an address that isn't publicly routable. It never contains the endpoint's response body, a header value, a network address, or TLS details.

        `last_error` and `last_error_at` always change together. A later successful delivery doesn't clear them. If `last_success_at` is later than `last_error_at`, a delivery has succeeded since this failure.

        See the [OpenTelemetry export guide](https://platform.claude.com/docs/en/manage-claude/opentelemetry/api?sdk=http#delivery-errors) to learn the likely cause of each error.

      - `last_error_at: string or null`

        Time of the failure that `last_error` describes. Changes together with `last_error`. Null until a delivery first fails.

        format: date-time

      - `last_success_at: string or null`

        Time of the most recent successful delivery to the destination, or `null` if no delivery has succeeded yet.

        format: date-time

  - `display_name: string or null`

    Human-readable name for the destination. Null when none was set.

  - `endpoint_url: string`

    The base URL of the destination's OTLP/HTTP endpoint, exactly as registered.

    The API appends the per-signal path, such as `/v1/traces`, on delivery, unless `traces.endpoint_url` is set.

  - `header_names: array of string`

    Names of the registered request headers. Header values are write-only and are never returned.

  - `state: TelemetryDestinationState`

    Whether the destination receives deliveries.

    - `TelemetryDestinationStateEnabled object`

      The telemetry destination receives the spans of the workspaces that it covers.

      - `type: "enabled"`

    - `TelemetryDestinationStateDisabled object`

      The API doesn't deliver anything to the telemetry destination.

      Spans produced while it is disabled aren't delivered later.

      - `type: "disabled"`

      - `reason: TelemetryDestinationDisabledReason`

        Whether a caller or the API disabled the destination and, when the API did, why. Read-only.

        - `TelemetryDestinationDisabledReasonCaller object`

          A caller disabled the destination with an update that set `state` to `disabled`.

          - `type: "caller"`

        - `TelemetryDestinationDisabledReasonSustainedFailure object`

          The API disabled the destination because deliveries to it failed, with no successful delivery in between, for longer than a threshold that Anthropic configures and that is not part of this contract. The reason is `invalid_address` instead when the most recent failed delivery failed with an invalid address.

          - `type: "sustained_failure"`

        - `TelemetryDestinationDisabledReasonInvalidAddress object`

          The API disabled the destination because deliveries to it failed for longer than the same threshold as for `sustained_failure`, and the most recent failed delivery failed with an invalid address: the DNS answer says that the endpoint's hostname doesn't exist or doesn't have an address, or the address that the API would connect to isn't publicly routable or is reserved, for example a loopback, link-local, private-network, or cloud-metadata address. The API doesn't connect to such an address, and retries the delivery a bounded number of times as it does after a timeout. A timeout or a server failure of the DNS lookup is a temporary DNS failure instead, not an invalid address.

          - `type: "invalid_address"`

        - `TelemetryDestinationDisabledReasonRedirect object`

          The API disabled the destination because the endpoint answered a delivery with a 3xx status. Redirects are never followed, and one such answer disables the destination at once.

          - `type: "redirect"`

  - `traces: TelemetryDestinationTraces`

    The destination's settings for the traces it receives.

    - `content_mode: TelemetryDestinationContentMode`

      What the exported spans contain.

      - `"metadata_only"`

        The spans contain identifiers, timing, status, token counts, and similar metadata. They don't contain prompt text, completion text, or tool inputs and outputs.

      - `"content"`

        The spans contain the same metadata as `metadata_only`, plus message and tool content.

        An organization with a data-handling restriction, such as under HIPAA, can't choose this mode. The API exports only metadata for such an organization, even to a destination that already has `content`.

    - `enabled: boolean`

      Whether the destination receives traces. A destination whose `enabled` is false keeps its other settings.

    - `endpoint_url: string or null`

      The full URL that the API posts traces to, exactly as registered, or `null` if the destination doesn't have one.

      When it is `null`, the API posts traces to the destination's `endpoint_url` with `/v1/traces` appended.

    - `max_content_bytes: number or null`

      The most bytes of content that one exported span can contain, or `null` if only the API's maximum applies.

      Content means model prompts and responses, and tool inputs and outputs. The API shortens longer content to this size before it delivers the span. A destination whose `content_mode` is `metadata_only` keeps this value. It applies once `content_mode` is `content`.

      format: int32

  - `updated_at: string`

    Time of the last change to the destination's configuration or state. Changes to `delivery_health` don't change it.

    An update that sets a header value always changes it, even when the value is the same as before. Adding or removing a single workspace on the destination's list doesn't change it. An update that changes the list does.

    format: date-time

  - `workspaces: TelemetryDestinationWorkspaces`

    Which of the organization's workspaces the destination covers.

    - `TelemetryDestinationWorkspacesAll object`

      The destination covers every workspace of the organization, including the default workspace, archived workspaces, and workspaces created later. It doesn't have a list.

      - `type: "all"`

    - `TelemetryDestinationWorkspacesInclude object`

      The destination covers the workspaces on its list, and no others.

      - `type: "include"`

    - `TelemetryDestinationWorkspacesExclude object`

      The destination covers every workspace of the organization except the workspaces on its list. A workspace created later is covered until it is added to the list.

      - `type: "exclude"`

### Example

```bash
curl https://api.anthropic.com/v1/organizations/telemetry_destinations \
    -H 'Content-Type: application/json' \
    -H 'anthropic-version: 2026-10-21' \
    -H "Authorization: Bearer $ANTHROPIC_API_KEY" \
    -d '{
          "endpoint_url": "https://gateway.example.com",
          "workspaces": {
            "type": "all"
          }
        }'
```

#### Response (200)

```json
{
  "id": "id",
  "created_at": "2019-12-27T18:11:19.117Z",
  "delivery_health": {
    "traces": {
      "last_error": "last_error",
      "last_error_at": "2019-12-27T18:11:19.117Z",
      "last_success_at": "2019-12-27T18:11:19.117Z"
    }
  },
  "display_name": "display_name",
  "endpoint_url": "endpoint_url",
  "header_names": [
    "string"
  ],
  "state": {
    "type": "enabled"
  },
  "traces": {
    "content_mode": "metadata_only",
    "enabled": true,
    "endpoint_url": "endpoint_url",
    "max_content_bytes": 0
  },
  "type": "telemetry_destination",
  "updated_at": "2019-12-27T18:11:19.117Z",
  "workspaces": {
    "type": "all"
  }
}
```

### Example (Claude Platform on AWS)

```bash
curl https://aws-external-anthropic.$AWS_REGION.api.aws/v1/organizations/telemetry_destinations \
    -H 'Content-Type: application/json' \
    -H 'anthropic-version: 2026-10-21' \
    --aws-sigv4 "aws:amz:$AWS_REGION:aws-external-anthropic" \
    --user "$AWS_ACCESS_KEY_ID:$AWS_SECRET_ACCESS_KEY" \
    -H "x-amz-security-token: $AWS_SESSION_TOKEN" \
    -H "anthropic-workspace-id: $ANTHROPIC_AWS_WORKSPACE_ID" \
    -d '{
          "endpoint_url": "https://gateway.example.com",
          "workspaces": {
            "type": "all"
          }
        }'
```

### Example (Google Cloud, Anthropic managed)

```bash
curl https://claude.googleapis.com/v1/projects/$ANTHROPIC_GOOGLE_CLOUD_PROJECT/locations/global/claudeOrganization/invoke/v1/organizations/telemetry_destinations \
    -H 'Content-Type: application/json' \
    -H 'anthropic-version: 2026-10-21' \
    -H "Authorization: Bearer $(gcloud auth application-default print-access-token)" \
    -d '{
          "endpoint_url": "https://gateway.example.com",
          "workspaces": {
            "type": "all"
          }
        }'
```

## List Telemetry Destinations

**GET** `/v1/organizations/telemetry_destinations`

List the organization's destinations, newest first, optionally only those that cover given workspaces.

See the [OpenTelemetry export guide](https://platform.claude.com/docs/en/manage-claude/opentelemetry/api?sdk=http) to learn more about destinations.

### Query parameters

- `limit: optional number`

  Number of destinations to return per page, between 1 and 1,000. Defaults to 20.

  format: int32

- `page: optional string`

  Opaque cursor from a previous response's `next_page`. Leave it out to get the first page.

- `"workspace_ids[]": optional array of string`

  Return only the destinations that cover at least one of these workspaces (`wrkspc_...`).

  Send at most 100 IDs, as `workspace_ids[]`. A destination covers a workspace when its `workspaces.type` is `all`, when its `include` list has the workspace, or when its `exclude` list doesn't have it. Destinations in either state can match. An ID that isn't the ID of one of the organization's workspaces doesn't match any destination, not even one whose type is `all`.

### Headers

- `"anthropic-version": optional string`

  The version of the Claude API you want to use.

  Read more about versioning and our version history [here](https://platform.claude.com/docs/en/api/versioning?sdk=http).

### Returns

- `data: array of TelemetryDestination`

  Destinations on this page, newest first.

  - `type: "telemetry_destination"`

  - `id: string`

    The unique ID of the destination (`tdst_...`).

  - `created_at: string`

    Time the destination was created.

    format: date-time

  - `delivery_health: TelemetryDestinationDeliveryHealth`

    The most recent delivery results for this destination.

    - `traces: TelemetryDestinationSignalDeliveryHealth`

      The most recent results of the deliveries of spans to this destination.

      - `last_error: string or null`

        A message that describes the most recent failed delivery to the destination, or `null` if no delivery has failed yet.

        Examples are `temporary DNS failure`, `TLS failure`, `timeout`, `connection failure`, `invalid address`, `HTTP error (status 503)`, and `redirect (status 301)`. The message is `invalid address` both for a hostname that doesn't exist and for an address that isn't publicly routable. It never contains the endpoint's response body, a header value, a network address, or TLS details.

        `last_error` and `last_error_at` always change together. A later successful delivery doesn't clear them. If `last_success_at` is later than `last_error_at`, a delivery has succeeded since this failure.

        See the [OpenTelemetry export guide](https://platform.claude.com/docs/en/manage-claude/opentelemetry/api?sdk=http#delivery-errors) to learn the likely cause of each error.

      - `last_error_at: string or null`

        Time of the failure that `last_error` describes. Changes together with `last_error`. Null until a delivery first fails.

        format: date-time

      - `last_success_at: string or null`

        Time of the most recent successful delivery to the destination, or `null` if no delivery has succeeded yet.

        format: date-time

  - `display_name: string or null`

    Human-readable name for the destination. Null when none was set.

  - `endpoint_url: string`

    The base URL of the destination's OTLP/HTTP endpoint, exactly as registered.

    The API appends the per-signal path, such as `/v1/traces`, on delivery, unless `traces.endpoint_url` is set.

  - `header_names: array of string`

    Names of the registered request headers. Header values are write-only and are never returned.

  - `state: TelemetryDestinationState`

    Whether the destination receives deliveries.

    - `TelemetryDestinationStateEnabled object`

      The telemetry destination receives the spans of the workspaces that it covers.

      - `type: "enabled"`

    - `TelemetryDestinationStateDisabled object`

      The API doesn't deliver anything to the telemetry destination.

      Spans produced while it is disabled aren't delivered later.

      - `type: "disabled"`

      - `reason: TelemetryDestinationDisabledReason`

        Whether a caller or the API disabled the destination and, when the API did, why. Read-only.

        - `TelemetryDestinationDisabledReasonCaller object`

          A caller disabled the destination with an update that set `state` to `disabled`.

          - `type: "caller"`

        - `TelemetryDestinationDisabledReasonSustainedFailure object`

          The API disabled the destination because deliveries to it failed, with no successful delivery in between, for longer than a threshold that Anthropic configures and that is not part of this contract. The reason is `invalid_address` instead when the most recent failed delivery failed with an invalid address.

          - `type: "sustained_failure"`

        - `TelemetryDestinationDisabledReasonInvalidAddress object`

          The API disabled the destination because deliveries to it failed for longer than the same threshold as for `sustained_failure`, and the most recent failed delivery failed with an invalid address: the DNS answer says that the endpoint's hostname doesn't exist or doesn't have an address, or the address that the API would connect to isn't publicly routable or is reserved, for example a loopback, link-local, private-network, or cloud-metadata address. The API doesn't connect to such an address, and retries the delivery a bounded number of times as it does after a timeout. A timeout or a server failure of the DNS lookup is a temporary DNS failure instead, not an invalid address.

          - `type: "invalid_address"`

        - `TelemetryDestinationDisabledReasonRedirect object`

          The API disabled the destination because the endpoint answered a delivery with a 3xx status. Redirects are never followed, and one such answer disables the destination at once.

          - `type: "redirect"`

  - `traces: TelemetryDestinationTraces`

    The destination's settings for the traces it receives.

    - `content_mode: TelemetryDestinationContentMode`

      What the exported spans contain.

      - `"metadata_only"`

        The spans contain identifiers, timing, status, token counts, and similar metadata. They don't contain prompt text, completion text, or tool inputs and outputs.

      - `"content"`

        The spans contain the same metadata as `metadata_only`, plus message and tool content.

        An organization with a data-handling restriction, such as under HIPAA, can't choose this mode. The API exports only metadata for such an organization, even to a destination that already has `content`.

    - `enabled: boolean`

      Whether the destination receives traces. A destination whose `enabled` is false keeps its other settings.

    - `endpoint_url: string or null`

      The full URL that the API posts traces to, exactly as registered, or `null` if the destination doesn't have one.

      When it is `null`, the API posts traces to the destination's `endpoint_url` with `/v1/traces` appended.

    - `max_content_bytes: number or null`

      The most bytes of content that one exported span can contain, or `null` if only the API's maximum applies.

      Content means model prompts and responses, and tool inputs and outputs. The API shortens longer content to this size before it delivers the span. A destination whose `content_mode` is `metadata_only` keeps this value. It applies once `content_mode` is `content`.

      format: int32

  - `updated_at: string`

    Time of the last change to the destination's configuration or state. Changes to `delivery_health` don't change it.

    An update that sets a header value always changes it, even when the value is the same as before. Adding or removing a single workspace on the destination's list doesn't change it. An update that changes the list does.

    format: date-time

  - `workspaces: TelemetryDestinationWorkspaces`

    Which of the organization's workspaces the destination covers.

    - `TelemetryDestinationWorkspacesAll object`

      The destination covers every workspace of the organization, including the default workspace, archived workspaces, and workspaces created later. It doesn't have a list.

      - `type: "all"`

    - `TelemetryDestinationWorkspacesInclude object`

      The destination covers the workspaces on its list, and no others.

      - `type: "include"`

    - `TelemetryDestinationWorkspacesExclude object`

      The destination covers every workspace of the organization except the workspaces on its list. A workspace created later is covered until it is added to the list.

      - `type: "exclude"`

- `next_page: string or null`

  Cursor for the next page. Null on the last page.

### Example

```bash
curl https://api.anthropic.com/v1/organizations/telemetry_destinations \
    -H 'anthropic-version: 2026-10-21' \
    -H "Authorization: Bearer $ANTHROPIC_API_KEY"
```

#### Response (200)

```json
{
  "data": [
    {
      "id": "id",
      "created_at": "2019-12-27T18:11:19.117Z",
      "delivery_health": {
        "traces": {
          "last_error": "last_error",
          "last_error_at": "2019-12-27T18:11:19.117Z",
          "last_success_at": "2019-12-27T18:11:19.117Z"
        }
      },
      "display_name": "display_name",
      "endpoint_url": "endpoint_url",
      "header_names": [
        "string"
      ],
      "state": {
        "type": "enabled"
      },
      "traces": {
        "content_mode": "metadata_only",
        "enabled": true,
        "endpoint_url": "endpoint_url",
        "max_content_bytes": 0
      },
      "type": "telemetry_destination",
      "updated_at": "2019-12-27T18:11:19.117Z",
      "workspaces": {
        "type": "all"
      }
    }
  ],
  "next_page": "next_page"
}
```

### Example (Claude Platform on AWS)

```bash
curl https://aws-external-anthropic.$AWS_REGION.api.aws/v1/organizations/telemetry_destinations \
    -H 'anthropic-version: 2026-10-21' \
    --aws-sigv4 "aws:amz:$AWS_REGION:aws-external-anthropic" \
    --user "$AWS_ACCESS_KEY_ID:$AWS_SECRET_ACCESS_KEY" \
    -H "x-amz-security-token: $AWS_SESSION_TOKEN" \
    -H "anthropic-workspace-id: $ANTHROPIC_AWS_WORKSPACE_ID"
```

### Example (Google Cloud, Anthropic managed)

```bash
curl https://claude.googleapis.com/v1/projects/$ANTHROPIC_GOOGLE_CLOUD_PROJECT/locations/global/claudeOrganization/invoke/v1/organizations/telemetry_destinations \
    -H 'anthropic-version: 2026-10-21' \
    -H "Authorization: Bearer $(gcloud auth application-default print-access-token)"
```

## Retrieve a Telemetry Destination

**GET** `/v1/organizations/telemetry_destinations/{destination_id}`

Read a destination's configuration, state, and most recent delivery results.

See the [OpenTelemetry export guide](https://platform.claude.com/docs/en/manage-claude/opentelemetry/api?sdk=http#delivery-and-health) to learn how the API delivers spans and when it disables a destination.

### Path parameters

- `destination_id: string`

  ID of the destination (`tdst_...`).

### Headers

- `"anthropic-version": optional string`

  The version of the Claude API you want to use.

  Read more about versioning and our version history [here](https://platform.claude.com/docs/en/api/versioning?sdk=http).

### Returns

- `TelemetryDestination object`

  An OpenTelemetry destination: an OTLP/HTTP endpoint, the request headers sent with every delivery to it, what the exported spans contain, and which workspaces it covers. A destination belongs to an organization. A workspace's spans go to every enabled destination that covers it.

  - `type: "telemetry_destination"`

  - `id: string`

    The unique ID of the destination (`tdst_...`).

  - `created_at: string`

    Time the destination was created.

    format: date-time

  - `delivery_health: TelemetryDestinationDeliveryHealth`

    The most recent delivery results for this destination.

    - `traces: TelemetryDestinationSignalDeliveryHealth`

      The most recent results of the deliveries of spans to this destination.

      - `last_error: string or null`

        A message that describes the most recent failed delivery to the destination, or `null` if no delivery has failed yet.

        Examples are `temporary DNS failure`, `TLS failure`, `timeout`, `connection failure`, `invalid address`, `HTTP error (status 503)`, and `redirect (status 301)`. The message is `invalid address` both for a hostname that doesn't exist and for an address that isn't publicly routable. It never contains the endpoint's response body, a header value, a network address, or TLS details.

        `last_error` and `last_error_at` always change together. A later successful delivery doesn't clear them. If `last_success_at` is later than `last_error_at`, a delivery has succeeded since this failure.

        See the [OpenTelemetry export guide](https://platform.claude.com/docs/en/manage-claude/opentelemetry/api?sdk=http#delivery-errors) to learn the likely cause of each error.

      - `last_error_at: string or null`

        Time of the failure that `last_error` describes. Changes together with `last_error`. Null until a delivery first fails.

        format: date-time

      - `last_success_at: string or null`

        Time of the most recent successful delivery to the destination, or `null` if no delivery has succeeded yet.

        format: date-time

  - `display_name: string or null`

    Human-readable name for the destination. Null when none was set.

  - `endpoint_url: string`

    The base URL of the destination's OTLP/HTTP endpoint, exactly as registered.

    The API appends the per-signal path, such as `/v1/traces`, on delivery, unless `traces.endpoint_url` is set.

  - `header_names: array of string`

    Names of the registered request headers. Header values are write-only and are never returned.

  - `state: TelemetryDestinationState`

    Whether the destination receives deliveries.

    - `TelemetryDestinationStateEnabled object`

      The telemetry destination receives the spans of the workspaces that it covers.

      - `type: "enabled"`

    - `TelemetryDestinationStateDisabled object`

      The API doesn't deliver anything to the telemetry destination.

      Spans produced while it is disabled aren't delivered later.

      - `type: "disabled"`

      - `reason: TelemetryDestinationDisabledReason`

        Whether a caller or the API disabled the destination and, when the API did, why. Read-only.

        - `TelemetryDestinationDisabledReasonCaller object`

          A caller disabled the destination with an update that set `state` to `disabled`.

          - `type: "caller"`

        - `TelemetryDestinationDisabledReasonSustainedFailure object`

          The API disabled the destination because deliveries to it failed, with no successful delivery in between, for longer than a threshold that Anthropic configures and that is not part of this contract. The reason is `invalid_address` instead when the most recent failed delivery failed with an invalid address.

          - `type: "sustained_failure"`

        - `TelemetryDestinationDisabledReasonInvalidAddress object`

          The API disabled the destination because deliveries to it failed for longer than the same threshold as for `sustained_failure`, and the most recent failed delivery failed with an invalid address: the DNS answer says that the endpoint's hostname doesn't exist or doesn't have an address, or the address that the API would connect to isn't publicly routable or is reserved, for example a loopback, link-local, private-network, or cloud-metadata address. The API doesn't connect to such an address, and retries the delivery a bounded number of times as it does after a timeout. A timeout or a server failure of the DNS lookup is a temporary DNS failure instead, not an invalid address.

          - `type: "invalid_address"`

        - `TelemetryDestinationDisabledReasonRedirect object`

          The API disabled the destination because the endpoint answered a delivery with a 3xx status. Redirects are never followed, and one such answer disables the destination at once.

          - `type: "redirect"`

  - `traces: TelemetryDestinationTraces`

    The destination's settings for the traces it receives.

    - `content_mode: TelemetryDestinationContentMode`

      What the exported spans contain.

      - `"metadata_only"`

        The spans contain identifiers, timing, status, token counts, and similar metadata. They don't contain prompt text, completion text, or tool inputs and outputs.

      - `"content"`

        The spans contain the same metadata as `metadata_only`, plus message and tool content.

        An organization with a data-handling restriction, such as under HIPAA, can't choose this mode. The API exports only metadata for such an organization, even to a destination that already has `content`.

    - `enabled: boolean`

      Whether the destination receives traces. A destination whose `enabled` is false keeps its other settings.

    - `endpoint_url: string or null`

      The full URL that the API posts traces to, exactly as registered, or `null` if the destination doesn't have one.

      When it is `null`, the API posts traces to the destination's `endpoint_url` with `/v1/traces` appended.

    - `max_content_bytes: number or null`

      The most bytes of content that one exported span can contain, or `null` if only the API's maximum applies.

      Content means model prompts and responses, and tool inputs and outputs. The API shortens longer content to this size before it delivers the span. A destination whose `content_mode` is `metadata_only` keeps this value. It applies once `content_mode` is `content`.

      format: int32

  - `updated_at: string`

    Time of the last change to the destination's configuration or state. Changes to `delivery_health` don't change it.

    An update that sets a header value always changes it, even when the value is the same as before. Adding or removing a single workspace on the destination's list doesn't change it. An update that changes the list does.

    format: date-time

  - `workspaces: TelemetryDestinationWorkspaces`

    Which of the organization's workspaces the destination covers.

    - `TelemetryDestinationWorkspacesAll object`

      The destination covers every workspace of the organization, including the default workspace, archived workspaces, and workspaces created later. It doesn't have a list.

      - `type: "all"`

    - `TelemetryDestinationWorkspacesInclude object`

      The destination covers the workspaces on its list, and no others.

      - `type: "include"`

    - `TelemetryDestinationWorkspacesExclude object`

      The destination covers every workspace of the organization except the workspaces on its list. A workspace created later is covered until it is added to the list.

      - `type: "exclude"`

### Example

```bash
curl https://api.anthropic.com/v1/organizations/telemetry_destinations/$DESTINATION_ID \
    -H 'anthropic-version: 2026-10-21' \
    -H "Authorization: Bearer $ANTHROPIC_API_KEY"
```

#### Response (200)

```json
{
  "id": "id",
  "created_at": "2019-12-27T18:11:19.117Z",
  "delivery_health": {
    "traces": {
      "last_error": "last_error",
      "last_error_at": "2019-12-27T18:11:19.117Z",
      "last_success_at": "2019-12-27T18:11:19.117Z"
    }
  },
  "display_name": "display_name",
  "endpoint_url": "endpoint_url",
  "header_names": [
    "string"
  ],
  "state": {
    "type": "enabled"
  },
  "traces": {
    "content_mode": "metadata_only",
    "enabled": true,
    "endpoint_url": "endpoint_url",
    "max_content_bytes": 0
  },
  "type": "telemetry_destination",
  "updated_at": "2019-12-27T18:11:19.117Z",
  "workspaces": {
    "type": "all"
  }
}
```

### Example (Claude Platform on AWS)

```bash
curl https://aws-external-anthropic.$AWS_REGION.api.aws/v1/organizations/telemetry_destinations/$DESTINATION_ID \
    -H 'anthropic-version: 2026-10-21' \
    --aws-sigv4 "aws:amz:$AWS_REGION:aws-external-anthropic" \
    --user "$AWS_ACCESS_KEY_ID:$AWS_SECRET_ACCESS_KEY" \
    -H "x-amz-security-token: $AWS_SESSION_TOKEN" \
    -H "anthropic-workspace-id: $ANTHROPIC_AWS_WORKSPACE_ID"
```

### Example (Google Cloud, Anthropic managed)

```bash
curl https://claude.googleapis.com/v1/projects/$ANTHROPIC_GOOGLE_CLOUD_PROJECT/locations/global/claudeOrganization/invoke/v1/organizations/telemetry_destinations/$DESTINATION_ID \
    -H 'anthropic-version: 2026-10-21' \
    -H "Authorization: Bearer $(gcloud auth application-default print-access-token)"
```

## Update a Telemetry Destination

**POST** `/v1/organizations/telemetry_destinations/{destination_id}`

Change a telemetry destination's settings, its state, or which workspaces it covers.

Send at least one field. Omitted fields keep their stored values, except the registered headers, which a change of the endpoint's hostname or port removes. Only `display_name`, `traces`, `traces.endpoint_url`, `traces.content_mode`, `traces.max_content_bytes`, and individual `headers` values accept `null`.

If another request changes the destination while the update runs, the API returns a 409 `conflict_error`. Read the destination again, then retry the update.

See the [OpenTelemetry export guide](https://platform.claude.com/docs/en/manage-claude/opentelemetry/api?sdk=http#delivery-and-health) to learn more about changing a destination.

### Path parameters

- `destination_id: string`

  ID of the destination (`tdst_...`).

### Headers

- `"anthropic-version": optional string`

  The version of the Claude API you want to use.

  Read more about versioning and our version history [here](https://platform.claude.com/docs/en/api/versioning?sdk=http).

### Body parameters

- `display_name: optional string or null`

  New human-readable name, 1 to 255 characters. Null clears it.

- `endpoint_url: optional string`

  The new base URL of the destination's OTLP/HTTP endpoint. The same rules as on create apply.

  A change of hostname or port first removes every registered header, so send the headers for the new endpoint in the same request. When the destination has a `traces.endpoint_url`, such a change must also set `traces.endpoint_url` to a URL with the new hostname and port, or to `null`. A change of the path alone keeps the headers.

  maxLength: 2048

- `headers: optional map[string] or null`

  Headers to set or remove. The API merges them into the destination's headers by name.

  Names compare case-insensitively. A string value sets or replaces that header. A `null` value removes it. Headers that you omit don't change. The field itself can't be `null`.

  A request that sets a header value must also include `endpoint_url`. The current URL is accepted.

  The resulting set must stay within the same limits as on create. When the request sets a value, each stored value that it doesn't set counts as 4,096 bytes toward the 16,384-byte limit, because you can't read its real length. So to change one header of a destination that has four or more other headers, send the values of the others again in the same request.

- `state: optional TelemetryDestinationStateParams`

  Whether the destination receives deliveries after the update. The field can't be `null`.

  - `TelemetryDestinationStateEnabledParams object`

    Start deliveries to the telemetry destination again.

    This doesn't reset `delivery_health`.

    - `type: "enabled"`

  - `TelemetryDestinationStateDisabledParams object`

    Stop deliveries to the telemetry destination.

    Spans produced while it is disabled aren't delivered later. A destination that is already disabled keeps its `reason`.

    - `type: "disabled"`

- `traces: optional TelemetryDestinationTracesParams or null`

  The traces settings to change. Omitted settings keep their stored values.

  `null` sets every traces setting to its create default.

  - `content_mode: optional TelemetryDestinationContentMode or null`

    What the exported spans contain. Defaults to `metadata_only` on create.

    On update, `null` sets `metadata_only`.

    - `"metadata_only"`

      The spans contain identifiers, timing, status, token counts, and similar metadata. They don't contain prompt text, completion text, or tool inputs and outputs.

    - `"content"`

      The spans contain the same metadata as `metadata_only`, plus message and tool content.

      An organization with a data-handling restriction, such as under HIPAA, can't choose this mode. The API exports only metadata for such an organization, even to a destination that already has `content`.

  - `enabled: optional boolean`

    Whether the destination receives traces. Defaults to true on create. It cannot be null.

  - `endpoint_url: optional string or null`

    The full URL of your collector's traces endpoint, for a collector that takes traces on a path other than `/v1/traces`. The API posts traces to it exactly as given and appends nothing.

    The same rules as for the destination's `endpoint_url` apply, except that any path is allowed. It must have the same scheme, host, and port as the destination's `endpoint_url`. At most 2,048 characters.

    On create, `null` is the same as leaving it out. On update, `null` removes it. The API then posts traces to the destination's `endpoint_url` with `/v1/traces` appended. A change of this URL alone keeps the registered headers.

    maxLength: 2048

  - `max_content_bytes: optional number or null`

    The most bytes of content that one exported span can contain, from 1 up to the API's maximum. `null` sets no bound, so only the API's maximum applies.

    On create, leaving it out is the same as `null`. The error for a value above the maximum states the maximum.

    format: int32

- `workspaces: optional TelemetryDestinationWorkspacesParams`

  The new workspace scope, in the same form as on create. The field can't be `null`.

  The API refuses an update that changes the type or sends `workspace_ids` while the destination's list has more than 750 workspaces.

  - `TelemetryDestinationWorkspacesAllParams object`

    Cover every workspace of the organization. Doesn't take `workspace_ids`.

    An update that sets `all` empties the destination's workspace list.

    - `type: "all"`

  - `TelemetryDestinationWorkspacesIncludeParams object`

    Cover only the workspaces on the list.

    - `type: "include"`

    - `workspace_ids: optional array of string`

      The IDs of the workspaces on the destination's list (`wrkspc_...`). At most 100 per request.

      On create, these workspaces become the destination's list. If you leave `workspace_ids` out, the list starts empty. If the API refuses one of the IDs, it doesn't create the destination.

      On update, `workspace_ids` replaces the whole list. A workspace that stays on the list keeps its entry and its `created_at`. An empty array empties the list. If you leave `workspace_ids` out and the type stays the same, the list doesn't change. If you leave it out and the type changes, the new list starts empty. After a change to `include` without `workspace_ids`, the destination doesn't cover any workspace until one is added. After a change to `exclude` without `workspace_ids`, it covers every workspace.

      An ID sent more than once is added once. An archived workspace can't be added to a list. An update can keep an archived workspace that is already on the list.

  - `TelemetryDestinationWorkspacesExcludeParams object`

    Cover every workspace of the organization except the workspaces on the list.

    - `type: "exclude"`

    - `workspace_ids: optional array of string`

      The IDs of the workspaces on the destination's list (`wrkspc_...`). At most 100 per request.

      On create, these workspaces become the destination's list. If you leave `workspace_ids` out, the list starts empty. If the API refuses one of the IDs, it doesn't create the destination.

      On update, `workspace_ids` replaces the whole list. A workspace that stays on the list keeps its entry and its `created_at`. An empty array empties the list. If you leave `workspace_ids` out and the type stays the same, the list doesn't change. If you leave it out and the type changes, the new list starts empty. After a change to `include` without `workspace_ids`, the destination doesn't cover any workspace until one is added. After a change to `exclude` without `workspace_ids`, it covers every workspace.

      An ID sent more than once is added once. An archived workspace can't be added to a list. An update can keep an archived workspace that is already on the list.

### Returns

- `TelemetryDestination object`

  An OpenTelemetry destination: an OTLP/HTTP endpoint, the request headers sent with every delivery to it, what the exported spans contain, and which workspaces it covers. A destination belongs to an organization. A workspace's spans go to every enabled destination that covers it.

  - `type: "telemetry_destination"`

  - `id: string`

    The unique ID of the destination (`tdst_...`).

  - `created_at: string`

    Time the destination was created.

    format: date-time

  - `delivery_health: TelemetryDestinationDeliveryHealth`

    The most recent delivery results for this destination.

    - `traces: TelemetryDestinationSignalDeliveryHealth`

      The most recent results of the deliveries of spans to this destination.

      - `last_error: string or null`

        A message that describes the most recent failed delivery to the destination, or `null` if no delivery has failed yet.

        Examples are `temporary DNS failure`, `TLS failure`, `timeout`, `connection failure`, `invalid address`, `HTTP error (status 503)`, and `redirect (status 301)`. The message is `invalid address` both for a hostname that doesn't exist and for an address that isn't publicly routable. It never contains the endpoint's response body, a header value, a network address, or TLS details.

        `last_error` and `last_error_at` always change together. A later successful delivery doesn't clear them. If `last_success_at` is later than `last_error_at`, a delivery has succeeded since this failure.

        See the [OpenTelemetry export guide](https://platform.claude.com/docs/en/manage-claude/opentelemetry/api?sdk=http#delivery-errors) to learn the likely cause of each error.

      - `last_error_at: string or null`

        Time of the failure that `last_error` describes. Changes together with `last_error`. Null until a delivery first fails.

        format: date-time

      - `last_success_at: string or null`

        Time of the most recent successful delivery to the destination, or `null` if no delivery has succeeded yet.

        format: date-time

  - `display_name: string or null`

    Human-readable name for the destination. Null when none was set.

  - `endpoint_url: string`

    The base URL of the destination's OTLP/HTTP endpoint, exactly as registered.

    The API appends the per-signal path, such as `/v1/traces`, on delivery, unless `traces.endpoint_url` is set.

  - `header_names: array of string`

    Names of the registered request headers. Header values are write-only and are never returned.

  - `state: TelemetryDestinationState`

    Whether the destination receives deliveries.

    - `TelemetryDestinationStateEnabled object`

      The telemetry destination receives the spans of the workspaces that it covers.

      - `type: "enabled"`

    - `TelemetryDestinationStateDisabled object`

      The API doesn't deliver anything to the telemetry destination.

      Spans produced while it is disabled aren't delivered later.

      - `type: "disabled"`

      - `reason: TelemetryDestinationDisabledReason`

        Whether a caller or the API disabled the destination and, when the API did, why. Read-only.

        - `TelemetryDestinationDisabledReasonCaller object`

          A caller disabled the destination with an update that set `state` to `disabled`.

          - `type: "caller"`

        - `TelemetryDestinationDisabledReasonSustainedFailure object`

          The API disabled the destination because deliveries to it failed, with no successful delivery in between, for longer than a threshold that Anthropic configures and that is not part of this contract. The reason is `invalid_address` instead when the most recent failed delivery failed with an invalid address.

          - `type: "sustained_failure"`

        - `TelemetryDestinationDisabledReasonInvalidAddress object`

          The API disabled the destination because deliveries to it failed for longer than the same threshold as for `sustained_failure`, and the most recent failed delivery failed with an invalid address: the DNS answer says that the endpoint's hostname doesn't exist or doesn't have an address, or the address that the API would connect to isn't publicly routable or is reserved, for example a loopback, link-local, private-network, or cloud-metadata address. The API doesn't connect to such an address, and retries the delivery a bounded number of times as it does after a timeout. A timeout or a server failure of the DNS lookup is a temporary DNS failure instead, not an invalid address.

          - `type: "invalid_address"`

        - `TelemetryDestinationDisabledReasonRedirect object`

          The API disabled the destination because the endpoint answered a delivery with a 3xx status. Redirects are never followed, and one such answer disables the destination at once.

          - `type: "redirect"`

  - `traces: TelemetryDestinationTraces`

    The destination's settings for the traces it receives.

    - `content_mode: TelemetryDestinationContentMode`

      What the exported spans contain.

      - `"metadata_only"`

        The spans contain identifiers, timing, status, token counts, and similar metadata. They don't contain prompt text, completion text, or tool inputs and outputs.

      - `"content"`

        The spans contain the same metadata as `metadata_only`, plus message and tool content.

        An organization with a data-handling restriction, such as under HIPAA, can't choose this mode. The API exports only metadata for such an organization, even to a destination that already has `content`.

    - `enabled: boolean`

      Whether the destination receives traces. A destination whose `enabled` is false keeps its other settings.

    - `endpoint_url: string or null`

      The full URL that the API posts traces to, exactly as registered, or `null` if the destination doesn't have one.

      When it is `null`, the API posts traces to the destination's `endpoint_url` with `/v1/traces` appended.

    - `max_content_bytes: number or null`

      The most bytes of content that one exported span can contain, or `null` if only the API's maximum applies.

      Content means model prompts and responses, and tool inputs and outputs. The API shortens longer content to this size before it delivers the span. A destination whose `content_mode` is `metadata_only` keeps this value. It applies once `content_mode` is `content`.

      format: int32

  - `updated_at: string`

    Time of the last change to the destination's configuration or state. Changes to `delivery_health` don't change it.

    An update that sets a header value always changes it, even when the value is the same as before. Adding or removing a single workspace on the destination's list doesn't change it. An update that changes the list does.

    format: date-time

  - `workspaces: TelemetryDestinationWorkspaces`

    Which of the organization's workspaces the destination covers.

    - `TelemetryDestinationWorkspacesAll object`

      The destination covers every workspace of the organization, including the default workspace, archived workspaces, and workspaces created later. It doesn't have a list.

      - `type: "all"`

    - `TelemetryDestinationWorkspacesInclude object`

      The destination covers the workspaces on its list, and no others.

      - `type: "include"`

    - `TelemetryDestinationWorkspacesExclude object`

      The destination covers every workspace of the organization except the workspaces on its list. A workspace created later is covered until it is added to the list.

      - `type: "exclude"`

### Example

```bash
curl https://api.anthropic.com/v1/organizations/telemetry_destinations/$DESTINATION_ID \
    -H 'Content-Type: application/json' \
    -H 'anthropic-version: 2026-10-21' \
    -H "Authorization: Bearer $ANTHROPIC_API_KEY" \
    -d '{}'
```

#### Response (200)

```json
{
  "id": "id",
  "created_at": "2019-12-27T18:11:19.117Z",
  "delivery_health": {
    "traces": {
      "last_error": "last_error",
      "last_error_at": "2019-12-27T18:11:19.117Z",
      "last_success_at": "2019-12-27T18:11:19.117Z"
    }
  },
  "display_name": "display_name",
  "endpoint_url": "endpoint_url",
  "header_names": [
    "string"
  ],
  "state": {
    "type": "enabled"
  },
  "traces": {
    "content_mode": "metadata_only",
    "enabled": true,
    "endpoint_url": "endpoint_url",
    "max_content_bytes": 0
  },
  "type": "telemetry_destination",
  "updated_at": "2019-12-27T18:11:19.117Z",
  "workspaces": {
    "type": "all"
  }
}
```

### Example (Claude Platform on AWS)

```bash
curl https://aws-external-anthropic.$AWS_REGION.api.aws/v1/organizations/telemetry_destinations/$DESTINATION_ID \
    -H 'Content-Type: application/json' \
    -H 'anthropic-version: 2026-10-21' \
    --aws-sigv4 "aws:amz:$AWS_REGION:aws-external-anthropic" \
    --user "$AWS_ACCESS_KEY_ID:$AWS_SECRET_ACCESS_KEY" \
    -H "x-amz-security-token: $AWS_SESSION_TOKEN" \
    -H "anthropic-workspace-id: $ANTHROPIC_AWS_WORKSPACE_ID" \
    -d '{}'
```

### Example (Google Cloud, Anthropic managed)

```bash
curl https://claude.googleapis.com/v1/projects/$ANTHROPIC_GOOGLE_CLOUD_PROJECT/locations/global/claudeOrganization/invoke/v1/organizations/telemetry_destinations/$DESTINATION_ID \
    -H 'Content-Type: application/json' \
    -H 'anthropic-version: 2026-10-21' \
    -H "Authorization: Bearer $(gcloud auth application-default print-access-token)" \
    -d '{}'
```

## Delete a Telemetry Destination

**DELETE** `/v1/organizations/telemetry_destinations/{destination_id}`

Delete a destination and its workspace list.

The API stops sending spans to the destination. The spans of the workspaces it covered still go to the other destinations that cover them. A deleted destination can't be read, listed, or restored.

See the [OpenTelemetry export guide](https://platform.claude.com/docs/en/manage-claude/opentelemetry/api?sdk=http#delivery-and-health) to learn more about managing a destination.

### Path parameters

- `destination_id: string`

  ID of the destination (`tdst_...`).

### Headers

- `"anthropic-version": optional string`

  The version of the Claude API you want to use.

  Read more about versioning and our version history [here](https://platform.claude.com/docs/en/api/versioning?sdk=http).

### Returns

- `DeletedTelemetryDestination object`

  Confirmation that a destination was deleted.

  - `type: "telemetry_destination_deleted"`

  - `telemetry_destination_id: string`

    ID of the deleted destination (`tdst_...`).

### Example

```bash
curl https://api.anthropic.com/v1/organizations/telemetry_destinations/$DESTINATION_ID \
    -X DELETE \
    -H 'anthropic-version: 2026-10-21' \
    -H "Authorization: Bearer $ANTHROPIC_API_KEY"
```

#### Response (200)

```json
{
  "telemetry_destination_id": "telemetry_destination_id",
  "type": "telemetry_destination_deleted"
}
```

### Example (Claude Platform on AWS)

```bash
curl https://aws-external-anthropic.$AWS_REGION.api.aws/v1/organizations/telemetry_destinations/$DESTINATION_ID \
    -X DELETE \
    -H 'anthropic-version: 2026-10-21' \
    --aws-sigv4 "aws:amz:$AWS_REGION:aws-external-anthropic" \
    --user "$AWS_ACCESS_KEY_ID:$AWS_SECRET_ACCESS_KEY" \
    -H "x-amz-security-token: $AWS_SESSION_TOKEN" \
    -H "anthropic-workspace-id: $ANTHROPIC_AWS_WORKSPACE_ID"
```

### Example (Google Cloud, Anthropic managed)

```bash
curl https://claude.googleapis.com/v1/projects/$ANTHROPIC_GOOGLE_CLOUD_PROJECT/locations/global/claudeOrganization/invoke/v1/organizations/telemetry_destinations/$DESTINATION_ID \
    -X DELETE \
    -H 'anthropic-version: 2026-10-21' \
    -H "Authorization: Bearer $(gcloud auth application-default print-access-token)"
```

## Test a Telemetry Destination

**POST** `/v1/organizations/telemetry_destinations/{destination_id}/test`

Send one test span, named `anthropic.test`, to the destination with its registered headers, once and without retries, and report the destination's answer. The response is 200 whether or not the destination answered with a 2xx status: its `result` has the type `success`, or the type `failure` and the reason in `error`. The destination's configuration, `state` and `delivery_health` do not change. A disabled destination can be tested too. Wait 10 seconds between tests of one destination; a request that comes sooner may be answered with status 429.

### Path parameters

- `destination_id: string`

  ID of the destination to test (starts with `tdst_`).

### Headers

- `"anthropic-version": optional string`

  The version of the Claude API you want to use.

  Read more about versioning and our version history [here](https://platform.claude.com/docs/en/api/versioning?sdk=http).

### Returns

- `TelemetryDestinationTestResponse object`

  The result of one test span sent to a destination.

  - `type: "telemetry_destination_test"`

  - `result: TelemetryDestinationTestResult`

    How the test went: `success` when the destination answered with a 2xx status, else `failure` with the reason.

    - `TelemetryDestinationTestSuccess object`

      The destination answered the test span with a 2xx status.

      - `type: "success"`

    - `TelemetryDestinationTestFailure object`

      The test span was not delivered.

      - `type: "failure"`

      - `error: string`

        A message that describes why the test span was not delivered, including the HTTP status code when the destination returned one. Examples: `HTTP error (status 403)`, `timeout`, `TLS failure`. It has the same form as the destination's `delivery_health.last_error` and never contains the destination's response body, any header value, a network address, or TLS details.

### Example

```bash
curl https://api.anthropic.com/v1/organizations/telemetry_destinations/$DESTINATION_ID/test \
    -X POST \
    -H 'Content-Length: 0' \
    -H 'anthropic-version: 2026-10-21' \
    -H "Authorization: Bearer $ANTHROPIC_API_KEY"
```

#### Response (200)

```json
{
  "result": {
    "type": "success"
  },
  "type": "telemetry_destination_test"
}
```

### Example (Claude Platform on AWS)

```bash
curl https://aws-external-anthropic.$AWS_REGION.api.aws/v1/organizations/telemetry_destinations/$DESTINATION_ID/test \
    -X POST \
    -H 'anthropic-version: 2026-10-21' \
    --aws-sigv4 "aws:amz:$AWS_REGION:aws-external-anthropic" \
    --user "$AWS_ACCESS_KEY_ID:$AWS_SECRET_ACCESS_KEY" \
    -H "x-amz-security-token: $AWS_SESSION_TOKEN" \
    -H "anthropic-workspace-id: $ANTHROPIC_AWS_WORKSPACE_ID"
```

### Example (Google Cloud, Anthropic managed)

```bash
curl https://claude.googleapis.com/v1/projects/$ANTHROPIC_GOOGLE_CLOUD_PROJECT/locations/global/claudeOrganization/invoke/v1/organizations/telemetry_destinations/$DESTINATION_ID/test \
    -X POST \
    -H 'Content-Length: 0' \
    -H 'anthropic-version: 2026-10-21' \
    -H "Authorization: Bearer $(gcloud auth application-default print-access-token)"
```

## Domain types

### Deleted Telemetry Destination

- `DeletedTelemetryDestination object`

  Confirmation that a destination was deleted.

  - `type: "telemetry_destination_deleted"`

  - `telemetry_destination_id: string`

    ID of the deleted destination (`tdst_...`).

### Telemetry Destination

- `TelemetryDestination object`

  An OpenTelemetry destination: an OTLP/HTTP endpoint, the request headers sent with every delivery to it, what the exported spans contain, and which workspaces it covers. A destination belongs to an organization. A workspace's spans go to every enabled destination that covers it.

  - `type: "telemetry_destination"`

  - `id: string`

    The unique ID of the destination (`tdst_...`).

  - `created_at: string`

    Time the destination was created.

    format: date-time

  - `delivery_health: TelemetryDestinationDeliveryHealth`

    The most recent delivery results for this destination.

    - `traces: TelemetryDestinationSignalDeliveryHealth`

      The most recent results of the deliveries of spans to this destination.

      - `last_error: string or null`

        A message that describes the most recent failed delivery to the destination, or `null` if no delivery has failed yet.

        Examples are `temporary DNS failure`, `TLS failure`, `timeout`, `connection failure`, `invalid address`, `HTTP error (status 503)`, and `redirect (status 301)`. The message is `invalid address` both for a hostname that doesn't exist and for an address that isn't publicly routable. It never contains the endpoint's response body, a header value, a network address, or TLS details.

        `last_error` and `last_error_at` always change together. A later successful delivery doesn't clear them. If `last_success_at` is later than `last_error_at`, a delivery has succeeded since this failure.

        See the [OpenTelemetry export guide](https://platform.claude.com/docs/en/manage-claude/opentelemetry/api?sdk=http#delivery-errors) to learn the likely cause of each error.

      - `last_error_at: string or null`

        Time of the failure that `last_error` describes. Changes together with `last_error`. Null until a delivery first fails.

        format: date-time

      - `last_success_at: string or null`

        Time of the most recent successful delivery to the destination, or `null` if no delivery has succeeded yet.

        format: date-time

  - `display_name: string or null`

    Human-readable name for the destination. Null when none was set.

  - `endpoint_url: string`

    The base URL of the destination's OTLP/HTTP endpoint, exactly as registered.

    The API appends the per-signal path, such as `/v1/traces`, on delivery, unless `traces.endpoint_url` is set.

  - `header_names: array of string`

    Names of the registered request headers. Header values are write-only and are never returned.

  - `state: TelemetryDestinationState`

    Whether the destination receives deliveries.

    - `TelemetryDestinationStateEnabled object`

      The telemetry destination receives the spans of the workspaces that it covers.

      - `type: "enabled"`

    - `TelemetryDestinationStateDisabled object`

      The API doesn't deliver anything to the telemetry destination.

      Spans produced while it is disabled aren't delivered later.

      - `type: "disabled"`

      - `reason: TelemetryDestinationDisabledReason`

        Whether a caller or the API disabled the destination and, when the API did, why. Read-only.

        - `TelemetryDestinationDisabledReasonCaller object`

          A caller disabled the destination with an update that set `state` to `disabled`.

          - `type: "caller"`

        - `TelemetryDestinationDisabledReasonSustainedFailure object`

          The API disabled the destination because deliveries to it failed, with no successful delivery in between, for longer than a threshold that Anthropic configures and that is not part of this contract. The reason is `invalid_address` instead when the most recent failed delivery failed with an invalid address.

          - `type: "sustained_failure"`

        - `TelemetryDestinationDisabledReasonInvalidAddress object`

          The API disabled the destination because deliveries to it failed for longer than the same threshold as for `sustained_failure`, and the most recent failed delivery failed with an invalid address: the DNS answer says that the endpoint's hostname doesn't exist or doesn't have an address, or the address that the API would connect to isn't publicly routable or is reserved, for example a loopback, link-local, private-network, or cloud-metadata address. The API doesn't connect to such an address, and retries the delivery a bounded number of times as it does after a timeout. A timeout or a server failure of the DNS lookup is a temporary DNS failure instead, not an invalid address.

          - `type: "invalid_address"`

        - `TelemetryDestinationDisabledReasonRedirect object`

          The API disabled the destination because the endpoint answered a delivery with a 3xx status. Redirects are never followed, and one such answer disables the destination at once.

          - `type: "redirect"`

  - `traces: TelemetryDestinationTraces`

    The destination's settings for the traces it receives.

    - `content_mode: TelemetryDestinationContentMode`

      What the exported spans contain.

      - `"metadata_only"`

        The spans contain identifiers, timing, status, token counts, and similar metadata. They don't contain prompt text, completion text, or tool inputs and outputs.

      - `"content"`

        The spans contain the same metadata as `metadata_only`, plus message and tool content.

        An organization with a data-handling restriction, such as under HIPAA, can't choose this mode. The API exports only metadata for such an organization, even to a destination that already has `content`.

    - `enabled: boolean`

      Whether the destination receives traces. A destination whose `enabled` is false keeps its other settings.

    - `endpoint_url: string or null`

      The full URL that the API posts traces to, exactly as registered, or `null` if the destination doesn't have one.

      When it is `null`, the API posts traces to the destination's `endpoint_url` with `/v1/traces` appended.

    - `max_content_bytes: number or null`

      The most bytes of content that one exported span can contain, or `null` if only the API's maximum applies.

      Content means model prompts and responses, and tool inputs and outputs. The API shortens longer content to this size before it delivers the span. A destination whose `content_mode` is `metadata_only` keeps this value. It applies once `content_mode` is `content`.

      format: int32

  - `updated_at: string`

    Time of the last change to the destination's configuration or state. Changes to `delivery_health` don't change it.

    An update that sets a header value always changes it, even when the value is the same as before. Adding or removing a single workspace on the destination's list doesn't change it. An update that changes the list does.

    format: date-time

  - `workspaces: TelemetryDestinationWorkspaces`

    Which of the organization's workspaces the destination covers.

    - `TelemetryDestinationWorkspacesAll object`

      The destination covers every workspace of the organization, including the default workspace, archived workspaces, and workspaces created later. It doesn't have a list.

      - `type: "all"`

    - `TelemetryDestinationWorkspacesInclude object`

      The destination covers the workspaces on its list, and no others.

      - `type: "include"`

    - `TelemetryDestinationWorkspacesExclude object`

      The destination covers every workspace of the organization except the workspaces on its list. A workspace created later is covered until it is added to the list.

      - `type: "exclude"`

### Telemetry Destination Content Mode

- `TelemetryDestinationContentMode = "metadata_only" or "content"`

  What the spans that the API exports to a telemetry destination contain.

  See the [OpenTelemetry export guide](https://platform.claude.com/docs/en/manage-claude/opentelemetry?sdk=http#choose-a-content-mode) to learn what the spans contain in each content mode.

  - `"metadata_only"`

    The spans contain identifiers, timing, status, token counts, and similar metadata. They don't contain prompt text, completion text, or tool inputs and outputs.

  - `"content"`

    The spans contain the same metadata as `metadata_only`, plus message and tool content.

    An organization with a data-handling restriction, such as under HIPAA, can't choose this mode. The API exports only metadata for such an organization, even to a destination that already has `content`.

### Telemetry Destination Delivery Health

- `TelemetryDestinationDeliveryHealth object`

  The most recent delivery results that the API records for a telemetry destination.

  Changes to the destination's configuration or state don't reset these fields. Changes to these fields don't change `updated_at`. The values can lag behind the latest deliveries.

  See the [OpenTelemetry export guide](https://platform.claude.com/docs/en/manage-claude/opentelemetry/api?sdk=http#delivery-and-health) to learn how the API delivers spans and when it disables a destination.

  - `traces: TelemetryDestinationSignalDeliveryHealth`

    The most recent results of the deliveries of spans to this destination.

    - `last_error: string or null`

      A message that describes the most recent failed delivery to the destination, or `null` if no delivery has failed yet.

      Examples are `temporary DNS failure`, `TLS failure`, `timeout`, `connection failure`, `invalid address`, `HTTP error (status 503)`, and `redirect (status 301)`. The message is `invalid address` both for a hostname that doesn't exist and for an address that isn't publicly routable. It never contains the endpoint's response body, a header value, a network address, or TLS details.

      `last_error` and `last_error_at` always change together. A later successful delivery doesn't clear them. If `last_success_at` is later than `last_error_at`, a delivery has succeeded since this failure.

      See the [OpenTelemetry export guide](https://platform.claude.com/docs/en/manage-claude/opentelemetry/api?sdk=http#delivery-errors) to learn the likely cause of each error.

    - `last_error_at: string or null`

      Time of the failure that `last_error` describes. Changes together with `last_error`. Null until a delivery first fails.

      format: date-time

    - `last_success_at: string or null`

      Time of the most recent successful delivery to the destination, or `null` if no delivery has succeeded yet.

      format: date-time

### Telemetry Destination Disabled Reason

- `TelemetryDestinationDisabledReason = TelemetryDestinationDisabledReasonCaller or TelemetryDestinationDisabledReasonSustainedFailure or TelemetryDestinationDisabledReasonInvalidAddress or TelemetryDestinationDisabledReasonRedirect`

  Why the destination is disabled: `caller` when a caller disabled it, or the reason the API disabled it automatically (`sustained_failure`, `invalid_address`, or `redirect`). Every automatic disable is reversible with an update that sets `state` to `enabled`. An update that sets `disabled` on a destination that is already disabled keeps its reason.

  - `TelemetryDestinationDisabledReasonCaller object`

    A caller disabled the destination with an update that set `state` to `disabled`.

    - `type: "caller"`

  - `TelemetryDestinationDisabledReasonSustainedFailure object`

    The API disabled the destination because deliveries to it failed, with no successful delivery in between, for longer than a threshold that Anthropic configures and that is not part of this contract. The reason is `invalid_address` instead when the most recent failed delivery failed with an invalid address.

    - `type: "sustained_failure"`

  - `TelemetryDestinationDisabledReasonInvalidAddress object`

    The API disabled the destination because deliveries to it failed for longer than the same threshold as for `sustained_failure`, and the most recent failed delivery failed with an invalid address: the DNS answer says that the endpoint's hostname doesn't exist or doesn't have an address, or the address that the API would connect to isn't publicly routable or is reserved, for example a loopback, link-local, private-network, or cloud-metadata address. The API doesn't connect to such an address, and retries the delivery a bounded number of times as it does after a timeout. A timeout or a server failure of the DNS lookup is a temporary DNS failure instead, not an invalid address.

    - `type: "invalid_address"`

  - `TelemetryDestinationDisabledReasonRedirect object`

    The API disabled the destination because the endpoint answered a delivery with a 3xx status. Redirects are never followed, and one such answer disables the destination at once.

    - `type: "redirect"`

### Telemetry Destination Disabled Reason Caller

- `TelemetryDestinationDisabledReasonCaller object`

  A caller disabled the destination with an update that set `state` to `disabled`.

  - `type: "caller"`

### Telemetry Destination Disabled Reason Invalid Address

- `TelemetryDestinationDisabledReasonInvalidAddress object`

  The API disabled the destination because deliveries to it failed for longer than the same threshold as for `sustained_failure`, and the most recent failed delivery failed with an invalid address: the DNS answer says that the endpoint's hostname doesn't exist or doesn't have an address, or the address that the API would connect to isn't publicly routable or is reserved, for example a loopback, link-local, private-network, or cloud-metadata address. The API doesn't connect to such an address, and retries the delivery a bounded number of times as it does after a timeout. A timeout or a server failure of the DNS lookup is a temporary DNS failure instead, not an invalid address.

  - `type: "invalid_address"`

### Telemetry Destination Disabled Reason Redirect

- `TelemetryDestinationDisabledReasonRedirect object`

  The API disabled the destination because the endpoint answered a delivery with a 3xx status. Redirects are never followed, and one such answer disables the destination at once.

  - `type: "redirect"`

### Telemetry Destination Disabled Reason Sustained Failure

- `TelemetryDestinationDisabledReasonSustainedFailure object`

  The API disabled the destination because deliveries to it failed, with no successful delivery in between, for longer than a threshold that Anthropic configures and that is not part of this contract. The reason is `invalid_address` instead when the most recent failed delivery failed with an invalid address.

  - `type: "sustained_failure"`

### Telemetry Destination Signal Delivery Health

- `TelemetryDestinationSignalDeliveryHealth object`

  The most recent delivery results that the API records for one signal of a telemetry destination.

  Changes to the destination's configuration or state don't reset these fields. Changes to these fields don't change `updated_at`. The values can lag behind the latest deliveries.

  See the [OpenTelemetry export guide](https://platform.claude.com/docs/en/manage-claude/opentelemetry/api?sdk=http#delivery-and-health) to learn how the API delivers data and when it disables a destination.

  - `last_error: string or null`

    A message that describes the most recent failed delivery to the destination, or `null` if no delivery has failed yet.

    Examples are `temporary DNS failure`, `TLS failure`, `timeout`, `connection failure`, `invalid address`, `HTTP error (status 503)`, and `redirect (status 301)`. The message is `invalid address` both for a hostname that doesn't exist and for an address that isn't publicly routable. It never contains the endpoint's response body, a header value, a network address, or TLS details.

    `last_error` and `last_error_at` always change together. A later successful delivery doesn't clear them. If `last_success_at` is later than `last_error_at`, a delivery has succeeded since this failure.

    See the [OpenTelemetry export guide](https://platform.claude.com/docs/en/manage-claude/opentelemetry/api?sdk=http#delivery-errors) to learn the likely cause of each error.

  - `last_error_at: string or null`

    Time of the failure that `last_error` describes. Changes together with `last_error`. Null until a delivery first fails.

    format: date-time

  - `last_success_at: string or null`

    Time of the most recent successful delivery to the destination, or `null` if no delivery has succeeded yet.

    format: date-time

### Telemetry Destination State

- `TelemetryDestinationState = TelemetryDestinationStateEnabled or TelemetryDestinationStateDisabled`

  Whether a telemetry destination receives deliveries.

  A caller can set either state. The API also disables an enabled destination on its own in some cases. The `reason` of the disabled state says whether a caller or the API disabled the destination and, when the API did, why.

  See the [OpenTelemetry export guide](https://platform.claude.com/docs/en/manage-claude/opentelemetry/api?sdk=http#delivery-and-health) to learn when the API disables a destination.

  - `TelemetryDestinationStateEnabled object`

    The telemetry destination receives the spans of the workspaces that it covers.

    - `type: "enabled"`

  - `TelemetryDestinationStateDisabled object`

    The API doesn't deliver anything to the telemetry destination.

    Spans produced while it is disabled aren't delivered later.

    - `type: "disabled"`

    - `reason: TelemetryDestinationDisabledReason`

      Whether a caller or the API disabled the destination and, when the API did, why. Read-only.

      - `TelemetryDestinationDisabledReasonCaller object`

        A caller disabled the destination with an update that set `state` to `disabled`.

        - `type: "caller"`

      - `TelemetryDestinationDisabledReasonSustainedFailure object`

        The API disabled the destination because deliveries to it failed, with no successful delivery in between, for longer than a threshold that Anthropic configures and that is not part of this contract. The reason is `invalid_address` instead when the most recent failed delivery failed with an invalid address.

        - `type: "sustained_failure"`

      - `TelemetryDestinationDisabledReasonInvalidAddress object`

        The API disabled the destination because deliveries to it failed for longer than the same threshold as for `sustained_failure`, and the most recent failed delivery failed with an invalid address: the DNS answer says that the endpoint's hostname doesn't exist or doesn't have an address, or the address that the API would connect to isn't publicly routable or is reserved, for example a loopback, link-local, private-network, or cloud-metadata address. The API doesn't connect to such an address, and retries the delivery a bounded number of times as it does after a timeout. A timeout or a server failure of the DNS lookup is a temporary DNS failure instead, not an invalid address.

        - `type: "invalid_address"`

      - `TelemetryDestinationDisabledReasonRedirect object`

        The API disabled the destination because the endpoint answered a delivery with a 3xx status. Redirects are never followed, and one such answer disables the destination at once.

        - `type: "redirect"`

### Telemetry Destination State Disabled

- `TelemetryDestinationStateDisabled object`

  The API doesn't deliver anything to the telemetry destination.

  Spans produced while it is disabled aren't delivered later.

  - `type: "disabled"`

  - `reason: TelemetryDestinationDisabledReason`

    Whether a caller or the API disabled the destination and, when the API did, why. Read-only.

    - `TelemetryDestinationDisabledReasonCaller object`

      A caller disabled the destination with an update that set `state` to `disabled`.

      - `type: "caller"`

    - `TelemetryDestinationDisabledReasonSustainedFailure object`

      The API disabled the destination because deliveries to it failed, with no successful delivery in between, for longer than a threshold that Anthropic configures and that is not part of this contract. The reason is `invalid_address` instead when the most recent failed delivery failed with an invalid address.

      - `type: "sustained_failure"`

    - `TelemetryDestinationDisabledReasonInvalidAddress object`

      The API disabled the destination because deliveries to it failed for longer than the same threshold as for `sustained_failure`, and the most recent failed delivery failed with an invalid address: the DNS answer says that the endpoint's hostname doesn't exist or doesn't have an address, or the address that the API would connect to isn't publicly routable or is reserved, for example a loopback, link-local, private-network, or cloud-metadata address. The API doesn't connect to such an address, and retries the delivery a bounded number of times as it does after a timeout. A timeout or a server failure of the DNS lookup is a temporary DNS failure instead, not an invalid address.

      - `type: "invalid_address"`

    - `TelemetryDestinationDisabledReasonRedirect object`

      The API disabled the destination because the endpoint answered a delivery with a 3xx status. Redirects are never followed, and one such answer disables the destination at once.

      - `type: "redirect"`

### Telemetry Destination State Disabled Params

- `TelemetryDestinationStateDisabledParams object`

  Stop deliveries to the telemetry destination.

  Spans produced while it is disabled aren't delivered later. A destination that is already disabled keeps its `reason`.

  - `type: "disabled"`

### Telemetry Destination State Enabled

- `TelemetryDestinationStateEnabled object`

  The telemetry destination receives the spans of the workspaces that it covers.

  - `type: "enabled"`

### Telemetry Destination State Enabled Params

- `TelemetryDestinationStateEnabledParams object`

  Start deliveries to the telemetry destination again.

  This doesn't reset `delivery_health`.

  - `type: "enabled"`

### Telemetry Destination State Params

- `TelemetryDestinationStateParams = TelemetryDestinationStateEnabledParams or TelemetryDestinationStateDisabledParams`

  The state to set on a telemetry destination, by `type` alone.

  A caller can't set the `reason` of a disabled state. Only the API sets it.

  - `TelemetryDestinationStateEnabledParams object`

    Start deliveries to the telemetry destination again.

    This doesn't reset `delivery_health`.

    - `type: "enabled"`

  - `TelemetryDestinationStateDisabledParams object`

    Stop deliveries to the telemetry destination.

    Spans produced while it is disabled aren't delivered later. A destination that is already disabled keeps its `reason`.

    - `type: "disabled"`

### Telemetry Destination Test Failure

- `TelemetryDestinationTestFailure object`

  The test span was not delivered.

  - `type: "failure"`

  - `error: string`

    A message that describes why the test span was not delivered, including the HTTP status code when the destination returned one. Examples: `HTTP error (status 403)`, `timeout`, `TLS failure`. It has the same form as the destination's `delivery_health.last_error` and never contains the destination's response body, any header value, a network address, or TLS details.

### Telemetry Destination Test Response

- `TelemetryDestinationTestResponse object`

  The result of one test span sent to a destination.

  - `type: "telemetry_destination_test"`

  - `result: TelemetryDestinationTestResult`

    How the test went: `success` when the destination answered with a 2xx status, else `failure` with the reason.

    - `TelemetryDestinationTestSuccess object`

      The destination answered the test span with a 2xx status.

      - `type: "success"`

    - `TelemetryDestinationTestFailure object`

      The test span was not delivered.

      - `type: "failure"`

      - `error: string`

        A message that describes why the test span was not delivered, including the HTTP status code when the destination returned one. Examples: `HTTP error (status 403)`, `timeout`, `TLS failure`. It has the same form as the destination's `delivery_health.last_error` and never contains the destination's response body, any header value, a network address, or TLS details.

### Telemetry Destination Test Result

- `TelemetryDestinationTestResult = TelemetryDestinationTestSuccess or TelemetryDestinationTestFailure`

  The outcome of a test: `success`, or `failure` with the reason.

  - `TelemetryDestinationTestSuccess object`

    The destination answered the test span with a 2xx status.

    - `type: "success"`

  - `TelemetryDestinationTestFailure object`

    The test span was not delivered.

    - `type: "failure"`

    - `error: string`

      A message that describes why the test span was not delivered, including the HTTP status code when the destination returned one. Examples: `HTTP error (status 403)`, `timeout`, `TLS failure`. It has the same form as the destination's `delivery_health.last_error` and never contains the destination's response body, any header value, a network address, or TLS details.

### Telemetry Destination Test Success

- `TelemetryDestinationTestSuccess object`

  The destination answered the test span with a 2xx status.

  - `type: "success"`

### Telemetry Destination Traces

- `TelemetryDestinationTraces object`

  A telemetry destination's settings for the traces it receives.

  - `content_mode: TelemetryDestinationContentMode`

    What the exported spans contain.

    - `"metadata_only"`

      The spans contain identifiers, timing, status, token counts, and similar metadata. They don't contain prompt text, completion text, or tool inputs and outputs.

    - `"content"`

      The spans contain the same metadata as `metadata_only`, plus message and tool content.

      An organization with a data-handling restriction, such as under HIPAA, can't choose this mode. The API exports only metadata for such an organization, even to a destination that already has `content`.

  - `enabled: boolean`

    Whether the destination receives traces. A destination whose `enabled` is false keeps its other settings.

  - `endpoint_url: string or null`

    The full URL that the API posts traces to, exactly as registered, or `null` if the destination doesn't have one.

    When it is `null`, the API posts traces to the destination's `endpoint_url` with `/v1/traces` appended.

  - `max_content_bytes: number or null`

    The most bytes of content that one exported span can contain, or `null` if only the API's maximum applies.

    Content means model prompts and responses, and tool inputs and outputs. The API shortens longer content to this size before it delivers the span. A destination whose `content_mode` is `metadata_only` keeps this value. It applies once `content_mode` is `content`.

    format: int32

### Telemetry Destination Traces Params

- `TelemetryDestinationTracesParams object`

  The settings for the traces that a telemetry destination receives, as a create or update request sets them. An omitted field takes its default on create and keeps its stored value on update.

  - `content_mode: optional TelemetryDestinationContentMode or null`

    What the exported spans contain. Defaults to `metadata_only` on create.

    On update, `null` sets `metadata_only`.

    - `"metadata_only"`

      The spans contain identifiers, timing, status, token counts, and similar metadata. They don't contain prompt text, completion text, or tool inputs and outputs.

    - `"content"`

      The spans contain the same metadata as `metadata_only`, plus message and tool content.

      An organization with a data-handling restriction, such as under HIPAA, can't choose this mode. The API exports only metadata for such an organization, even to a destination that already has `content`.

  - `enabled: optional boolean`

    Whether the destination receives traces. Defaults to true on create. It cannot be null.

  - `endpoint_url: optional string or null`

    The full URL of your collector's traces endpoint, for a collector that takes traces on a path other than `/v1/traces`. The API posts traces to it exactly as given and appends nothing.

    The same rules as for the destination's `endpoint_url` apply, except that any path is allowed. It must have the same scheme, host, and port as the destination's `endpoint_url`. At most 2,048 characters.

    On create, `null` is the same as leaving it out. On update, `null` removes it. The API then posts traces to the destination's `endpoint_url` with `/v1/traces` appended. A change of this URL alone keeps the registered headers.

    maxLength: 2048

  - `max_content_bytes: optional number or null`

    The most bytes of content that one exported span can contain, from 1 up to the API's maximum. `null` sets no bound, so only the API's maximum applies.

    On create, leaving it out is the same as `null`. The error for a value above the maximum states the maximum.

    format: int32

### Telemetry Destination Workspaces

- `TelemetryDestinationWorkspaces = TelemetryDestinationWorkspacesAll or TelemetryDestinationWorkspacesInclude or TelemetryDestinationWorkspacesExclude`

  Which of the organization's workspaces a telemetry destination covers.

  Several destinations can cover the same workspace. Each of them receives the workspace's spans while it is enabled.

  The workspace list of an `include` or `exclude` destination isn't part of the destination object. List the destination's workspaces to read it. Add or remove one workspace at a time, or replace the whole list with an update. A list holds at most 1,000 workspaces.

  - `TelemetryDestinationWorkspacesAll object`

    The destination covers every workspace of the organization, including the default workspace, archived workspaces, and workspaces created later. It doesn't have a list.

    - `type: "all"`

  - `TelemetryDestinationWorkspacesInclude object`

    The destination covers the workspaces on its list, and no others.

    - `type: "include"`

  - `TelemetryDestinationWorkspacesExclude object`

    The destination covers every workspace of the organization except the workspaces on its list. A workspace created later is covered until it is added to the list.

    - `type: "exclude"`

### Telemetry Destination Workspaces All

- `TelemetryDestinationWorkspacesAll object`

  The destination covers every workspace of the organization, including the default workspace, archived workspaces, and workspaces created later. It doesn't have a list.

  - `type: "all"`

### Telemetry Destination Workspaces All Params

- `TelemetryDestinationWorkspacesAllParams object`

  Cover every workspace of the organization. Doesn't take `workspace_ids`.

  An update that sets `all` empties the destination's workspace list.

  - `type: "all"`

### Telemetry Destination Workspaces Exclude

- `TelemetryDestinationWorkspacesExclude object`

  The destination covers every workspace of the organization except the workspaces on its list. A workspace created later is covered until it is added to the list.

  - `type: "exclude"`

### Telemetry Destination Workspaces Exclude Params

- `TelemetryDestinationWorkspacesExcludeParams object`

  Cover every workspace of the organization except the workspaces on the list.

  - `type: "exclude"`

  - `workspace_ids: optional array of string`

    The IDs of the workspaces on the destination's list (`wrkspc_...`). At most 100 per request.

    On create, these workspaces become the destination's list. If you leave `workspace_ids` out, the list starts empty. If the API refuses one of the IDs, it doesn't create the destination.

    On update, `workspace_ids` replaces the whole list. A workspace that stays on the list keeps its entry and its `created_at`. An empty array empties the list. If you leave `workspace_ids` out and the type stays the same, the list doesn't change. If you leave it out and the type changes, the new list starts empty. After a change to `include` without `workspace_ids`, the destination doesn't cover any workspace until one is added. After a change to `exclude` without `workspace_ids`, it covers every workspace.

    An ID sent more than once is added once. An archived workspace can't be added to a list. An update can keep an archived workspace that is already on the list.

### Telemetry Destination Workspaces Include

- `TelemetryDestinationWorkspacesInclude object`

  The destination covers the workspaces on its list, and no others.

  - `type: "include"`

### Telemetry Destination Workspaces Include Params

- `TelemetryDestinationWorkspacesIncludeParams object`

  Cover only the workspaces on the list.

  - `type: "include"`

  - `workspace_ids: optional array of string`

    The IDs of the workspaces on the destination's list (`wrkspc_...`). At most 100 per request.

    On create, these workspaces become the destination's list. If you leave `workspace_ids` out, the list starts empty. If the API refuses one of the IDs, it doesn't create the destination.

    On update, `workspace_ids` replaces the whole list. A workspace that stays on the list keeps its entry and its `created_at`. An empty array empties the list. If you leave `workspace_ids` out and the type stays the same, the list doesn't change. If you leave it out and the type changes, the new list starts empty. After a change to `include` without `workspace_ids`, the destination doesn't cover any workspace until one is added. After a change to `exclude` without `workspace_ids`, it covers every workspace.

    An ID sent more than once is added once. An archived workspace can't be added to a list. An update can keep an archived workspace that is already on the list.

### Telemetry Destination Workspaces Params

- `TelemetryDestinationWorkspacesParams = TelemetryDestinationWorkspacesAllParams or TelemetryDestinationWorkspacesIncludeParams or TelemetryDestinationWorkspacesExcludeParams`

  Which of the organization's workspaces a telemetry destination covers, as a create or update request sets it.

  - `TelemetryDestinationWorkspacesAllParams object`

    Cover every workspace of the organization. Doesn't take `workspace_ids`.

    An update that sets `all` empties the destination's workspace list.

    - `type: "all"`

  - `TelemetryDestinationWorkspacesIncludeParams object`

    Cover only the workspaces on the list.

    - `type: "include"`

    - `workspace_ids: optional array of string`

      The IDs of the workspaces on the destination's list (`wrkspc_...`). At most 100 per request.

      On create, these workspaces become the destination's list. If you leave `workspace_ids` out, the list starts empty. If the API refuses one of the IDs, it doesn't create the destination.

      On update, `workspace_ids` replaces the whole list. A workspace that stays on the list keeps its entry and its `created_at`. An empty array empties the list. If you leave `workspace_ids` out and the type stays the same, the list doesn't change. If you leave it out and the type changes, the new list starts empty. After a change to `include` without `workspace_ids`, the destination doesn't cover any workspace until one is added. After a change to `exclude` without `workspace_ids`, it covers every workspace.

      An ID sent more than once is added once. An archived workspace can't be added to a list. An update can keep an archived workspace that is already on the list.

  - `TelemetryDestinationWorkspacesExcludeParams object`

    Cover every workspace of the organization except the workspaces on the list.

    - `type: "exclude"`

    - `workspace_ids: optional array of string`

      The IDs of the workspaces on the destination's list (`wrkspc_...`). At most 100 per request.

      On create, these workspaces become the destination's list. If you leave `workspace_ids` out, the list starts empty. If the API refuses one of the IDs, it doesn't create the destination.

      On update, `workspace_ids` replaces the whole list. A workspace that stays on the list keeps its entry and its `created_at`. An empty array empties the list. If you leave `workspace_ids` out and the type stays the same, the list doesn't change. If you leave it out and the type changes, the new list starts empty. After a change to `include` without `workspace_ids`, the destination doesn't cover any workspace until one is added. After a change to `exclude` without `workspace_ids`, it covers every workspace.

      An ID sent more than once is added once. An archived workspace can't be added to a list. An update can keep an archived workspace that is already on the list.

## Telemetry Destinations › Workspaces

### List Telemetry Destination Workspaces

**GET** `/v1/organizations/telemetry_destinations/{destination_id}/workspaces`

List the workspaces on a destination's workspace list, newest entry first.

A destination whose `workspaces.type` is `all` doesn't have a list, so its page is empty. The list includes archived workspaces.

See the [OpenTelemetry export guide](https://platform.claude.com/docs/en/manage-claude/opentelemetry/api?sdk=http#choose-workspaces-for-a-destination) to learn more about choosing the workspaces of a destination.

#### Path parameters

- `destination_id: string`

  ID of the destination (`tdst_...`).

#### Query parameters

- `limit: optional number`

  Number of entries to return per page, between 1 and 1,000. Defaults to 20.

  format: int32

- `page: optional string`

  Opaque cursor from a previous response's `next_page`. Leave it out to get the first page.

#### Headers

- `"anthropic-version": optional string`

  The version of the Claude API you want to use.

  Read more about versioning and our version history [here](https://platform.claude.com/docs/en/api/versioning?sdk=http).

#### Returns

- `data: array of TelemetryDestinationWorkspace`

  Entries on this page, newest first.

  - `type: "telemetry_destination_workspace"`

  - `created_at: string`

    Time the workspace was added to the list.

    format: date-time

  - `telemetry_destination_id: string`

    ID of the telemetry destination (`tdst_...`).

  - `workspace_id: string`

    ID of the workspace (`wrkspc_...`).

- `next_page: string or null`

  Cursor for the next page. Null on the last page.

#### Example

```bash
curl https://api.anthropic.com/v1/organizations/telemetry_destinations/$DESTINATION_ID/workspaces \
    -H 'anthropic-version: 2026-10-21' \
    -H "Authorization: Bearer $ANTHROPIC_API_KEY"
```

##### Response (200)

```json
{
  "data": [
    {
      "created_at": "2019-12-27T18:11:19.117Z",
      "telemetry_destination_id": "telemetry_destination_id",
      "type": "telemetry_destination_workspace",
      "workspace_id": "workspace_id"
    }
  ],
  "next_page": "next_page"
}
```

#### Example (Claude Platform on AWS)

```bash
curl https://aws-external-anthropic.$AWS_REGION.api.aws/v1/organizations/telemetry_destinations/$DESTINATION_ID/workspaces \
    -H 'anthropic-version: 2026-10-21' \
    --aws-sigv4 "aws:amz:$AWS_REGION:aws-external-anthropic" \
    --user "$AWS_ACCESS_KEY_ID:$AWS_SECRET_ACCESS_KEY" \
    -H "x-amz-security-token: $AWS_SESSION_TOKEN" \
    -H "anthropic-workspace-id: $ANTHROPIC_AWS_WORKSPACE_ID"
```

#### Example (Google Cloud, Anthropic managed)

```bash
curl https://claude.googleapis.com/v1/projects/$ANTHROPIC_GOOGLE_CLOUD_PROJECT/locations/global/claudeOrganization/invoke/v1/organizations/telemetry_destinations/$DESTINATION_ID/workspaces \
    -H 'anthropic-version: 2026-10-21' \
    -H "Authorization: Bearer $(gcloud auth application-default print-access-token)"
```

### Add a Telemetry Destination Workspace

**POST** `/v1/organizations/telemetry_destinations/{destination_id}/workspaces/{workspace_id}`

Add one workspace to a destination's workspace list.

Under `include` the workspace's spans start going to the destination. Under `exclude` they stop. A list holds at most 1,000 workspaces.

Adding a workspace that is already on the list changes nothing and returns the existing entry. An archived workspace that isn't on the list yet can't be added. A destination whose `workspaces.type` is `all` doesn't have a list, so the API returns 400. To change which workspaces such a destination covers, update its `workspaces`.

See the [OpenTelemetry export guide](https://platform.claude.com/docs/en/manage-claude/opentelemetry/api?sdk=http#choose-workspaces-for-a-destination) to learn more about choosing the workspaces of a destination.

#### Path parameters

- `destination_id: string`

  ID of the destination (`tdst_...`).

- `workspace_id: string`

  ID of the workspace to add (`wrkspc_...`).

#### Headers

- `"anthropic-version": optional string`

  The version of the Claude API you want to use.

  Read more about versioning and our version history [here](https://platform.claude.com/docs/en/api/versioning?sdk=http).

#### Returns

- `TelemetryDestinationWorkspace object`

  A workspace on a telemetry destination's workspace list.

  Under `include`, the destination covers the workspace. Under `exclude`, the destination covers every workspace except this one. The entry doesn't have an `id`. Its `telemetry_destination_id` and `workspace_id` together identify it.

  - `type: "telemetry_destination_workspace"`

  - `created_at: string`

    Time the workspace was added to the list.

    format: date-time

  - `telemetry_destination_id: string`

    ID of the telemetry destination (`tdst_...`).

  - `workspace_id: string`

    ID of the workspace (`wrkspc_...`).

#### Example

```bash
curl https://api.anthropic.com/v1/organizations/telemetry_destinations/$DESTINATION_ID/workspaces/$WORKSPACE_ID \
    -X POST \
    -H 'Content-Length: 0' \
    -H 'anthropic-version: 2026-10-21' \
    -H "Authorization: Bearer $ANTHROPIC_API_KEY"
```

##### Response (200)

```json
{
  "created_at": "2019-12-27T18:11:19.117Z",
  "telemetry_destination_id": "telemetry_destination_id",
  "type": "telemetry_destination_workspace",
  "workspace_id": "workspace_id"
}
```

#### Example (Claude Platform on AWS)

```bash
curl https://aws-external-anthropic.$AWS_REGION.api.aws/v1/organizations/telemetry_destinations/$DESTINATION_ID/workspaces/$WORKSPACE_ID \
    -X POST \
    -H 'anthropic-version: 2026-10-21' \
    --aws-sigv4 "aws:amz:$AWS_REGION:aws-external-anthropic" \
    --user "$AWS_ACCESS_KEY_ID:$AWS_SECRET_ACCESS_KEY" \
    -H "x-amz-security-token: $AWS_SESSION_TOKEN" \
    -H "anthropic-workspace-id: $ANTHROPIC_AWS_WORKSPACE_ID"
```

#### Example (Google Cloud, Anthropic managed)

```bash
curl https://claude.googleapis.com/v1/projects/$ANTHROPIC_GOOGLE_CLOUD_PROJECT/locations/global/claudeOrganization/invoke/v1/organizations/telemetry_destinations/$DESTINATION_ID/workspaces/$WORKSPACE_ID \
    -X POST \
    -H 'Content-Length: 0' \
    -H 'anthropic-version: 2026-10-21' \
    -H "Authorization: Bearer $(gcloud auth application-default print-access-token)"
```

### Remove a Telemetry Destination Workspace

**DELETE** `/v1/organizations/telemetry_destinations/{destination_id}/workspaces/{workspace_id}`

Remove one workspace from a destination's workspace list.

Under `include` the workspace's spans stop going to the destination. Under `exclude` they start. An archived workspace can be removed too.

The API returns 404 when the workspace isn't on the list. A destination whose `workspaces.type` is `all` doesn't have a list, so the API returns 400.

See the [OpenTelemetry export guide](https://platform.claude.com/docs/en/manage-claude/opentelemetry/api?sdk=http#choose-workspaces-for-a-destination) to learn more about choosing the workspaces of a destination.

#### Path parameters

- `destination_id: string`

  ID of the destination (`tdst_...`).

- `workspace_id: string`

  ID of the workspace to remove (`wrkspc_...`).

#### Headers

- `"anthropic-version": optional string`

  The version of the Claude API you want to use.

  Read more about versioning and our version history [here](https://platform.claude.com/docs/en/api/versioning?sdk=http).

#### Returns

- `DeletedTelemetryDestinationWorkspace object`

  Confirmation that a workspace was removed from a destination's list.

  - `type: "telemetry_destination_workspace_deleted"`

  - `telemetry_destination_id: string`

    ID of the telemetry destination (`tdst_...`).

  - `workspace_id: string`

    ID of the workspace that was removed (`wrkspc_...`).

#### Example

```bash
curl https://api.anthropic.com/v1/organizations/telemetry_destinations/$DESTINATION_ID/workspaces/$WORKSPACE_ID \
    -X DELETE \
    -H 'anthropic-version: 2026-10-21' \
    -H "Authorization: Bearer $ANTHROPIC_API_KEY"
```

##### Response (200)

```json
{
  "telemetry_destination_id": "telemetry_destination_id",
  "type": "telemetry_destination_workspace_deleted",
  "workspace_id": "workspace_id"
}
```

#### Example (Claude Platform on AWS)

```bash
curl https://aws-external-anthropic.$AWS_REGION.api.aws/v1/organizations/telemetry_destinations/$DESTINATION_ID/workspaces/$WORKSPACE_ID \
    -X DELETE \
    -H 'anthropic-version: 2026-10-21' \
    --aws-sigv4 "aws:amz:$AWS_REGION:aws-external-anthropic" \
    --user "$AWS_ACCESS_KEY_ID:$AWS_SECRET_ACCESS_KEY" \
    -H "x-amz-security-token: $AWS_SESSION_TOKEN" \
    -H "anthropic-workspace-id: $ANTHROPIC_AWS_WORKSPACE_ID"
```

#### Example (Google Cloud, Anthropic managed)

```bash
curl https://claude.googleapis.com/v1/projects/$ANTHROPIC_GOOGLE_CLOUD_PROJECT/locations/global/claudeOrganization/invoke/v1/organizations/telemetry_destinations/$DESTINATION_ID/workspaces/$WORKSPACE_ID \
    -X DELETE \
    -H 'anthropic-version: 2026-10-21' \
    -H "Authorization: Bearer $(gcloud auth application-default print-access-token)"
```