---
title: Test a Telemetry Destination
url: https://platform.claude.com/docs/en/api/organization/telemetry_destinations/test
---

# Test a Telemetry Destination

**POST** `/v1/organizations/telemetry_destinations/{destination_id}/test`

Send one test span, named `anthropic.test`, to the destination with its registered headers, once and without retries, and report the destination's answer. The response is 200 whether or not the destination answered with a 2xx status: its `result` has the type `success`, or the type `failure` and the reason in `error`. The destination's configuration, `state` and `delivery_health` do not change. A disabled destination can be tested too. Wait 10 seconds between tests of one destination; a request that comes sooner may be answered with status 429.

## Path parameters

- `destination_id: string`

  ID of the destination to test (starts with `tdst_`).

## Headers

- `"anthropic-version": optional string`

  The version of the Claude API you want to use.

  Read more about versioning and our version history [here](https://platform.claude.com/docs/en/api/versioning?sdk=http).

## Returns

- `TelemetryDestinationTestResponse object`

  The result of one test span sent to a destination.

  - `type: "telemetry_destination_test"`

  - `result: TelemetryDestinationTestResult`

    How the test went: `success` when the destination answered with a 2xx status, else `failure` with the reason.

    - `TelemetryDestinationTestSuccess object`

      The destination answered the test span with a 2xx status.

      - `type: "success"`

    - `TelemetryDestinationTestFailure object`

      The test span was not delivered.

      - `type: "failure"`

      - `error: string`

        A message that describes why the test span was not delivered, including the HTTP status code when the destination returned one. Examples: `HTTP error (status 403)`, `timeout`, `TLS failure`. It has the same form as the destination's `delivery_health.last_error` and never contains the destination's response body, any header value, a network address, or TLS details.

## Example

```bash
curl https://api.anthropic.com/v1/organizations/telemetry_destinations/$DESTINATION_ID/test \
    -X POST \
    -H 'Content-Length: 0' \
    -H 'anthropic-version: 2026-10-21' \
    -H "Authorization: Bearer $ANTHROPIC_API_KEY"
```

### Response (200)

```json
{
  "result": {
    "type": "success"
  },
  "type": "telemetry_destination_test"
}
```

## Example (Claude Platform on AWS)

```bash
curl https://aws-external-anthropic.$AWS_REGION.api.aws/v1/organizations/telemetry_destinations/$DESTINATION_ID/test \
    -X POST \
    -H 'anthropic-version: 2026-10-21' \
    --aws-sigv4 "aws:amz:$AWS_REGION:aws-external-anthropic" \
    --user "$AWS_ACCESS_KEY_ID:$AWS_SECRET_ACCESS_KEY" \
    -H "x-amz-security-token: $AWS_SESSION_TOKEN" \
    -H "anthropic-workspace-id: $ANTHROPIC_AWS_WORKSPACE_ID"
```

## Example (Google Cloud, Anthropic managed)

```bash
curl https://claude.googleapis.com/v1/projects/$ANTHROPIC_GOOGLE_CLOUD_PROJECT/locations/global/claudeOrganization/invoke/v1/organizations/telemetry_destinations/$DESTINATION_ID/test \
    -X POST \
    -H 'Content-Length: 0' \
    -H 'anthropic-version: 2026-10-21' \
    -H "Authorization: Bearer $(gcloud auth application-default print-access-token)"
```