---
title: Update a Telemetry Destination
url: https://platform.claude.com/docs/en/api/organization/telemetry_destinations/update
---

# Update a Telemetry Destination

**POST** `/v1/organizations/telemetry_destinations/{destination_id}`

Change a telemetry destination's settings, its state, or which workspaces it covers.

Send at least one field. Omitted fields keep their stored values, except the registered headers, which a change of the endpoint's hostname or port removes. Only `display_name`, `traces`, `traces.endpoint_url`, `traces.content_mode`, `traces.max_content_bytes`, and individual `headers` values accept `null`.

If another request changes the destination while the update runs, the API returns a 409 `conflict_error`. Read the destination again, then retry the update.

See the [OpenTelemetry export guide](https://platform.claude.com/docs/en/manage-claude/opentelemetry/api?sdk=http#delivery-and-health) to learn more about changing a destination.

## Path parameters

- `destination_id: string`

  ID of the destination (`tdst_...`).

## Headers

- `"anthropic-version": optional string`

  The version of the Claude API you want to use.

  Read more about versioning and our version history [here](https://platform.claude.com/docs/en/api/versioning?sdk=http).

## Body parameters

- `display_name: optional string or null`

  New human-readable name, 1 to 255 characters. Null clears it.

- `endpoint_url: optional string`

  The new base URL of the destination's OTLP/HTTP endpoint. The same rules as on create apply.

  A change of hostname or port first removes every registered header, so send the headers for the new endpoint in the same request. When the destination has a `traces.endpoint_url`, such a change must also set `traces.endpoint_url` to a URL with the new hostname and port, or to `null`. A change of the path alone keeps the headers.

  maxLength: 2048

- `headers: optional map[string] or null`

  Headers to set or remove. The API merges them into the destination's headers by name.

  Names compare case-insensitively. A string value sets or replaces that header. A `null` value removes it. Headers that you omit don't change. The field itself can't be `null`.

  A request that sets a header value must also include `endpoint_url`. The current URL is accepted.

  The resulting set must stay within the same limits as on create. When the request sets a value, each stored value that it doesn't set counts as 4,096 bytes toward the 16,384-byte limit, because you can't read its real length. So to change one header of a destination that has four or more other headers, send the values of the others again in the same request.

- `state: optional TelemetryDestinationStateParams`

  Whether the destination receives deliveries after the update. The field can't be `null`.

  - `TelemetryDestinationStateEnabledParams object`

    Start deliveries to the telemetry destination again.

    This doesn't reset `delivery_health`.

    - `type: "enabled"`

  - `TelemetryDestinationStateDisabledParams object`

    Stop deliveries to the telemetry destination.

    Spans produced while it is disabled aren't delivered later. A destination that is already disabled keeps its `reason`.

    - `type: "disabled"`

- `traces: optional TelemetryDestinationTracesParams or null`

  The traces settings to change. Omitted settings keep their stored values.

  `null` sets every traces setting to its create default.

  - `content_mode: optional TelemetryDestinationContentMode or null`

    What the exported spans contain. Defaults to `metadata_only` on create.

    On update, `null` sets `metadata_only`.

    - `"metadata_only"`

      The spans contain identifiers, timing, status, token counts, and similar metadata. They don't contain prompt text, completion text, or tool inputs and outputs.

    - `"content"`

      The spans contain the same metadata as `metadata_only`, plus message and tool content.

      An organization with a data-handling restriction, such as under HIPAA, can't choose this mode. The API exports only metadata for such an organization, even to a destination that already has `content`.

  - `enabled: optional boolean`

    Whether the destination receives traces. Defaults to true on create. It cannot be null.

  - `endpoint_url: optional string or null`

    The full URL of your collector's traces endpoint, for a collector that takes traces on a path other than `/v1/traces`. The API posts traces to it exactly as given and appends nothing.

    The same rules as for the destination's `endpoint_url` apply, except that any path is allowed. It must have the same scheme, host, and port as the destination's `endpoint_url`. At most 2,048 characters.

    On create, `null` is the same as leaving it out. On update, `null` removes it. The API then posts traces to the destination's `endpoint_url` with `/v1/traces` appended. A change of this URL alone keeps the registered headers.

    maxLength: 2048

  - `max_content_bytes: optional number or null`

    The most bytes of content that one exported span can contain, from 1 up to the API's maximum. `null` sets no bound, so only the API's maximum applies.

    On create, leaving it out is the same as `null`. The error for a value above the maximum states the maximum.

    format: int32

- `workspaces: optional TelemetryDestinationWorkspacesParams`

  The new workspace scope, in the same form as on create. The field can't be `null`.

  The API refuses an update that changes the type or sends `workspace_ids` while the destination's list has more than 750 workspaces.

  - `TelemetryDestinationWorkspacesAllParams object`

    Cover every workspace of the organization. Doesn't take `workspace_ids`.

    An update that sets `all` empties the destination's workspace list.

    - `type: "all"`

  - `TelemetryDestinationWorkspacesIncludeParams object`

    Cover only the workspaces on the list.

    - `type: "include"`

    - `workspace_ids: optional array of string`

      The IDs of the workspaces on the destination's list (`wrkspc_...`). At most 100 per request.

      On create, these workspaces become the destination's list. If you leave `workspace_ids` out, the list starts empty. If the API refuses one of the IDs, it doesn't create the destination.

      On update, `workspace_ids` replaces the whole list. A workspace that stays on the list keeps its entry and its `created_at`. An empty array empties the list. If you leave `workspace_ids` out and the type stays the same, the list doesn't change. If you leave it out and the type changes, the new list starts empty. After a change to `include` without `workspace_ids`, the destination doesn't cover any workspace until one is added. After a change to `exclude` without `workspace_ids`, it covers every workspace.

      An ID sent more than once is added once. An archived workspace can't be added to a list. An update can keep an archived workspace that is already on the list.

  - `TelemetryDestinationWorkspacesExcludeParams object`

    Cover every workspace of the organization except the workspaces on the list.

    - `type: "exclude"`

    - `workspace_ids: optional array of string`

      The IDs of the workspaces on the destination's list (`wrkspc_...`). At most 100 per request.

      On create, these workspaces become the destination's list. If you leave `workspace_ids` out, the list starts empty. If the API refuses one of the IDs, it doesn't create the destination.

      On update, `workspace_ids` replaces the whole list. A workspace that stays on the list keeps its entry and its `created_at`. An empty array empties the list. If you leave `workspace_ids` out and the type stays the same, the list doesn't change. If you leave it out and the type changes, the new list starts empty. After a change to `include` without `workspace_ids`, the destination doesn't cover any workspace until one is added. After a change to `exclude` without `workspace_ids`, it covers every workspace.

      An ID sent more than once is added once. An archived workspace can't be added to a list. An update can keep an archived workspace that is already on the list.

## Returns

- `TelemetryDestination object`

  An OpenTelemetry destination: an OTLP/HTTP endpoint, the request headers sent with every delivery to it, what the exported spans contain, and which workspaces it covers. A destination belongs to an organization. A workspace's spans go to every enabled destination that covers it.

  - `type: "telemetry_destination"`

  - `id: string`

    The unique ID of the destination (`tdst_...`).

  - `created_at: string`

    Time the destination was created.

    format: date-time

  - `delivery_health: TelemetryDestinationDeliveryHealth`

    The most recent delivery results for this destination.

    - `traces: TelemetryDestinationSignalDeliveryHealth`

      The most recent results of the deliveries of spans to this destination.

      - `last_error: string or null`

        A message that describes the most recent failed delivery to the destination, or `null` if no delivery has failed yet.

        Examples are `temporary DNS failure`, `TLS failure`, `timeout`, `connection failure`, `invalid address`, `HTTP error (status 503)`, and `redirect (status 301)`. The message is `invalid address` both for a hostname that doesn't exist and for an address that isn't publicly routable. It never contains the endpoint's response body, a header value, a network address, or TLS details.

        `last_error` and `last_error_at` always change together. A later successful delivery doesn't clear them. If `last_success_at` is later than `last_error_at`, a delivery has succeeded since this failure.

        See the [OpenTelemetry export guide](https://platform.claude.com/docs/en/manage-claude/opentelemetry/api?sdk=http#delivery-errors) to learn the likely cause of each error.

      - `last_error_at: string or null`

        Time of the failure that `last_error` describes. Changes together with `last_error`. Null until a delivery first fails.

        format: date-time

      - `last_success_at: string or null`

        Time of the most recent successful delivery to the destination, or `null` if no delivery has succeeded yet.

        format: date-time

  - `display_name: string or null`

    Human-readable name for the destination. Null when none was set.

  - `endpoint_url: string`

    The base URL of the destination's OTLP/HTTP endpoint, exactly as registered.

    The API appends the per-signal path, such as `/v1/traces`, on delivery, unless `traces.endpoint_url` is set.

  - `header_names: array of string`

    Names of the registered request headers. Header values are write-only and are never returned.

  - `state: TelemetryDestinationState`

    Whether the destination receives deliveries.

    - `TelemetryDestinationStateEnabled object`

      The telemetry destination receives the spans of the workspaces that it covers.

      - `type: "enabled"`

    - `TelemetryDestinationStateDisabled object`

      The API doesn't deliver anything to the telemetry destination.

      Spans produced while it is disabled aren't delivered later.

      - `type: "disabled"`

      - `reason: TelemetryDestinationDisabledReason`

        Whether a caller or the API disabled the destination and, when the API did, why. Read-only.

        - `TelemetryDestinationDisabledReasonCaller object`

          A caller disabled the destination with an update that set `state` to `disabled`.

          - `type: "caller"`

        - `TelemetryDestinationDisabledReasonSustainedFailure object`

          The API disabled the destination because deliveries to it failed, with no successful delivery in between, for longer than a threshold that Anthropic configures and that is not part of this contract. The reason is `invalid_address` instead when the most recent failed delivery failed with an invalid address.

          - `type: "sustained_failure"`

        - `TelemetryDestinationDisabledReasonInvalidAddress object`

          The API disabled the destination because deliveries to it failed for longer than the same threshold as for `sustained_failure`, and the most recent failed delivery failed with an invalid address: the DNS answer says that the endpoint's hostname doesn't exist or doesn't have an address, or the address that the API would connect to isn't publicly routable or is reserved, for example a loopback, link-local, private-network, or cloud-metadata address. The API doesn't connect to such an address, and retries the delivery a bounded number of times as it does after a timeout. A timeout or a server failure of the DNS lookup is a temporary DNS failure instead, not an invalid address.

          - `type: "invalid_address"`

        - `TelemetryDestinationDisabledReasonRedirect object`

          The API disabled the destination because the endpoint answered a delivery with a 3xx status. Redirects are never followed, and one such answer disables the destination at once.

          - `type: "redirect"`

  - `traces: TelemetryDestinationTraces`

    The destination's settings for the traces it receives.

    - `content_mode: TelemetryDestinationContentMode`

      What the exported spans contain.

      - `"metadata_only"`

        The spans contain identifiers, timing, status, token counts, and similar metadata. They don't contain prompt text, completion text, or tool inputs and outputs.

      - `"content"`

        The spans contain the same metadata as `metadata_only`, plus message and tool content.

        An organization with a data-handling restriction, such as under HIPAA, can't choose this mode. The API exports only metadata for such an organization, even to a destination that already has `content`.

    - `enabled: boolean`

      Whether the destination receives traces. A destination whose `enabled` is false keeps its other settings.

    - `endpoint_url: string or null`

      The full URL that the API posts traces to, exactly as registered, or `null` if the destination doesn't have one.

      When it is `null`, the API posts traces to the destination's `endpoint_url` with `/v1/traces` appended.

    - `max_content_bytes: number or null`

      The most bytes of content that one exported span can contain, or `null` if only the API's maximum applies.

      Content means model prompts and responses, and tool inputs and outputs. The API shortens longer content to this size before it delivers the span. A destination whose `content_mode` is `metadata_only` keeps this value. It applies once `content_mode` is `content`.

      format: int32

  - `updated_at: string`

    Time of the last change to the destination's configuration or state. Changes to `delivery_health` don't change it.

    An update that sets a header value always changes it, even when the value is the same as before. Adding or removing a single workspace on the destination's list doesn't change it. An update that changes the list does.

    format: date-time

  - `workspaces: TelemetryDestinationWorkspaces`

    Which of the organization's workspaces the destination covers.

    - `TelemetryDestinationWorkspacesAll object`

      The destination covers every workspace of the organization, including the default workspace, archived workspaces, and workspaces created later. It doesn't have a list.

      - `type: "all"`

    - `TelemetryDestinationWorkspacesInclude object`

      The destination covers the workspaces on its list, and no others.

      - `type: "include"`

    - `TelemetryDestinationWorkspacesExclude object`

      The destination covers every workspace of the organization except the workspaces on its list. A workspace created later is covered until it is added to the list.

      - `type: "exclude"`

## Example

```bash
curl https://api.anthropic.com/v1/organizations/telemetry_destinations/$DESTINATION_ID \
    -H 'Content-Type: application/json' \
    -H 'anthropic-version: 2026-10-21' \
    -H "Authorization: Bearer $ANTHROPIC_API_KEY" \
    -d '{}'
```

### Response (200)

```json
{
  "id": "id",
  "created_at": "2019-12-27T18:11:19.117Z",
  "delivery_health": {
    "traces": {
      "last_error": "last_error",
      "last_error_at": "2019-12-27T18:11:19.117Z",
      "last_success_at": "2019-12-27T18:11:19.117Z"
    }
  },
  "display_name": "display_name",
  "endpoint_url": "endpoint_url",
  "header_names": [
    "string"
  ],
  "state": {
    "type": "enabled"
  },
  "traces": {
    "content_mode": "metadata_only",
    "enabled": true,
    "endpoint_url": "endpoint_url",
    "max_content_bytes": 0
  },
  "type": "telemetry_destination",
  "updated_at": "2019-12-27T18:11:19.117Z",
  "workspaces": {
    "type": "all"
  }
}
```

## Example (Claude Platform on AWS)

```bash
curl https://aws-external-anthropic.$AWS_REGION.api.aws/v1/organizations/telemetry_destinations/$DESTINATION_ID \
    -H 'Content-Type: application/json' \
    -H 'anthropic-version: 2026-10-21' \
    --aws-sigv4 "aws:amz:$AWS_REGION:aws-external-anthropic" \
    --user "$AWS_ACCESS_KEY_ID:$AWS_SECRET_ACCESS_KEY" \
    -H "x-amz-security-token: $AWS_SESSION_TOKEN" \
    -H "anthropic-workspace-id: $ANTHROPIC_AWS_WORKSPACE_ID" \
    -d '{}'
```

## Example (Google Cloud, Anthropic managed)

```bash
curl https://claude.googleapis.com/v1/projects/$ANTHROPIC_GOOGLE_CLOUD_PROJECT/locations/global/claudeOrganization/invoke/v1/organizations/telemetry_destinations/$DESTINATION_ID \
    -H 'Content-Type: application/json' \
    -H 'anthropic-version: 2026-10-21' \
    -H "Authorization: Bearer $(gcloud auth application-default print-access-token)" \
    -d '{}'
```