---
title: Update API Key
url: https://platform.claude.com/docs/en/api/organization/api_keys/update
---

# Update API Key

**POST** `/v1/organizations/api_keys/{api_key_id}`

Update API Key

## Path parameters

- `api_key_id: string`

  ID of the API key.

## Headers

- `"anthropic-version": optional string`

  The version of the Claude API you want to use.

  Read more about versioning and our version history [here](https://platform.claude.com/docs/en/api/versioning?sdk=http).

## Body parameters

- `name: optional string or null`

  Name of the API key.

  minLength: 1, maxLength: 500

- `status: optional "active" or "archived" or "inactive" or null`

  Status of the API key.

  - `"active"`

  - `"archived"`

  - `"inactive"`

## Returns

- `APIKey object`

  - `type: "api_key"`

    Object type.

    For API Keys, this is always `"api_key"`.

    default: api_key

  - `id: string`

    ID of the API key.

  - `created_at: string`

    RFC 3339 datetime string indicating when the API Key was created.

    format: date-time

  - `created_by: APIKeyCreatedBy or null`

    The ID and type of the actor that created the API key, or `null` when the
    creator is not recorded (legacy, workload-identity-federated, or
    system-created keys).

    - `type: "service_account" or "user"`

      Type of the actor that created the object.

      - `"service_account"`

      - `"user"`

    - `id: string`

      ID of the actor that created the object.

  - `expires_at: string or null`

    RFC 3339 datetime string indicating when the API Key expires, or `null` if it never expires.

    format: date-time

  - `key_type: APIKeyType`

    Type of the API key.

    - `"user"` or `"service_account"`: acts as the user or service account in `principal`.
    - `"legacy_workspace"`: has a Workspace and no `principal`.
    - `"legacy_admin"`: an Admin API key, which has no Workspace and no `principal`.

    No type will ever need more data, because `principal` and `scope` hold it.

    - `"legacy_admin"`

    - `"legacy_workspace"`

    - `"service_account"`

    - `"user"`

  - `name: string`

    Name of the API key.

  - `partial_key_hint: string or null`

    Partially redacted hint for the API key.

  - `principal: APIKeyUserActor or APIKeyServiceAccountActor or null`

    The principal the API key acts as (a User or a Service Account), or `null` if the API key is not bound to a principal.

    - `APIKeyUserActor object`

      - `type: "user_actor"`

        Principal type. Always `"user_actor"` for a User.

        default: user_actor

      - `user_id: string`

        ID of the User the API key acts as.

    - `APIKeyServiceAccountActor object`

      - `type: "service_account_actor"`

        Principal type. Always `"service_account_actor"` for a Service Account.

        default: service_account_actor

      - `service_account_id: string`

        ID of the Service Account the API key acts as.

  - `scope: APIKeyOrganizationScope or APIKeyWorkspaceScope`

    Where the API key belongs: its Workspace (`{"type": "workspace", "workspace_id": "wrkspc_..."}`, with the Workspace's real ID even when it is the organization's default Workspace), or the organization (`{"type": "organization"}`) for an Admin API key or a principal-bound API key that has no Workspace.

    - `APIKeyOrganizationScope object`

      - `type: "organization"`

        Scope type. Always `"organization"`: the API key has no Workspace. Only a principal-bound API key or an Admin API key can have this scope.

        default: organization

    - `APIKeyWorkspaceScope object`

      - `type: "workspace"`

        Scope type. Always `"workspace"`: the API key belongs to one Workspace.

        default: workspace

      - `workspace_id: string`

        ID of the Workspace the API key belongs to, including when it is the organization's default Workspace.

  - `status: "active" or "archived" or "expired" or "inactive"`

    Status of the API key.

    - `"active"`

    - `"archived"`

    - `"expired"`

    - `"inactive"`

## Errors

Any method can also return the general [HTTP errors](https://platform.claude.com/docs/en/api/errors?sdk=http).

Each code below is the value of `error.details.error_code` in the response body.

- `org_api_key_limit_exceeded` (HTTP status 400)

  The organization has reached its limit of active API keys.

- `workspace_api_key_limit_exceeded` (HTTP status 400)

  The workspace has reached its limit of active API keys.

- `api_key_requester_unconfirmed` (HTTP status 403)

  The API could not confirm that this request came from your organization, so it refused a change to an API key. If you were updating an API key, the key did not change. If you were archiving a service account, it is archived, but some of its API keys are not. If you were removing a user, they are still a member, but they may be signed out and some of their API keys may be turned off. It is safe to send the same request again. If the error continues, contact Anthropic support and give them the `request_id` from this response.

- `sandbox_egress_restricted` (HTTP status 403)

  The request came from a Claude sandbox with restricted network access, which is not allowed to make this request. Send it from outside the sandbox, or from a sandbox with unrestricted network access.

## Example

```bash
curl https://api.anthropic.com/v1/organizations/api_keys/$API_KEY_ID \
    -H 'Content-Type: application/json' \
    -H 'anthropic-version: 2026-10-21' \
    -H "Authorization: Bearer $ANTHROPIC_API_KEY" \
    -d '{}'
```

### Response (200)

```json
{
  "id": "apikey_01BcDeFgHjKmNpQrStUvWxYz",
  "created_at": "2024-10-30T23:58:27.427722Z",
  "created_by": {
    "id": "user_01WxYzAbCdEfGhJkMnPqRsTu",
    "type": "user"
  },
  "expires_at": "2024-10-30T23:58:27.427722Z",
  "key_type": "user",
  "name": "Developer Key",
  "partial_key_hint": "sk-ant-api03-R2D...igAA",
  "principal": {
    "type": "user_actor",
    "user_id": "user_01WxYzAbCdEfGhJkMnPqRsTu"
  },
  "scope": {
    "type": "workspace",
    "workspace_id": "wrkspc_01AbCdEfGhJkLmNpQrStUvWx"
  },
  "status": "active",
  "type": "api_key"
}
```