---
title: Update Compliance Settings
url: https://platform.claude.com/docs/en/api/organization/compliance_settings/update
---

# Update Compliance Settings

**POST** `/v1/organizations/compliance_settings`

Update your organization's Compliance Settings.

Setting `state` to `enabled` turns on the Compliance API and begins
capturing organization activity events. Setting it to `disabled` turns
both off. Access Transparency events are an exception: they are still
captured while the Compliance API is disabled, and the Compliance API
activity feed returns them once it is enabled again. `state` reflects
whether the Compliance API is enabled.

A request that sets `state` to its current value succeeds and leaves the
resource unchanged. Automated provisioning never disables compliance
settings.

A `disabled` request that would turn the Compliance API off can be refused
with a 400 error (`error_code` `compliance_api_in_use`) if the organization
has a feature that requires it. The error message says which feature.

## Headers

- `"anthropic-version": optional string`

  The version of the Claude API you want to use.

  Read more about versioning and our version history [here](https://platform.claude.com/docs/en/api/versioning?sdk=http).

## Body parameters

- `state: ComplianceSettingsStateParam`

  Desired state. Accepts the string shorthand "enabled" or "disabled" in place of the object form; the response always returns the canonical object form.

  - `ComplianceSettingsStateEnabledParam object`

    - `type: "enabled"`

  - `ComplianceSettingsStateDisabledParam object`

    - `type: "disabled"`

## Returns

- `OrganizationComplianceSettings object`

  - `type: "compliance_settings"`

    default: compliance_settings

  - `state: ComplianceSettingsState`

    Whether the Compliance API is enabled for this organization.

    - `ComplianceSettingsStateEnabled object`

      - `type: "enabled"`

        default: enabled

    - `ComplianceSettingsStateDisabled object`

      - `type: "disabled"`

        default: disabled

## Errors

Any method can also return the general [HTTP errors](https://platform.claude.com/docs/en/api/errors?sdk=http).

Each code below is the value of `error.details.error_code` in the response body.

- `compliance_api_in_use` (HTTP status 400)

  The Compliance API can't be disabled because the organization has a feature that requires it. The error message says which feature. For help, contact Anthropic support.

- `sandbox_egress_restricted` (HTTP status 403)

  The request came from a Claude sandbox with restricted network access, which is not allowed to make this request. Send it from outside the sandbox, or from a sandbox with unrestricted network access.

## Example

```bash
curl https://api.anthropic.com/v1/organizations/compliance_settings \
    -H 'Content-Type: application/json' \
    -H 'anthropic-version: 2026-10-21' \
    -H "Authorization: Bearer $ANTHROPIC_API_KEY" \
    -d '{
          "state": {
            "type": "enabled"
          }
        }'
```

### Response (200)

```json
{
  "state": {
    "type": "enabled"
  },
  "type": "compliance_settings"
}
```

## Example (Claude Platform on AWS)

```bash
curl https://aws-external-anthropic.$AWS_REGION.api.aws/v1/organizations/compliance_settings \
    -H 'Content-Type: application/json' \
    -H 'anthropic-version: 2026-10-21' \
    --aws-sigv4 "aws:amz:$AWS_REGION:aws-external-anthropic" \
    --user "$AWS_ACCESS_KEY_ID:$AWS_SECRET_ACCESS_KEY" \
    -H "x-amz-security-token: $AWS_SESSION_TOKEN" \
    -H "anthropic-workspace-id: $ANTHROPIC_AWS_WORKSPACE_ID" \
    -d '{
          "state": {
            "type": "enabled"
          }
        }'
```