---
title: Update External Key
url: https://platform.claude.com/docs/en/api/organization/external_keys/update
---

# Update External Key

**POST** `/v1/organizations/external_keys/{external_key_id}`

Partially update an external key config. Omitted fields are left unchanged.

`display_name` is always editable. `geo` and `provider_config` cannot
be changed once any workspace references this config, and a Google Cloud
key's provider and `key_name` cannot be changed at all.

## Path parameters

- `external_key_id: string`

  ID of the External Key.

  maxLength: 2048

## Headers

- `"anthropic-version": optional string`

  The version of the Claude API you want to use.

  Read more about versioning and our version history [here](https://platform.claude.com/docs/en/api/versioning?sdk=http).

## Body parameters

- `display_name: optional string or null`

  Human-friendly display name.

  minLength: 1, maxLength: 255

- `geo: optional "us" or null`

  Data residency geo. Only `us` is supported.

- `provider_config: optional AWSExternalKeyConfig or GCPExternalKeyConfig or AzureExternalKeyConfigParam or null`

  KMS provider identity and auth coordinates.

  - `AWSExternalKeyConfig object`

    - `type: "aws"`

    - `kms_arn: string`

      Full ARN of the AWS KMS key. On Claude Platform on AWS, alias ARNs are rejected, and your organization's own key must be a single-Region key.

      maxLength: 2048

    - `region: optional string or null`

      AWS region. Derived from `kms_arn` if omitted.

    - `role_arn: optional string or null`

      **Deprecated**: Leave this field out.

      IAM role ARN. This field is ignored.

  - `GCPExternalKeyConfig object`

    - `type: "gcp"`

    - `key_name: string`

      Full resource name of the Cloud KMS key.

  - `AzureExternalKeyConfigParam object`

    Azure Key Vault provider configuration.

    - `type: "azure"`

    - `key_name: string`

      Name of the key within the vault.

    - `tenant_id: string`

      Azure AD tenant ID.

    - `vault_uri: string`

      Key Vault data-plane URI — `https://{vault-name}.vault.azure.net` or `https://{hsm-name}.managedhsm.azure.net`.

    - `client_id: optional string or null`

      Azure AD application (client) ID. Omit to use Anthropic's multitenant app. Provide only if using a single-tenant app registration in the customer's directory.

## Returns

- `ExternalKey object`

  CMEK external key config belonging to the caller's organization.

  Configs are organization-scoped. Workspaces attach to a config; once any
  workspace references it, the provider fields become effectively immutable
  (existing encrypted data needs the config for decrypt).

  - `type: "external_key"`

    default: external_key

  - `id: string`

    Identifier of the external key config: a tagged ID prefixed `ekey_`, or, on Claude Platform on AWS, an AWS KMS key's ARN.

  - `attachment: ExternalKeyAttachedAttachment or ExternalKeyUnattachedAttachment`

    Whether any workspace uses this config to encrypt its data — counting live and archived workspaces (an archived workspace's data remains encrypted under the config), excluding deleted ones. Only an attached config is used by the encryption path; an `unattached` config is inert and can be deleted.

    - `ExternalKeyAttachedAttachment object`

      - `type: "attached"`

        default: attached

    - `ExternalKeyUnattachedAttachment object`

      - `type: "unattached"`

        default: unattached

  - `created_at: string`

    format: date-time

  - `display_name: string or null`

    Human-friendly display name. Null if none was set.

  - `geo: string`

    Data residency geo. Selects the region this key is used in.

  - `provider_config: AWSExternalKeyConfig or GCPExternalKeyConfig or AzureExternalKeyConfig`

    KMS provider identity and auth coordinates.

    - `AWSExternalKeyConfig object`

      - `type: "aws"`

      - `kms_arn: string`

        Full ARN of the AWS KMS key. On Claude Platform on AWS, alias ARNs are rejected, and your organization's own key must be a single-Region key.

        maxLength: 2048

      - `region: optional string or null`

        AWS region. Derived from `kms_arn` if omitted.

      - `role_arn: optional string or null`

        **Deprecated**: Leave this field out.

        IAM role ARN. This field is ignored.

    - `GCPExternalKeyConfig object`

      - `type: "gcp"`

      - `key_name: string`

        Full resource name of the Cloud KMS key.

    - `AzureExternalKeyConfig object`

      - `type: "azure"`

      - `key_name: string`

        Name of the key within the vault.

      - `tenant_id: string`

        Azure AD tenant ID.

      - `vault_uri: string`

        Key Vault data-plane URI — `https://{vault-name}.vault.azure.net` or `https://{hsm-name}.managedhsm.azure.net`.

      - `client_id: optional string or null`

        Azure AD application (client) ID. Omit to use Anthropic's multitenant app. Provide only if using a single-tenant app registration in the customer's directory.

  - `updated_at: string`

    format: date-time

  - `user_profile_id: string or null`

    ID of the user profile the key is bound to, or null if the key is not bound to one. A key bound to a user profile can only be attached to a Workspace that has the same user profile. A key that isn't bound can only be attached to a Workspace that has no user profile.

## Errors

Any method can also return the general [HTTP errors](https://platform.claude.com/docs/en/api/errors?sdk=http).

Each code below is the value of `error.details.error_code` in the response body.

- `external_key_in_workspace_policy` (HTTP status 400)

  The External Key can't be deleted or reconfigured while the organization's Workspace Policy lists it as an allowed key.

- `sandbox_egress_restricted` (HTTP status 403)

  The request came from a Claude sandbox with restricted network access, which is not allowed to make this request. Send it from outside the sandbox, or from a sandbox with unrestricted network access.

## Example

```bash
curl https://api.anthropic.com/v1/organizations/external_keys/$EXTERNAL_KEY_ID \
    -H 'Content-Type: application/json' \
    -H 'anthropic-version: 2026-10-21' \
    -H "Authorization: Bearer $ANTHROPIC_API_KEY" \
    -d '{}'
```

### Response (200)

```json
{
  "id": "ekey_01SDCCSbTxrXDpWc1phhtcfK",
  "attachment": {
    "type": "attached"
  },
  "created_at": "2024-10-30T23:58:27.427722Z",
  "display_name": "prod-us-key",
  "geo": "us",
  "provider_config": {
    "kms_arn": "arn:aws:kms:us-east-1:111122223333:key/abcd1234-5678-90ab-cdef-000011112222",
    "type": "aws",
    "region": "us-east-1",
    "role_arn": "arn:aws:iam::111122223333:role/anthropic-cmek"
  },
  "type": "external_key",
  "updated_at": "2024-10-30T23:58:27.427722Z",
  "user_profile_id": "uprof_01SDCCSbTxrXDpWc1phhtcfK"
}
```

## Example (Claude Platform on AWS)

```bash
curl https://aws-external-anthropic.$AWS_REGION.api.aws/v1/organizations/external_keys/$EXTERNAL_KEY_ID \
    -H 'Content-Type: application/json' \
    -H 'anthropic-version: 2026-10-21' \
    --aws-sigv4 "aws:amz:$AWS_REGION:aws-external-anthropic" \
    --user "$AWS_ACCESS_KEY_ID:$AWS_SECRET_ACCESS_KEY" \
    -H "x-amz-security-token: $AWS_SESSION_TOKEN" \
    -H "anthropic-workspace-id: $ANTHROPIC_AWS_WORKSPACE_ID" \
    -d '{}'
```

## Example (Google Cloud, Anthropic managed)

```bash
curl https://claude.googleapis.com/v1/projects/$ANTHROPIC_GOOGLE_CLOUD_PROJECT/locations/global/claudeOrganization/invoke/v1/organizations/external_keys/$EXTERNAL_KEY_ID \
    -H 'Content-Type: application/json' \
    -H 'anthropic-version: 2026-10-21' \
    -H "Authorization: Bearer $(gcloud auth application-default print-access-token)" \
    -d '{}'
```