---
title: Update Federation Issuer
url: https://platform.claude.com/docs/en/api/organization/federation/issuers/update
---

# Update Federation Issuer

**POST** `/v1/organizations/federation_issuers/{federation_issuer_id}`

**Requires an OAuth access token with the `org:admin` scope**, from `ant auth login --scope org:admin` or a workload identity federation rule; Admin API keys are not accepted. See [Manage WIF with the Admin API](https://platform.claude.com/docs/en/manage-claude/wif-admin-api?sdk=http).

Partially update a federation issuer.

Setting `jwks` replaces the full JWKS shape at once. Archived issuers
cannot be updated; this returns 400. Create a new issuer instead.

To update an issuer that backs a rule with a scope other than
`workspace:developer` or `workspace:inference`, you may need a Console
session. See [Permissions and
constraints](https://platform.claude.com/docs/en/manage-claude/wif-admin-api?sdk=http#permissions-and-constraints).

## Path parameters

- `federation_issuer_id: string`

  ID of the federation issuer to update.

## Headers

- `"anthropic-version": optional string`

  The version of the Claude API you want to use.

  Read more about versioning and our version history [here](https://platform.claude.com/docs/en/api/versioning?sdk=http).

## Body parameters

- `check_jti: optional boolean or null`

  Whether the jwt-bearer exchange enforces JTI single-use (replay protection) for tokens from this issuer. Applies only to assertions carrying a `jti` claim; tokens without one are accepted without single-use enforcement.

- `issuer_url: optional string or null`

  Replaces the `iss` claim value to match against. For discovery-mode issuers without a `discovery_base`, this is also the URL Anthropic fetches the OIDC discovery document and signing keys from, so changing it repoints the JWKS source. Changing the issuer URL to a well-known shared platform is rejected while any live rule under this issuer would not constrain tenant identity.

  minLength: 1

- `jwks: optional JWKSDiscovery or JWKSExplicitURL or JWKSInline or null`

  Replaces the entire JWKS configuration.

  - `JWKSDiscovery object`

    JWKS via the issuer's OIDC discovery document.

    - `type: "discovery"`

    - `ca_cert_pem: optional string or null`

      Optional custom CA (PEM) for TLS verification of the JWKS fetch.

      maxLength: 8192

    - `discovery_base: optional string or null`

      Set when the discovery URL differs from `issuer_url`.

  - `JWKSExplicitURL object`

    JWKS fetched from a fixed endpoint.

    - `type: "explicit_url"`

    - `url: string`

      JWKS endpoint.

      minLength: 1

    - `ca_cert_pem: optional string or null`

      Optional custom CA (PEM) for TLS verification of the JWKS fetch.

      maxLength: 8192

  - `JWKSInline object`

    JWKS supplied directly; no network fetch.

    - `type: "inline"`

    - `keys: array of map[unknown]`

      Inline JWK objects.

      minItems: 1

- `jwks_polling_disabled: optional boolean or null`

  Only `false` is accepted, to re-enable polling after the system pauses it. Polling is paused automatically; sending `true` is rejected.

- `max_jwt_lifetime_seconds: optional number or null`

  Maximum allowed iat→exp spread for assertions from this issuer (1-176400 seconds, i.e. up to 49h). Assertions must carry both `iat` and `exp`; a missing `iat` is rejected.

  minimum: 1, maximum: 176400

- `name: optional string or null`

  Replaces the slug identifier (lowercase, digits, hyphens). Unique within the organization; a duplicate name returns 409.

  minLength: 1, maxLength: 255

## Returns

- `FederationIssuer object`

  Registered external OIDC identity provider.

  Records an external IdP the organization trusts for the RFC 7523
  jwt-bearer grant. The `issuer_url` must match the JWT `iss` claim exactly.

  - `type: "federation_issuer"`

    default: federation_issuer

  - `id: string`

    Tagged ID of the federation issuer.

  - `archived_at: string or null`

    If set, all rules referencing this issuer reject token exchange.

    format: date-time

  - `archived_by_actor_id: string or null`

    Tagged ID (`user_`/`svac_`) of the actor that archived this issuer.

  - `check_jti: boolean`

    Whether the jwt-bearer exchange enforces JTI single-use (replay protection) for tokens from this issuer. Applies only to assertions carrying a `jti` claim; tokens without one are accepted without single-use enforcement.

  - `created_at: string`

    When this issuer was created.

    format: date-time

  - `created_by_actor_id: string or null`

    Tagged ID (`user_`/`svac_`) of the actor that created this issuer.

  - `issuer_url: string`

    The `iss` claim value. Incoming JWTs must match exactly.

  - `jwks: JWKSDiscovery or JWKSExplicitURL or JWKSInline`

    How signing keys are obtained for signature verification.

    - `JWKSDiscovery object`

      JWKS via the issuer's OIDC discovery document.

      - `type: "discovery"`

      - `ca_cert_pem: optional string or null`

        Optional custom CA (PEM) for TLS verification of the JWKS fetch.

        maxLength: 8192

      - `discovery_base: optional string or null`

        Set when the discovery URL differs from `issuer_url`.

    - `JWKSExplicitURL object`

      JWKS fetched from a fixed endpoint.

      - `type: "explicit_url"`

      - `url: string`

        JWKS endpoint.

        minLength: 1

      - `ca_cert_pem: optional string or null`

        Optional custom CA (PEM) for TLS verification of the JWKS fetch.

        maxLength: 8192

    - `JWKSInline object`

      JWKS supplied directly; no network fetch.

      - `type: "inline"`

      - `keys: array of map[unknown]`

        Inline JWK objects.

        minItems: 1

  - `jwks_polling_disabled_at: string or null`

    If set, Anthropic's JWKS poller has paused polling for this issuer after repeated fetch failures. Re-enable by sending `jwks_polling_disabled: false` via the issuer update endpoint (POST) once the upstream JWKS endpoint is fixed. You may need a Console session for this if the issuer backs a rule with any scope other than `workspace:developer` or `workspace:inference`. See [Permissions and constraints](https://platform.claude.com/docs/en/manage-claude/wif-admin-api?sdk=http#permissions-and-constraints).

    format: date-time

  - `max_jwt_lifetime_seconds: number`

    Maximum allowed iat→exp spread for assertions from this issuer (1-176400 seconds, i.e. up to 49h). Assertions must carry both `iat` and `exp`; a missing `iat` is rejected.

  - `name: string`

    Admin-chosen slug identifier.

  - `poll_status: FederationIssuerPollStatus or null`

    Live state of Anthropic's JWKS polling for this issuer. Populated on both single-issuer retrieval and list responses, including archived issuers. Typically null for inline-key issuers (no polling), or when poll status is temporarily unavailable or polling has not started yet.

    - `consecutive_failures: number`

      Consecutive fetch failures since the last success.

    - `last_fetched_at: string or null`

      When the last successful fetch completed.

      format: date-time

    - `next_poll_at: string or null`

      When the next fetch is scheduled. Null if paused.

      format: date-time

  - `updated_at: string`

    When this issuer was last updated.

    format: date-time

  - `updated_by_actor_id: string or null`

    Tagged ID (`user_`/`svac_`) of the actor that last updated this issuer.

## Errors

Any method can also return the general [HTTP errors](https://platform.claude.com/docs/en/api/errors?sdk=http).

Each code below is the value of `error.details.error_code` in the response body.

- `sandbox_egress_restricted` (HTTP status 403)

  The request came from a Claude sandbox with restricted network access, which is not allowed to make this request. Send it from outside the sandbox, or from a sandbox with unrestricted network access.

## Example

```bash
curl https://api.anthropic.com/v1/organizations/federation_issuers/$FEDERATION_ISSUER_ID \
    -H 'Content-Type: application/json' \
    -H 'anthropic-version: 2026-10-21' \
    -H "Authorization: Bearer $ANTHROPIC_API_KEY" \
    -d '{}'
```

### Response (200)

```json
{
  "id": "fdis_01SDCCSbTxrXDpWc1phhtcfK",
  "archived_at": "2019-12-27T18:11:19.117Z",
  "archived_by_actor_id": "archived_by_actor_id",
  "check_jti": true,
  "created_at": "2024-10-30T23:58:27.427722Z",
  "created_by_actor_id": "created_by_actor_id",
  "issuer_url": "https://token.actions.githubusercontent.com",
  "jwks": {
    "type": "discovery",
    "ca_cert_pem": "ca_cert_pem",
    "discovery_base": "discovery_base"
  },
  "jwks_polling_disabled_at": "2019-12-27T18:11:19.117Z",
  "max_jwt_lifetime_seconds": 0,
  "name": "github-actions",
  "poll_status": {
    "consecutive_failures": 0,
    "last_fetched_at": "2019-12-27T18:11:19.117Z",
    "next_poll_at": "2019-12-27T18:11:19.117Z"
  },
  "type": "federation_issuer",
  "updated_at": "2024-10-30T23:58:27.427722Z",
  "updated_by_actor_id": "updated_by_actor_id"
}
```