---
title: Update Federation Rule
url: https://platform.claude.com/docs/en/api/organization/federation/rules/update
---

# Update Federation Rule

**POST** `/v1/organizations/federation_rules/{federation_rule_id}`

**Requires an OAuth access token with the `org:admin` scope**, from `ant auth login --scope org:admin` or a workload identity federation rule; Admin API keys are not accepted. See [Manage WIF with the Admin API](https://platform.claude.com/docs/en/manage-claude/wif-admin-api?sdk=http).

Partially update a federation rule.

`issuer_id` is immutable. `match` and `target` are replaced as whole
objects when set. Referenced service accounts and workspaces must exist
in your organization; invalid references are rejected with a 400 error.
Archived rules cannot be updated; this returns 400. Create a new rule
instead. Rules on well-known shared issuers (GitHub Actions, GitLab,
Buildkite, Terraform Cloud, Google) must constrain tenant identity via
an identity-bearing claim, a tenant-pinning subject prefix (such as
`repo:YOUR_ORG/...`), or a CEL condition referencing one of those
identity claims (e.g. `claims.repository_owner`). On these issuers the
requirement is re-checked on every update; if an existing rule's stored
match does not yet constrain tenant identity, any update (even a rename
or description change) must also supply a conforming `match` in the same
request. With an OAuth token, you can
manage rules whose `oauth_scope` is `workspace:developer` or
`workspace:inference`. For other scopes, you may need a Console session. See
[Permissions and
constraints](https://platform.claude.com/docs/en/manage-claude/wif-admin-api?sdk=http#permissions-and-constraints).

## Path parameters

- `federation_rule_id: string`

  ID of the federation rule to update.

## Headers

- `"anthropic-version": optional string`

  The version of the Claude API you want to use.

  Read more about versioning and our version history [here](https://platform.claude.com/docs/en/api/versioning?sdk=http).

## Body parameters

- `applies_to_all_workspaces: optional boolean or null`

  When true, enables this rule for every workspace in the org (including workspaces created later). Setting `false` is rejected with 400 if no workspace would remain enabled; a rule with only a legacy `workspace_id` binding continues to mint.

- `attributes: optional map[string] or null`

  Replaces the CEL expressions `{name: expr}` extracting named values from claims. Send null to clear them. Not yet supported; any non-empty value is rejected with 400.

- `description: optional string or null`

  Replaces the description. Omit to leave unchanged; send `null` to clear (the field is stored as an empty string).

  maxLength: 2000

- `match: optional FederationRuleMatch or null`

  Replaces the entire match object. All populated matcher fields must pass.

  - `audience: optional string or null`

    Exact match against the `aud` claim (any element if array). When omitted, the JWT's `aud` must still equal Anthropic's expected audience for the issuer; setting this field overrides that default.

    maxLength: 1024

  - `claims: optional map[string] or null`

    Exact-match `{claim: value}` pairs against top-level claims. Only string-valued claims can be matched; use `condition` for non-string claims.

  - `condition: optional string or null`

    CEL expression over claims for logic the structural fields can't express. Must evaluate to a boolean and may reference only the `claims` variable; a constant-true expression (such as `true`) is rejected with 400.

    maxLength: 4096

  - `subject_prefix: optional string or null`

    Match the verified JWT `sub` claim. Exact match unless the value ends with `*`, in which case it is a prefix match. Example: `repo:my-org/my-repo:ref:refs/heads/main`.

    maxLength: 1024

- `name: optional string or null`

  Replaces the slug identifier (lowercase, digits, hyphens). Unique within the organization; a duplicate name returns 409.

  minLength: 1, maxLength: 255

- `oauth_scope: optional string or null`

  Replaces the space-separated OAuth scopes granted on minted tokens. With an OAuth token, you can set `workspace:developer` or `workspace:inference`. To set other scopes, such as `org:admin`, you may need a Console session. See [Permissions and constraints](https://platform.claude.com/docs/en/manage-claude/wif-admin-api?sdk=http#permissions-and-constraints).

  minLength: 1

- `target: optional ServiceAccountTarget or null`

  Replaces the entire target object. Currently always a `service_account` target.

  - `type: "service_account"`

  - `service_account_id: string`

    Tagged ID of the service account to mint tokens for.

  - `service_account_name: optional string or null`

    Service account's display name at read time. Ignored on writes.

- `token_lifetime_seconds: optional number or null`

  Replaces the lifetime in seconds for access tokens minted via this rule (60-86400). Minted tokens are capped at `max(60, min(this value, 2 × remaining assertion validity))` seconds.

  minimum: 60, maximum: 86400

- `workspace_id: optional string or null`

  Replaces the existing single workspace enablement (the previous one is removed). Rejected with 400 if the rule is enabled for more than one workspace; use the `/federation_rules/{federation_rule_id}/workspaces` sub-resource instead.

## Returns

- `FederationRule object`

  Authorization rule binding an external OIDC identity to Anthropic.

  Evaluates the match conditions and mints an OAuth access token for the
  resolved target, scoped to a single workspace where the rule is enabled
  (chosen by the caller at exchange time when the rule is enabled for more
  than one). For rules enabled via `workspace_ids` or
  `applies_to_all_workspaces`, the target service account must be a member
  of that workspace (it is implicitly a member of the default workspace);
  rules carrying only the legacy `workspace_id` binding do not enforce
  this.

  - `type: "federation_rule"`

    default: federation_rule

  - `id: string`

    Tagged ID of the federation rule.

  - `applies_to_all_workspaces: boolean`

    When true, this rule is enabled for every workspace in the org (including ones created after the rule). `workspace_ids` is ignored at exchange time.

  - `archived_at: string or null`

    If set, this rule is archived and rejects token exchange.

    format: date-time

  - `archived_by_actor_id: string or null`

    Tagged ID (`user_`/`svac_`) of the actor that archived this rule.

  - `attributes: map[string] or null`

    CEL expressions extracting named values from claims. Not yet supported; always null.

  - `created_at: string`

    When this rule was created.

    format: date-time

  - `created_by_actor_id: string or null`

    Tagged ID (`user_`/`svac_`) of the actor that created this rule.

  - `description: string or null`

    Optional free-text description.

  - `issuer_id: string`

    Tagged ID of the issuer whose tokens this rule accepts.

  - `issuer_name: string or null`

    Issuer's display name at read time.

  - `match: FederationRuleMatch`

    Conditions the verified JWT must satisfy for this rule to apply. All populated matcher fields must pass.

    - `audience: optional string or null`

      Exact match against the `aud` claim (any element if array). When omitted, the JWT's `aud` must still equal Anthropic's expected audience for the issuer; setting this field overrides that default.

      maxLength: 1024

    - `claims: optional map[string] or null`

      Exact-match `{claim: value}` pairs against top-level claims. Only string-valued claims can be matched; use `condition` for non-string claims.

    - `condition: optional string or null`

      CEL expression over claims for logic the structural fields can't express. Must evaluate to a boolean and may reference only the `claims` variable; a constant-true expression (such as `true`) is rejected with 400.

      maxLength: 4096

    - `subject_prefix: optional string or null`

      Match the verified JWT `sub` claim. Exact match unless the value ends with `*`, in which case it is a prefix match. Example: `repo:my-org/my-repo:ref:refs/heads/main`.

      maxLength: 1024

  - `name: string`

    Admin-chosen slug identifier.

  - `oauth_scope: string`

    Space-separated OAuth scopes granted on the minted token.

  - `target: ServiceAccountTarget`

    What this rule targets. Check `type` before reading the other fields. Tokens minted via a rule whose target `type` is `service_account` act as that service account.

    - `type: "service_account"`

    - `service_account_id: string`

      Tagged ID of the service account to mint tokens for.

    - `service_account_name: optional string or null`

      Service account's display name at read time. Ignored on writes.

  - `token_lifetime_seconds: number`

    Lifetime in seconds of access tokens minted via this rule. Minted tokens are capped at `max(60, min(this value, 2 × remaining assertion validity))` seconds.

  - `updated_at: string`

    When this rule was last updated.

    format: date-time

  - `updated_by_actor_id: string or null`

    Tagged ID (`user_`/`svac_`) of the actor that last updated this rule.

  - `workspace_id: string or null`

    Legacy single-workspace binding. Prefer `workspace_ids` and the `/federation_rules/{federation_rule_id}/workspaces` sub-resource for managing workspace enablement.

  - `workspace_ids: array of string`

    Tagged IDs of the workspaces this rule is enabled for. May be empty for older rules that only carry the legacy `workspace_id` binding. Ignored at exchange time when `applies_to_all_workspaces` is true (the list may still be non-empty).

## Errors

Any method can also return the general [HTTP errors](https://platform.claude.com/docs/en/api/errors?sdk=http).

Each code below is the value of `error.details.error_code` in the response body.

- `sandbox_egress_restricted` (HTTP status 403)

  The request came from a Claude sandbox with restricted network access, which is not allowed to make this request. Send it from outside the sandbox, or from a sandbox with unrestricted network access.

## Example

```bash
curl https://api.anthropic.com/v1/organizations/federation_rules/$FEDERATION_RULE_ID \
    -H 'Content-Type: application/json' \
    -H 'anthropic-version: 2026-10-21' \
    -H "Authorization: Bearer $ANTHROPIC_API_KEY" \
    -d '{}'
```

### Response (200)

```json
{
  "id": "fdrl_01SDCCSbTxrXDpWc1phhtcfK",
  "applies_to_all_workspaces": true,
  "archived_at": "2019-12-27T18:11:19.117Z",
  "archived_by_actor_id": "archived_by_actor_id",
  "attributes": {
    "foo": "string"
  },
  "created_at": "2024-10-30T23:58:27.427722Z",
  "created_by_actor_id": "created_by_actor_id",
  "description": "description",
  "issuer_id": "issuer_id",
  "issuer_name": "issuer_name",
  "match": {
    "audience": "audience",
    "claims": {
      "foo": "string"
    },
    "condition": "condition",
    "subject_prefix": "subject_prefix"
  },
  "name": "prod-deploy-pipeline",
  "oauth_scope": "oauth_scope",
  "target": {
    "service_account_id": "svac_01SDCCSbTxrXDpWc1phhtcfK",
    "type": "service_account",
    "service_account_name": "service_account_name"
  },
  "token_lifetime_seconds": 0,
  "type": "federation_rule",
  "updated_at": "2024-10-30T23:58:27.427722Z",
  "updated_by_actor_id": "updated_by_actor_id",
  "workspace_id": "workspace_id",
  "workspace_ids": [
    "string"
  ]
}
```