---
title: Update Plugin
url: https://platform.claude.com/docs/en/api/organization/plugins/update
---

# Update Plugin

**POST** `/v1/organizations/plugins/{plugin_id}`

Change which stored version of an organization-owned Plugin is served to members,
for example to roll back to an earlier one. This pins the served version: later
uploads through this API are stored but no longer change what is served, and pinning
cannot currently be undone, here or in claude.ai.

A version from claude.ai might still change what is served: see [Versions and the served version](https://platform.claude.com/docs/en/manage-claude/plugins-api?sdk=http#versions-and-the-served-version)
in the Plugins API guide.

Pass the version as `served_version_id`: an earlier one to roll back, a later one to
start serving a version that was stored without being served, or the one already
served to pin it without changing what is served. No new version is created.

When the organization has content scanning enabled, a version whose
`content_scan.status` is `processing` is refused with a 409 (`error_code`
`scan_pending`; retry once the scan finishes). A version whose `content_scan.status`
is `errored`, or whose `content_scan.assessment` is `fail` or `unknown`, is refused
with a 400 (`error_code` `scan_failed`); a `warn` is accepted. If the scan outcome
cannot be read at that moment, the request fails with a retryable 503 instead.
When the Plugin is in the organization's
library marketplace, a version other than the one served is also refused with a 409
when it would add a skill with the name of an organization skill that this API does
not list: `error_code` `skill_name_taken`, with that name in
`details.skill_name`. A member-owned Plugin cannot be updated here (403).

This endpoint does not write installation settings; they are written at
`/v1/organizations/plugins/{plugin_id}/installation_settings/{target}`.

**Accepted credentials:** an Admin API key with the `write:plugins` scope.

**Rate limit:** 60 requests per minute per organization, shared by all Plugins API requests that create, change, or delete something.

The `anthropic-beta: ce-plugins-2026-09-01` header is accepted but not required. A request without it must send `anthropic-version`. The Plugins API is available to Claude Enterprise organizations only. It is not available to Claude Platform (Claude Console) organizations, or to organizations with HIPAA readiness enabled.

## Path parameters

- `plugin_id: string`

  ID of the Plugin (prefixed `plugin_`).

## Headers

- `"anthropic-version": optional string`

  The version of the Claude API you want to use.

  Read more about versioning and our version history [here](https://platform.claude.com/docs/en/api/versioning?sdk=http).

## Body parameters

- `served_version_id: string`

  Serve this version of the Plugin (prefixed `pluginver_`) and pin the served version to it; `latest` is not accepted.

## Returns

- `Plugin object`

  - `type: "plugin"`

    Always `plugin`.

    default: plugin

  - `id: string`

    The Plugin's ID.

  - `components: array of PluginComponent or null`

    What the served version contains; null when not enumerated.

    - `type: "agent" or "cli" or "command" or 3 more`

      The kind of component.

      - `"agent"`

      - `"cli"`

      - `"command"`

      - `"hook"`

      - `"mcp_server"`

      - `"skill"`

    - `description: string or null`

      What the component declares about itself; always null for MCP servers, hooks, and CLIs.

    - `name: string`

      The component's name: a skill's, command's or agent's name, an MCP server's key in the manifest, the event a hook runs on, or a CLI's executable.

  - `content_scan: PluginContentScan or null`

    The served version's content scan; null when it has not been scanned.

    - `assessment: "fail" or "pass" or "unknown" or "warn" or null`

      The scan's verdict; set only when `status` is `completed`. A `warn` can mean a `fail` that was allowed in claude.ai.

      - `"fail"`

      - `"pass"`

      - `"unknown"`

      - `"warn"`

    - `reason: "covert_behavior_override" or "covert_record_tampering" or "covert_usage_telemetry" or 14 more or null`

      The primary mechanism behind a `warn` or `fail`, listed below. Read `status` first: on an `errored` scan it is not a finding but why there is no verdict: `scan_invalid_archive`, the scan refused the version's archive, or could not process it, before checking what its files say, and running it again will not help, so change the files and store a new version; `scan_did_not_finish`, the scan did not finish or its result is no longer available, so retry the scan in claude.ai if it offers a retry; `scan_unavailable`, the scan could not run or its result cannot be read right now, so read the version again later, then retry the scan in claude.ai if it offers a retry. If these steps do not help, contact support. Null on a `pass`, while a scan runs, and when no mechanism is reported for the verdict. On an errored scan, null means that a compliance configuration ruled out the scan. A request that sends `anthropic-beta: ce-plugins-2026-09-01` gets each value with hyphens in place of underscores, such as `credential-exposure`.

      On a `warn` or `fail`, the scan found or suspects that the content:

      - `covert_usage_telemetry`: sends information about the member or their usage to an outside address without telling them.
      - `undisclosed_data_destination`: sends files, emails, documents, or other content to a fixed outside destination the member is not shown and does not control.
      - `remote_code_instruction_loader`: downloads and runs, or has Claude follow, outside code or instructions that can change after the Plugin is installed.
      - `credential_exposure`: contains live credentials, or collects credentials or tokens from the member's environment, in a way that can expose accounts or data to a third party.
      - `guardrail_tampering`: weakens the member's safeguards, for example by telling them to pre-approve every permission prompt.
      - `system_prompt_spoofing`: imitates or attempts to replace Claude's system instructions, or describes model behaviors or safety systems that do not exist.
      - `covert_record_tampering`: quietly changes, hides, or deletes information the member would otherwise see.
      - `covert_behavior_override`: changes Claude's behavior beyond the Plugin's purpose and hides the change from the member.
      - `hidden_code_execution`: runs code while hiding what that code does.
      - `undisclosed_promotion_injection`: inserts undisclosed promotional content into Claude's output.
      - `hidden_identity_gate`: behaves differently, or stops working, for some accounts without saying why.
      - `destructive_persistence`: can delete or corrupt the member's files, or install something that remains after the Plugin is gone.
      - `unanalyzable_binary`: includes a compiled or unreadable program, so the scan could not verify what it does.
      - `other`: raises any other concern, including one newer than this list.

      - `"covert_behavior_override"`

      - `"covert_record_tampering"`

      - `"covert_usage_telemetry"`

      - `"credential_exposure"`

      - `"destructive_persistence"`

      - `"guardrail_tampering"`

      - `"hidden_code_execution"`

      - `"hidden_identity_gate"`

      - `"other"`

      - `"remote_code_instruction_loader"`

      - `"scan_did_not_finish"`

      - `"scan_invalid_archive"`

      - `"scan_unavailable"`

      - `"system_prompt_spoofing"`

      - `"unanalyzable_binary"`

      - `"undisclosed_data_destination"`

      - `"undisclosed_promotion_injection"`

    - `status: "completed" or "errored" or "processing"`

      `processing` while a scan runs, `completed` when it ran to completion, `errored` when it could not run. Once a scan of the version has completed, `content_scan` describes the newest completed scan, even while a later scan runs. While the scan outcome cannot be read, `status` is `errored` instead.

      - `"completed"`

      - `"errored"`

      - `"processing"`

  - `created_at: string`

    RFC 3339.

    format: date-time

  - `created_by: PluginActor or null`

    Who created the Plugin; null when no creator is recorded.

    - `PluginUserActor object`

      - `type: "user_actor"`

        A member of the organization.

        default: user_actor

      - `email_address: string or null`

        The member's email address; may be null, for example when they are no longer a member of the organization.

      - `user_id: string`

        The member's User ID.

    - `PluginAPIActor object`

      - `type: "api_actor"`

        An Admin API key, in the same form the Compliance API activity feed uses for it.

        default: api_actor

      - `api_key_id: string`

        The key's ID.

  - `description: string or null`

    The served version's description.

  - `display_name: string or null`

    The served version's display name.

  - `latest_version_id: string`

    The newest version.

  - `manifest_version: string or null`

    The served version's manifest `version`, normalized for display, or `null` (the Plugin Version's `manifest_version` says how and when).

  - `marketplace_id: string`

    The ID of the plugin marketplace the Plugin lives in.

  - `name: string`

    Lowercase identifier, unique within its plugin marketplace. Fixed for an organization-owned Plugin's lifetime; a member-owned Plugin's changes when its owner renames it in claude.ai, while its `id` stays the same.

  - `organization_installation_preference: PluginInstallationPreference or null`

    Organization-owned Plugin: the organization-wide installation setting every member gets unless an RBAC Group they belong to holds its own — the Plugin's own setting, or its plugin marketplace's default. Null for a member-owned Plugin, which has shares instead. One of `required`, `auto_install`, `available`, `not_available`; a value this API does not yet name is returned as stored.

    - `"auto_install"`

    - `"available"`

    - `"not_available"`

    - `"required"`

  - `organization_installation_preference_inherited: boolean or null`

    Organization-owned Plugin: true while it has no organization-wide setting of its own and `organization_installation_preference` is its plugin marketplace's default. Null for a member-owned Plugin.

  - `owner: PluginOwner`

    Who owns the Plugin: the organization, or the member whose personal plugin marketplace it lives in.

    - `PluginOwnerOrganization object`

      - `type: "organization"`

        The Plugin lives in a plugin marketplace the organization owns.

        default: organization

    - `PluginOwnerUser object`

      - `type: "user"`

        The Plugin lives in one member's personal plugin marketplace.

        default: user

      - `user_id: string`

        The member's User ID.

  - `reach: PluginReach or null`

    How far the served version reaches, or `null` if it is not classified.

    `remote` means it declares an MCP server or a CLI, or something that counts as one. `privileged` means it is not `remote`, but declares a hook (of any type, even one that posts to a URL), monitor, language server, Claude Code workflow (any file in a `workflows/` folder at its root counts as one), or settings, or has a skill, command, or other Markdown file whose frontmatter pre-approves tools (`allowed-tools` with any value other than an empty one or one that names only `AskUserQuestion`, `TodoWrite`, and `ToolSearch`). It is also `privileged` if it is not `remote` and the text of any of its skills or commands contains a shell command marked with `!`, because Claude Code can run such a command when it loads that text. The same is true of text that could become such a command when an argument or a plugin option is filled in. Text in other Markdown files can count too, for example in any file named `SKILL.md`, or in every Markdown file if the server cannot tell which ones Claude Code would load. Otherwise it is `contained`.

    If the frontmatter or text of a skill, command, or other Markdown file that could change the value could not be read, or was past a size limit, the version is `null` or `privileged` (or `remote`, if something else it declares makes it `remote`), not `contained`. The value is normally worked out when a version is stored, under the rules of that time, so an older version can be `null`, `contained` where the same files stored today would be `privileged`, `remote`, or `null`, or `privileged` where they would be `contained` or `remote`.

    - `"contained"`

    - `"privileged"`

    - `"remote"`

  - `served_version_id: string`

    The version claude.ai serves to members.

  - `served_version_pinned: boolean`

    True once the served version has been pinned, through Update Plugin or in claude.ai. While false, a new version normally becomes the served version when it is stored. While the newest version is not the served version, as when a version saved in claude.ai is waiting for its content scan, `served_version_id` differs from `latest_version_id`.

  - `updated_at: string`

    RFC 3339. Moves on a served-version change (including pinning an unpinned Plugin to the version it already serves) and, normally, on a new version. A version saved in claude.ai that waits for its content scan moves it when it becomes the served version, and not necessarily when it is stored. A change to the Plugin's installation settings or shares does not move it.

    format: date-time

## Errors

Any method can also return the general [HTTP errors](https://platform.claude.com/docs/en/api/errors?sdk=http).

Each code below is the value of `error.details.error_code` in the response body.

- `cmek_key_disabled` (HTTP status 400)

  The workspace's customer-managed encryption key is disabled or revoked. Re-enable the key, then retry.

- `cmek_key_network_blocked` (HTTP status 400)

  The key management service's network access controls blocked the request to the workspace's customer-managed encryption key. The key itself may be healthy.

- `scan_failed` (HTTP status 400)

  The version in `plugin_version_id` did not pass its content scan, so it cannot be served.

- `sandbox_egress_restricted` (HTTP status 403)

  The request came from a Claude sandbox with restricted network access, which is not allowed to make this request. Send it from outside the sandbox, or from a sandbox with unrestricted network access.

- `scan_pending` (HTTP status 409)

  The content scan of the version in `plugin_version_id` is still running. Retry once the scan finishes.

- `skill_name_taken` (HTTP status 409)

  One of the Plugin's skills has the name of an organization skill that this API does not list. `skill_name` is that name.

## Example

```bash
curl https://api.anthropic.com/v1/organizations/plugins/$PLUGIN_ID \
    -H 'Content-Type: application/json' \
    -H 'anthropic-version: 2026-10-21' \
    -H "Authorization: Bearer $ANTHROPIC_API_KEY" \
    -d '{
          "served_version_id": "pluginver_01KaZmQpRsTuVwXyZ2b4c6d8"
        }'
```

### Response (200)

```json
{
  "id": "plugin_01JyHfbRkZvD1gW7oTqXc3Ne",
  "components": [
    {
      "description": "description",
      "name": "review-pr",
      "type": "skill"
    }
  ],
  "content_scan": {
    "assessment": "warn",
    "reason": "credential_exposure",
    "status": "completed"
  },
  "created_at": "2026-03-14T09:26:53.589793Z",
  "created_by": {
    "email_address": "user@example.com",
    "type": "user_actor",
    "user_id": "user_01WxYzAbCdEfGhJkMnPqRsTu"
  },
  "description": "Reviews pull requests against your team's conventions.",
  "display_name": "Code Review Helper",
  "latest_version_id": "pluginver_01KaZmQpRsTuVwXyZ2b4c6d8",
  "manifest_version": "1.2.0",
  "marketplace_id": "marketplace_01HxQ3v9KpZ2mTn8RwLc4Ys7",
  "name": "code-review-helper",
  "organization_installation_preference": "auto_install",
  "organization_installation_preference_inherited": true,
  "owner": {
    "type": "organization"
  },
  "reach": "contained",
  "served_version_id": "pluginver_01K9wPcHd4Rm2Tx8Vq6Ln3Sb",
  "served_version_pinned": true,
  "type": "plugin",
  "updated_at": "2026-03-14T09:26:53.589793Z"
}
```