---
title: Update Plugin Marketplace
url: https://platform.claude.com/docs/en/api/organization/plugin_marketplaces/update
---

# Update Plugin Marketplace

**POST** `/v1/organizations/plugin_marketplaces/{marketplace_id}`

Set the default installation setting of one of the organization's own plugin
marketplaces. Every Plugin in it without a setting of its own gets this default as
its organization-wide setting, including Plugins added later.

Pass it as `default_installation_preference`. A member's personal marketplace
cannot be updated here (403).

**Accepted credentials:** an Admin API key with the `write:plugins` scope.

**Rate limit:** 60 requests per minute per organization, shared by all Plugins API requests that create, change, or delete something.

The `anthropic-beta: ce-plugins-2026-09-01` header is accepted but not required. A request without it must send `anthropic-version`. The Plugins API is available to Claude Enterprise organizations only. It is not available to Claude Platform (Claude Console) organizations, or to organizations with HIPAA readiness enabled.

## Path parameters

- `marketplace_id: string`

  ID of the plugin marketplace (prefixed `marketplace_`).

## Headers

- `"anthropic-version": optional string`

  The version of the Claude API you want to use.

  Read more about versioning and our version history [here](https://platform.claude.com/docs/en/api/versioning?sdk=http).

## Body parameters

- `default_installation_preference: PluginInstallationPreference`

  The organization-wide installation setting every Plugin in the marketplace without one of its own gets: one of `required`, `auto_install`, `available`, `not_available`. Once set it can be changed but not removed.

  - `"auto_install"`

  - `"available"`

  - `"not_available"`

  - `"required"`

## Returns

- `PluginMarketplace object`

  - `type: "plugin_marketplace"`

    Always `plugin_marketplace`.

    default: plugin_marketplace

  - `id: string`

    The plugin marketplace's ID, prefixed `marketplace_`.

  - `created_at: string`

    RFC 3339.

    format: date-time

  - `default_installation_preference: PluginInstallationPreference or null`

    Organization plugin marketplace: the organization-wide setting every Plugin in it with no setting of its own gets. Null for a member's personal plugin marketplace. One of `required`, `auto_install`, `available`, `not_available`; a value this API does not yet name is returned as stored.

    - `"auto_install"`

    - `"available"`

    - `"not_available"`

    - `"required"`

  - `last_sync_ended_at: string or null`

    RFC 3339. When the most recent synchronization attempt to finish did so, whatever its outcome; for a repository plugin marketplace no synchronization has run on yet, when it was created. Null for a plugin marketplace that is not synchronized from a repository.

    format: date-time

  - `last_sync_read_sha: string or null`

    The commit the last synchronization attempt that reached the repository read, whether or not its content was then accepted (see `sync_status`); an attempt that ends `failed_auth` or `failed_transient` leaves it unchanged. Null until an attempt has first read the repository, and for a plugin marketplace that is not synchronized from a repository.

  - `name: string`

    Fixed for the plugin marketplace's lifetime.

  - `owner: PluginOwner`

    The organization, or the member whose personal plugin marketplace it is.

    - `PluginOwnerOrganization object`

      - `type: "organization"`

        The Plugin lives in a plugin marketplace the organization owns.

        default: organization

    - `PluginOwnerUser object`

      - `type: "user"`

        The Plugin lives in one member's personal plugin marketplace.

        default: user

      - `user_id: string`

        The member's User ID.

  - `source: PluginMarketplaceSource`

    Where the plugin marketplace's Plugins come from: `manual` when they are uploaded; `github`, `gitlab` or `public_git` when they are synchronized from the Git repository the owner connected, into which nothing can be uploaded; `directory` is Anthropic's own catalog, which this API does not list. A value this API does not yet name is returned as stored.

    - `"directory"`

    - `"github"`

    - `"gitlab"`

    - `"manual"`

    - `"public_git"`

  - `sync_status: "failed_auth" or "failed_content" or "failed_limits" or 3 more or null`

    Outcome of the plugin marketplace's most recent synchronization: one of `success`, `in_progress`, `failed_content`, `failed_transient`, `failed_auth`, `failed_limits`; a value this API does not yet name is returned as stored. Null until a synchronization is first attempted — so always for a `manual` plugin marketplace.

    - `"failed_auth"`

    - `"failed_content"`

    - `"failed_limits"`

    - `"failed_transient"`

    - `"in_progress"`

    - `"success"`

## Errors

Any method can also return the general [HTTP errors](https://platform.claude.com/docs/en/api/errors?sdk=http).

Each code below is the value of `error.details.error_code` in the response body.

- `sandbox_egress_restricted` (HTTP status 403)

  The request came from a Claude sandbox with restricted network access, which is not allowed to make this request. Send it from outside the sandbox, or from a sandbox with unrestricted network access.

## Example

```bash
curl https://api.anthropic.com/v1/organizations/plugin_marketplaces/$MARKETPLACE_ID \
    -H 'Content-Type: application/json' \
    -H 'anthropic-version: 2026-10-21' \
    -H "Authorization: Bearer $ANTHROPIC_API_KEY" \
    -d '{
          "default_installation_preference": "available"
        }'
```

### Response (200)

```json
{
  "id": "marketplace_01HxQ3v9KpZ2mTn8RwLc4Ys7",
  "created_at": "2026-03-14T09:26:53.589793Z",
  "default_installation_preference": "auto_install",
  "last_sync_ended_at": "2026-03-14T09:26:53.589793Z",
  "last_sync_read_sha": "9fceb02d0ae598e95dc970b74767f19372d61af8",
  "name": "engineering-tools",
  "owner": {
    "type": "organization"
  },
  "source": "directory",
  "sync_status": "success",
  "type": "plugin_marketplace"
}
```