---
title: Update RBAC Group
url: https://platform.claude.com/docs/en/api/organization/rbac_groups/update
---

# Update RBAC Group

**POST** `/v1/organizations/rbac_groups/{rbac_group_id}`

Update an RBAC Group's name. Groups provisioned by an identity provider (source type `"scim"`) cannot be modified via the API.

The RBAC Groups API is available to Claude Enterprise organizations only.

## Path parameters

- `rbac_group_id: string`

  ID of the RBAC Group.

## Headers

- `"anthropic-version": optional string`

  The version of the Claude API you want to use.

  Read more about versioning and our version history [here](https://platform.claude.com/docs/en/api/versioning?sdk=http).

## Body parameters

- `name: optional string or null`

  Name of the RBAC Group. Not uniqueness-enforced.

  minLength: 1, maxLength: 255

## Returns

- `RBACGroup object`

  - `type: "rbac_group"`

    Object type.

    For RBAC Groups, this is always `"rbac_group"`.

    default: rbac_group

  - `id: string`

    ID of the RBAC Group.

  - `created_at: string`

    RFC 3339 timestamp of when the RBAC Group was created.

    format: date-time

  - `name: string`

    Name of the RBAC Group. Not uniqueness-enforced.

  - `role_ids: array of string or null`

    RBAC Role IDs attached to this RBAC Group. Role attachment is managed in the admin settings and is read-only on this API. `null` means role data was temporarily unavailable — retry to distinguish from an empty list.

  - `source_type: "direct" or "scim"`

    How the RBAC Group was created: `"direct"` for groups created directly (for example, in the organization's admin settings), `"scim"` for groups provisioned by the identity provider.

    - `"direct"`

    - `"scim"`

  - `updated_at: string`

    RFC 3339 timestamp of when the RBAC Group was last updated.

    format: date-time

## Errors

Any method can also return the general [HTTP errors](https://platform.claude.com/docs/en/api/errors?sdk=http).

Each code below is the value of `error.details.error_code` in the response body.

- `sandbox_egress_restricted` (HTTP status 403)

  The request came from a Claude sandbox with restricted network access, which is not allowed to make this request. Send it from outside the sandbox, or from a sandbox with unrestricted network access.

## Example

```bash
curl https://api.anthropic.com/v1/organizations/rbac_groups/$RBAC_GROUP_ID \
    -H 'Content-Type: application/json' \
    -H 'anthropic-version: 2026-10-21' \
    -H "Authorization: Bearer $ANTHROPIC_API_KEY" \
    -d '{
          "name": "Engineering"
        }'
```

### Response (200)

```json
{
  "id": "rbac_group_012rppKaSVsmTo6NqRDXQXNF",
  "created_at": "2024-10-30T23:58:27.427722Z",
  "name": "Engineering",
  "role_ids": [
    "rbac_role_016J8xVtKpDq3Wy9ZmN2hR4s"
  ],
  "source_type": "direct",
  "type": "rbac_group",
  "updated_at": "2024-10-30T23:58:27.427722Z"
}
```