---
title: Update Service Account
url: https://platform.claude.com/docs/en/api/organization/service_accounts/update
---

# Update Service Account

**POST** `/v1/organizations/service_accounts/{service_account_id}`

**Requires an OAuth access token with the `org:admin` scope**, from `ant auth login --scope org:admin` or a workload identity federation rule; Admin API keys are not accepted. See [Manage WIF with the Admin API](https://platform.claude.com/docs/en/manage-claude/wif-admin-api?sdk=http).

Update a service account.

Only `description` and `organization_role` are mutable; `name` cannot be
changed. Archived service accounts cannot be updated; this returns 400.
To set `organization_role` to `admin` (even when unchanged), you may need an
interactive credential (a user OAuth token or a Console session). See
[Permissions and
constraints](https://platform.claude.com/docs/en/manage-claude/wif-admin-api?sdk=http#permissions-and-constraints).

## Path parameters

- `service_account_id: string`

  ID of the service account to update.

## Headers

- `"anthropic-version": optional string`

  The version of the Claude API you want to use.

  Read more about versioning and our version history [here](https://platform.claude.com/docs/en/api/versioning?sdk=http).

## Body parameters

- `description: optional string or null`

  Replaces the description. Omit to leave unchanged; send `null` to clear (the field is stored as an empty string).

  maxLength: 2000

- `organization_role: optional "admin" or "developer" or null`

  Replaces the org-level role. Omit or send `null` to leave unchanged.

  - `"admin"`

  - `"developer"`

## Returns

- `ServiceAccount object`

  Named non-human identity within the caller's organization.

  A service account is a pure identity: name + org. Authorization lives on
  whatever references it (federation rules).

  - `type: "service_account"`

    default: service_account

  - `id: string`

    Tagged ID of the service account.

  - `archived_at: string or null`

    If set, this service account is archived.

    format: date-time

  - `archived_by_actor_id: string or null`

    Tagged ID (`user_`/`svac_`) of the actor that archived this service account.

  - `created_at: string`

    When this service account was created.

    format: date-time

  - `created_by_actor_id: string or null`

    Tagged ID (`user_`/`svac_`) of the actor that created this service account.

  - `description: string or null`

    Optional free-text description.

  - `name: string`

    Admin-chosen slug identifier.

  - `organization_role: "admin" or "developer"`

    Org-level role. A token with `org:admin` scope can do only what the service account's roles allow. Rules granting `org:admin` are managed in the Console.

    - `"admin"`

    - `"developer"`

  - `updated_at: string`

    When this service account was last updated.

    format: date-time

  - `updated_by_actor_id: string or null`

    Tagged ID (`user_`/`svac_`) of the actor that last updated this service account.

## Errors

Any method can also return the general [HTTP errors](https://platform.claude.com/docs/en/api/errors?sdk=http).

Each code below is the value of `error.details.error_code` in the response body.

- `sandbox_egress_restricted` (HTTP status 403)

  The request came from a Claude sandbox with restricted network access, which is not allowed to make this request. Send it from outside the sandbox, or from a sandbox with unrestricted network access.

## Example

```bash
curl https://api.anthropic.com/v1/organizations/service_accounts/$SERVICE_ACCOUNT_ID \
    -H 'Content-Type: application/json' \
    -H 'anthropic-version: 2026-10-21' \
    -H "Authorization: Bearer $ANTHROPIC_API_KEY" \
    -d '{}'
```

### Response (200)

```json
{
  "id": "svac_01SDCCSbTxrXDpWc1phhtcfK",
  "archived_at": "2019-12-27T18:11:19.117Z",
  "archived_by_actor_id": "archived_by_actor_id",
  "created_at": "2024-10-30T23:58:27.427722Z",
  "created_by_actor_id": "created_by_actor_id",
  "description": "description",
  "name": "ci-deploy-bot",
  "organization_role": "admin",
  "type": "service_account",
  "updated_at": "2024-10-30T23:58:27.427722Z",
  "updated_by_actor_id": "updated_by_actor_id"
}
```