---
title: Update Service Account Workspace Member
url: https://platform.claude.com/docs/en/api/organization/workspaces/service_accounts/update
---

# Update Service Account Workspace Member

**POST** `/v1/organizations/workspaces/{workspace_id}/service_accounts/{service_account_id}`

**Requires an OAuth access token with the `org:admin` scope**, from `ant auth login --scope org:admin` or a workload identity federation rule; Admin API keys are not accepted. See [Manage WIF with the Admin API](https://platform.claude.com/docs/en/manage-claude/wif-admin-api?sdk=http).

Change a service account's role in a workspace.

The new `workspace_role` replaces the current one. Only explicit
memberships can be updated; to set a role on the implicit
default-workspace membership, add the service account explicitly with
`POST /workspaces/{workspace_id}/service_accounts`. Archived workspaces
return 400. Archived service accounts cannot be updated and are
rejected.

## Path parameters

- `workspace_id: string`

  ID of the workspace.

- `service_account_id: string`

  ID of the service account.

## Headers

- `"anthropic-version": optional string`

  The version of the Claude API you want to use.

  Read more about versioning and our version history [here](https://platform.claude.com/docs/en/api/versioning?sdk=http).

## Body parameters

- `workspace_role: NoBillingWorkspaceRole`

  New role for the service account in this workspace.

  - `"workspace_admin"`

  - `"workspace_developer"`

  - `"workspace_restricted_developer"`

  - `"workspace_user"`

## Returns

- `ServiceAccountWorkspaceMember object`

  - `type: "service_account_workspace_member"`

    default: service_account_workspace_member

  - `created_by_actor_id: string or null`

    Tagged ID (`user_...`/`svac_...`) of the actor who created this membership.

  - `implicit: boolean or null`

    True when this is the implicit default-workspace membership every service account has when no explicit membership exists. Implicit memberships have role `workspace_user` and cannot be removed.

  - `service_account_id: string`

    Tagged service account ID (`svac_...`).

  - `workspace_id: string`

    Tagged workspace ID (`wrkspc_...`).

  - `workspace_role: WorkspaceRole`

    Role of the service account in this workspace. Service accounts cannot hold the `workspace_billing` role.

    - `"workspace_admin"`

    - `"workspace_billing"`

    - `"workspace_developer"`

    - `"workspace_restricted_developer"`

    - `"workspace_user"`

## Errors

Any method can also return the general [HTTP errors](https://platform.claude.com/docs/en/api/errors?sdk=http).

Each code below is the value of `error.details.error_code` in the response body.

- `sandbox_egress_restricted` (HTTP status 403)

  The request came from a Claude sandbox with restricted network access, which is not allowed to make this request. Send it from outside the sandbox, or from a sandbox with unrestricted network access.

## Example

```bash
curl https://api.anthropic.com/v1/organizations/workspaces/$WORKSPACE_ID/service_accounts/$SERVICE_ACCOUNT_ID \
    -H 'Content-Type: application/json' \
    -H 'anthropic-version: 2026-10-21' \
    -H "Authorization: Bearer $ANTHROPIC_API_KEY" \
    -d '{
          "workspace_role": "workspace_admin"
        }'
```

### Response (200)

```json
{
  "created_by_actor_id": "created_by_actor_id",
  "implicit": true,
  "service_account_id": "service_account_id",
  "type": "service_account_workspace_member",
  "workspace_id": "workspace_id",
  "workspace_role": "workspace_admin"
}
```