---
title: Update User
url: https://platform.claude.com/docs/en/api/organization/users/update
---

# Update User

**POST** `/v1/organizations/users/{user_id}`

Update a member's organization role.

## Path parameters

- `user_id: string`

  ID of the User.

## Headers

- `"anthropic-version": optional string`

  The version of the Claude API you want to use.

  Read more about versioning and our version history [here](https://platform.claude.com/docs/en/api/versioning?sdk=http).

## Body parameters

- `role: "billing" or "claude_code_user" or "developer" or 2 more`

  New role for the User.

  The accepted values depend on the organization type. Console and API organizations accept `user`, `developer`, `billing`, and `claude_code_user`; `admin` cannot be assigned through the API. Claude Enterprise organizations accept `user` and `managed`; changing a User's role to `managed` requires the `write:rbac_groups` scope in addition to `write:members`.

  - `"billing"`

  - `"claude_code_user"`

  - `"developer"`

  - `"managed"`

  - `"user"`

## Returns

- `OrganizationUser object`

  - `type: "user"`

    Object type.

    For Users, this is always `"user"`.

    default: user

  - `id: string`

    ID of the User.

  - `added_at: string`

    RFC 3339 datetime string indicating when the User joined the Organization.

    format: date-time

  - `email: string`

    Email of the User.

  - `name: string`

    Name of the User.

  - `role: OrganizationRole`

    Organization role of the User.

    - `"admin"`

    - `"billing"`

    - `"claude_code_user"`

    - `"developer"`

    - `"managed"`

    - `"membership_admin"`

    - `"owner"`

    - `"primary_owner"`

    - `"user"`

## Errors

Any method can also return the general [HTTP errors](https://platform.claude.com/docs/en/api/errors?sdk=http).

Each code below is the value of `error.details.error_code` in the response body.

- `sandbox_egress_restricted` (HTTP status 403)

  The request came from a Claude sandbox with restricted network access, which is not allowed to make this request. Send it from outside the sandbox, or from a sandbox with unrestricted network access.

## Example

```bash
curl https://api.anthropic.com/v1/organizations/users/$USER_ID \
    -H 'Content-Type: application/json' \
    -H 'anthropic-version: 2026-10-21' \
    -H "Authorization: Bearer $ANTHROPIC_API_KEY" \
    -d '{
          "role": "user"
        }'
```

### Response (200)

```json
{
  "id": "user_01WxYzAbCdEfGhJkMnPqRsTu",
  "added_at": "2024-10-30T23:58:27.427722Z",
  "email": "user@example.com",
  "name": "Jane Doe",
  "role": "admin",
  "type": "user"
}
```