---
title: Update Workspace
url: https://platform.claude.com/docs/en/api/organization/workspaces/update
---

# Update Workspace

**POST** `/v1/organizations/workspaces/{workspace_id}`

Update Workspace

## Path parameters

- `workspace_id: string`

## Headers

- `"anthropic-version": optional string`

  The version of the Claude API you want to use.

  Read more about versioning and our version history [here](https://platform.claude.com/docs/en/api/versioning?sdk=http).

## Body parameters

- `data_residency: optional DataResidencyUpdateConfig or null`

  Data residency configuration for the workspace.

  - `allowed_inference_geos: optional array of AllowedInferenceGeo or "unrestricted" or null`

    Permitted inference geo values. Use 'unrestricted' to allow all geos, or a list of specific geos.

    - `Geos = array of AllowedInferenceGeo`

      - `"global"`

      - `"us"`

    - `"unrestricted"`

  - `default_inference_geo: optional "global" or "us" or null`

    Default inference geo applied when requests omit the parameter. Must be a member of `allowed_inference_geos` unless `allowed_inference_geos` is `"unrestricted"`.

    - `"global"`

    - `"us"`

- `display_color: optional string`

  Hex color code representing the Workspace in the Anthropic Console.

  maxLength: 7, pattern: ^#[0-9A-Fa-f]{6}$

- `external_key_id: optional string`

  ID of the customer-managed encryption key (CMEK) configuration to use for this
  Workspace. Setting this field requires CMEK to be enabled for your
  organization. When set, data stored for this Workspace is encrypted with the
  referenced key. Create key configurations with the External Keys API. On
  Claude Platform on AWS the value for an AWS KMS key is the key's ARN, and your
  organization's own key must be a single-Region key in the same Region as the
  Workspace. If that key is outside the Workspace's AWS account, it can be attached
  only by updating an active Workspace. On that platform the key is validated
  against this Workspace when it is attached, so a key-policy problem is reported
  as an error on this request. This field is write-once: once a key is attached to
  a Workspace it cannot be detached or replaced. To rotate key material, rotate
  the underlying key on your cloud KMS; the `external_key_id` stays the same.

- `name: optional string`

  Name of the Workspace.

  minLength: 1, maxLength: 255

- `tags: optional map[string] or null`

  User-defined tags as string key-value pairs. Keys may not begin with `anthropic`.

- `user_profile_id: optional string`

  ID of a user profile to attach to the Workspace. Every inference request through the Workspace must then name this user profile; the API rejects a request that names none or a different one. Once set, it can't be replaced or removed (sending the same ID again changes nothing), and the user profile can't be deleted until every Workspace that has it is archived. It can't be set on a Workspace whose External Key isn't bound to this user profile. The default Workspace can't have a user profile.

## Returns

- `Workspace object`

  - `type: "workspace"`

    Object type.

    For Workspaces, this is always `"workspace"`.

    default: workspace

  - `id: string`

    ID of the Workspace.

  - `archived_at: string or null`

    RFC 3339 datetime string indicating when the Workspace was archived, or `null` if the Workspace is not archived.

    format: date-time

  - `compartment_id: string`

    Identifier for this Workspace's encryption compartment. When you configure an
    AWS KMS customer-managed encryption key (CMEK) that isn't bound to a user
    profile, reference this value in your KMS key-policy condition so the key is
    scoped to this compartment. On GCP and Azure, Anthropic enforces the compartment
    binding automatically; you do not need to reference this value in your key
    configuration. See the CMEK integration guide for the required key
    configuration; unless your organization is on Claude Platform on AWS, it
    includes a separate value used during key validation. On Claude Platform on AWS
    there is no separate validation value: your organization's own key is validated
    against this Workspace's own value when it is attached, so if its key policy
    uses the compartment condition, add this value to it before attaching the key.

  - `created_at: string`

    RFC 3339 datetime string indicating when the Workspace was created.

    format: date-time

  - `data_residency: DataResidency`

    Data residency configuration.

    - `allowed_inference_geos: array of AllowedInferenceGeo or "unrestricted"`

      Permitted inference geo values. 'unrestricted' means all geos are allowed.

      - `Geos = array of AllowedInferenceGeo`

        - `"global"`

        - `"us"`

      - `"unrestricted"`

    - `default_inference_geo: "global" or "us"`

      Default inference geo applied when requests omit the parameter.

      - `"global"`

      - `"us"`

    - `workspace_geo: "us"`

      Geographic region for workspace data storage. Immutable after creation.

  - `display_color: string`

    Hex color code representing the Workspace in the Anthropic Console.

  - `external_key_id: string or null`

    ID of the customer-managed encryption key (CMEK) configuration to use for this
    Workspace. Setting this field requires CMEK to be enabled for your
    organization. When set, data stored for this Workspace is encrypted with the
    referenced key. Create key configurations with the External Keys API. On
    Claude Platform on AWS the value for an AWS KMS key is the key's ARN, and your
    organization's own key must be a single-Region key in the same Region as the
    Workspace. If that key is outside the Workspace's AWS account, it can be attached
    only by updating an active Workspace. On that platform the key is validated
    against this Workspace when it is attached, so a key-policy problem is reported
    as an error on this request. This field is write-once: once a key is attached to
    a Workspace it cannot be detached or replaced. To rotate key material, rotate
    the underlying key on your cloud KMS; the `external_key_id` stays the same.

  - `name: string`

    Name of the Workspace.

  - `tags: map[string]`

    User-defined tags as string key-value pairs. Keys may not begin with `anthropic`.

  - `user_profile_id: string or null`

    ID of the user profile attached to the Workspace, or null if it has none. Every inference request through a Workspace that has a user profile must name that profile.

## Errors

Any method can also return the general [HTTP errors](https://platform.claude.com/docs/en/api/errors?sdk=http).

Each code below is the value of `error.details.error_code` in the response body.

- `access_transparency_required` (HTTP status 400)

  The request needs Access Transparency, which is off, and can't turn it on. The error's `message` says what to do next.

- `baa_confirmation_required` (HTTP status 400)

  The organization has a Business Associate Agreement (BAA), which does not cover Enterprise Frontier Safeguards, so the request changed nothing. Make the change in the Claude Console and confirm that no protected health information (PHI) will be sent to the Workspace.

- `external_key_validation_failed` (HTTP status 400)

  The External Key failed Anthropic's validation, so the request was refused. The message gives the reason, if there is one.

- `external_key_validation_timed_out` (HTTP status 400)

  Anthropic's validation of the External Key did not finish in time, so the request was refused. Wait a moment, then send the request again.

- `key_profile_mismatch` (HTTP status 400)

  After this request, the External Key and the Workspace would not have the same user profile. A key and its Workspace must have the same user profile, or both have none.

- `storage_profile_mismatch` (HTTP status 400)

  The Workspace's storage and its user profile don't match: the Workspace and its storage must have the same user profile, or both have none.

- `user_profile_cleared` (HTTP status 400)

  An earlier delete of a user profile removed it from the Workspace, and a user profile can't be attached to that Workspace again. Create a new Workspace for the user profile.

- `user_profile_not_found` (HTTP status 400)

  The request depends on a user profile that does not exist in the organization or is no longer active. The request either names this user profile by ID, or names a resource, such as an External Key, that is bound to it.

- `workspace_policy_violation` (HTTP status 400)

  The request breaks the organization's Workspace Policy. The message says which rule it broke; an organization admin can see and change the policy in the Console.

- `sandbox_egress_restricted` (HTTP status 403)

  The request came from a Claude sandbox with restricted network access, which is not allowed to make this request. Send it from outside the sandbox, or from a sandbox with unrestricted network access.

- `external_key_changed` (HTTP status 409)

  The external key changed while the request was validating it. Send the request again.

- `change_outcome_unknown` (HTTP status 503)

  Some of the request's changes may have been saved and others not. Send the same request again to finish it; changes already saved aren't repeated.

## Example

```bash
curl https://api.anthropic.com/v1/organizations/workspaces/$WORKSPACE_ID \
    -H 'Content-Type: application/json' \
    -H 'anthropic-version: 2026-10-21' \
    -H "Authorization: Bearer $ANTHROPIC_API_KEY" \
    -d '{
          "display_color": "#6C5BB9",
          "external_key_id": "ekey_01SDCCSbTxrXDpWc1phhtcfK",
          "name": "Workspace Name",
          "tags": {
            "env": "prod",
            "team": "platform"
          },
          "user_profile_id": "uprof_01SDCCSbTxrXDpWc1phhtcfK"
        }'
```

### Response (200)

```json
{
  "id": "wrkspc_01AbCdEfGhJkLmNpQrStUvWx",
  "archived_at": "2024-11-01T23:59:27.427722Z",
  "compartment_id": "f8a7b6c5-4d3e-4f1a-8b9c-0d1e2f3a4b5c",
  "created_at": "2024-10-30T23:58:27.427722Z",
  "data_residency": {
    "allowed_inference_geos": "unrestricted",
    "default_inference_geo": "global",
    "workspace_geo": "us"
  },
  "display_color": "#6C5BB9",
  "external_key_id": "ekey_01SDCCSbTxrXDpWc1phhtcfK",
  "name": "Workspace Name",
  "tags": {
    "env": "prod",
    "team": "platform"
  },
  "type": "workspace",
  "user_profile_id": "uprof_01SDCCSbTxrXDpWc1phhtcfK"
}
```

## Example (Claude Platform on AWS)

```bash
curl https://aws-external-anthropic.$AWS_REGION.api.aws/v1/organizations/workspaces/$WORKSPACE_ID \
    -H 'Content-Type: application/json' \
    -H 'anthropic-version: 2026-10-21' \
    --aws-sigv4 "aws:amz:$AWS_REGION:aws-external-anthropic" \
    --user "$AWS_ACCESS_KEY_ID:$AWS_SECRET_ACCESS_KEY" \
    -H "x-amz-security-token: $AWS_SESSION_TOKEN" \
    -H "anthropic-workspace-id: $ANTHROPIC_AWS_WORKSPACE_ID" \
    -d '{
          "display_color": "#6C5BB9",
          "external_key_id": "ekey_01SDCCSbTxrXDpWc1phhtcfK",
          "name": "Workspace Name",
          "tags": {
            "env": "prod",
            "team": "platform"
          },
          "user_profile_id": "uprof_01SDCCSbTxrXDpWc1phhtcfK"
        }'
```

## Example (Google Cloud, Anthropic managed)

```bash
curl https://claude.googleapis.com/v1/projects/$ANTHROPIC_GOOGLE_CLOUD_PROJECT/locations/global/claudeOrganization/invoke/v1/organizations/workspaces/$WORKSPACE_ID \
    -H 'Content-Type: application/json' \
    -H 'anthropic-version: 2026-10-21' \
    -H "Authorization: Bearer $(gcloud auth application-default print-access-token)" \
    -d '{
          "display_color": "#6C5BB9",
          "external_key_id": "ekey_01SDCCSbTxrXDpWc1phhtcfK",
          "name": "Workspace Name",
          "tags": {
            "env": "prod",
            "team": "platform"
          },
          "user_profile_id": "uprof_01SDCCSbTxrXDpWc1phhtcfK"
        }'
```