---
title: Update Workspace Member
url: https://platform.claude.com/docs/en/api/organization/workspaces/members/update
---

# Update Workspace Member

**POST** `/v1/organizations/workspaces/{workspace_id}/members/{user_id}`

Update Workspace Member

## Path parameters

- `workspace_id: string`

  ID of the Workspace.

- `user_id: string`

  ID of the User.

## Headers

- `"anthropic-version": optional string`

  The version of the Claude API you want to use.

  Read more about versioning and our version history [here](https://platform.claude.com/docs/en/api/versioning?sdk=http).

## Body parameters

- `workspace_role: WorkspaceRole`

  New workspace role for the User.

  - `"workspace_admin"`

  - `"workspace_billing"`

  - `"workspace_developer"`

  - `"workspace_restricted_developer"`

  - `"workspace_user"`

## Returns

- `WorkspaceMember object`

  - `type: "workspace_member"`

    Object type.

    For Workspace Members, this is always `"workspace_member"`.

    default: workspace_member

  - `user_id: string`

    ID of the User.

  - `workspace_id: string`

    ID of the Workspace.

  - `workspace_role: WorkspaceRole`

    Role of the Workspace Member.

    - `"workspace_admin"`

    - `"workspace_billing"`

    - `"workspace_developer"`

    - `"workspace_restricted_developer"`

    - `"workspace_user"`

## Errors

Any method can also return the general [HTTP errors](https://platform.claude.com/docs/en/api/errors?sdk=http).

Each code below is the value of `error.details.error_code` in the response body.

- `workspace_member_limit_exceeded` (HTTP status 400)

  The workspace has reached the member limit that Anthropic set for it.

- `sandbox_egress_restricted` (HTTP status 403)

  The request came from a Claude sandbox with restricted network access, which is not allowed to make this request. Send it from outside the sandbox, or from a sandbox with unrestricted network access.

## Example

```bash
curl https://api.anthropic.com/v1/organizations/workspaces/$WORKSPACE_ID/members/$USER_ID \
    -H 'Content-Type: application/json' \
    -H 'anthropic-version: 2026-10-21' \
    -H "Authorization: Bearer $ANTHROPIC_API_KEY" \
    -d '{
          "workspace_role": "workspace_admin"
        }'
```

### Response (200)

```json
{
  "type": "workspace_member",
  "user_id": "user_01WxYzAbCdEfGhJkMnPqRsTu",
  "workspace_id": "wrkspc_01AbCdEfGhJkLmNpQrStUvWx",
  "workspace_role": "workspace_admin"
}
```