---
title: Users
url: https://platform.claude.com/docs/en/api/organization/users
---

# Users

## List Users

**GET** `/v1/organizations/users`

List the organization's members.

### Query parameters

- `after_id: optional string`

  ID of the object to use as a cursor for pagination. When provided, returns the page of results immediately after this object.

- `before_id: optional string`

  ID of the object to use as a cursor for pagination. When provided, returns the page of results immediately before this object.

- `email: optional string`

  Filter by user email.

  format: email

- `limit: optional number`

  Number of items to return per page.

  Defaults to `20`. Ranges from `1` to `1000`.

  default: 20, minimum: 1, maximum: 1000

- `"roles[]": optional array of string`

  Filter to items whose `role` equals one of the supplied values. Repeatable; values are OR'ed together.

  Accepted values depend on the organization type: Console and API organizations accept `user`, `developer`, `billing`, `admin`, and `claude_code_user`; Claude Enterprise organizations accept `user`, `owner`, `primary_owner`, `membership_admin`, and `managed`.

### Headers

- `"anthropic-version": optional string`

  The version of the Claude API you want to use.

  Read more about versioning and our version history [here](https://platform.claude.com/docs/en/api/versioning?sdk=http).

### Returns

- `data: array of OrganizationUser`

  - `type: "user"`

    Object type.

    For Users, this is always `"user"`.

    default: user

  - `id: string`

    ID of the User.

  - `added_at: string`

    RFC 3339 datetime string indicating when the User joined the Organization.

    format: date-time

  - `email: string`

    Email of the User.

  - `name: string`

    Name of the User.

  - `role: OrganizationRole`

    Organization role of the User.

    - `"admin"`

    - `"billing"`

    - `"claude_code_user"`

    - `"developer"`

    - `"managed"`

    - `"membership_admin"`

    - `"owner"`

    - `"primary_owner"`

    - `"user"`

- `first_id: string or null`

  First ID in the `data` list. Can be used as the `before_id` for the previous page.

- `has_more: boolean`

  Indicates if there are more results in the requested page direction.

- `last_id: string or null`

  Last ID in the `data` list. Can be used as the `after_id` for the next page.

### Example

```bash
curl https://api.anthropic.com/v1/organizations/users \
    -H 'anthropic-version: 2026-10-21' \
    -H "Authorization: Bearer $ANTHROPIC_API_KEY"
```

#### Response (200)

```json
{
  "data": [
    {
      "id": "user_01WxYzAbCdEfGhJkMnPqRsTu",
      "added_at": "2024-10-30T23:58:27.427722Z",
      "email": "user@example.com",
      "name": "Jane Doe",
      "role": "admin",
      "type": "user"
    }
  ],
  "first_id": "first_id",
  "has_more": true,
  "last_id": "last_id"
}
```

## Get User

**GET** `/v1/organizations/users/{user_id}`

Retrieve a member of the organization by user ID.

### Path parameters

- `user_id: string`

  ID of the User.

### Headers

- `"anthropic-version": optional string`

  The version of the Claude API you want to use.

  Read more about versioning and our version history [here](https://platform.claude.com/docs/en/api/versioning?sdk=http).

### Returns

- `OrganizationUser object`

  - `type: "user"`

    Object type.

    For Users, this is always `"user"`.

    default: user

  - `id: string`

    ID of the User.

  - `added_at: string`

    RFC 3339 datetime string indicating when the User joined the Organization.

    format: date-time

  - `email: string`

    Email of the User.

  - `name: string`

    Name of the User.

  - `role: OrganizationRole`

    Organization role of the User.

    - `"admin"`

    - `"billing"`

    - `"claude_code_user"`

    - `"developer"`

    - `"managed"`

    - `"membership_admin"`

    - `"owner"`

    - `"primary_owner"`

    - `"user"`

### Example

```bash
curl https://api.anthropic.com/v1/organizations/users/$USER_ID \
    -H 'anthropic-version: 2026-10-21' \
    -H "Authorization: Bearer $ANTHROPIC_API_KEY"
```

#### Response (200)

```json
{
  "id": "user_01WxYzAbCdEfGhJkMnPqRsTu",
  "added_at": "2024-10-30T23:58:27.427722Z",
  "email": "user@example.com",
  "name": "Jane Doe",
  "role": "admin",
  "type": "user"
}
```

## Update User

**POST** `/v1/organizations/users/{user_id}`

Update a member's organization role.

### Path parameters

- `user_id: string`

  ID of the User.

### Headers

- `"anthropic-version": optional string`

  The version of the Claude API you want to use.

  Read more about versioning and our version history [here](https://platform.claude.com/docs/en/api/versioning?sdk=http).

### Body parameters

- `role: "billing" or "claude_code_user" or "developer" or 2 more`

  New role for the User.

  The accepted values depend on the organization type. Console and API organizations accept `user`, `developer`, `billing`, and `claude_code_user`; `admin` cannot be assigned through the API. Claude Enterprise organizations accept `user` and `managed`; changing a User's role to `managed` requires the `write:rbac_groups` scope in addition to `write:members`.

  - `"billing"`

  - `"claude_code_user"`

  - `"developer"`

  - `"managed"`

  - `"user"`

### Returns

- `OrganizationUser object`

  - `type: "user"`

    Object type.

    For Users, this is always `"user"`.

    default: user

  - `id: string`

    ID of the User.

  - `added_at: string`

    RFC 3339 datetime string indicating when the User joined the Organization.

    format: date-time

  - `email: string`

    Email of the User.

  - `name: string`

    Name of the User.

  - `role: OrganizationRole`

    Organization role of the User.

    - `"admin"`

    - `"billing"`

    - `"claude_code_user"`

    - `"developer"`

    - `"managed"`

    - `"membership_admin"`

    - `"owner"`

    - `"primary_owner"`

    - `"user"`

### Errors

Any method can also return the general [HTTP errors](https://platform.claude.com/docs/en/api/errors?sdk=http).

Each code below is the value of `error.details.error_code` in the response body.

- `sandbox_egress_restricted` (HTTP status 403)

  The request came from a Claude sandbox with restricted network access, which is not allowed to make this request. Send it from outside the sandbox, or from a sandbox with unrestricted network access.

### Example

```bash
curl https://api.anthropic.com/v1/organizations/users/$USER_ID \
    -H 'Content-Type: application/json' \
    -H 'anthropic-version: 2026-10-21' \
    -H "Authorization: Bearer $ANTHROPIC_API_KEY" \
    -d '{
          "role": "user"
        }'
```

#### Response (200)

```json
{
  "id": "user_01WxYzAbCdEfGhJkMnPqRsTu",
  "added_at": "2024-10-30T23:58:27.427722Z",
  "email": "user@example.com",
  "name": "Jane Doe",
  "role": "admin",
  "type": "user"
}
```

## Remove User

**DELETE** `/v1/organizations/users/{user_id}`

Remove a member from the organization.

### Path parameters

- `user_id: string`

  ID of the User.

### Headers

- `"anthropic-version": optional string`

  The version of the Claude API you want to use.

  Read more about versioning and our version history [here](https://platform.claude.com/docs/en/api/versioning?sdk=http).

### Returns

- `type: "user_deleted"`

  Deleted object type.

  For Users, this is always `"user_deleted"`.

  default: user_deleted

- `user_id: string`

  ID of the User.

- `id: string`

  **Deprecated**: Use `user_id` instead; `id` always has the same value.

  ID of the User.

### Errors

Any method can also return the general [HTTP errors](https://platform.claude.com/docs/en/api/errors?sdk=http).

Each code below is the value of `error.details.error_code` in the response body.

- `cannot_remove_last_member` (HTTP status 400)

  The user is the organization's only member. Add another member before removing this one.

- `api_key_requester_unconfirmed` (HTTP status 403)

  The API could not confirm that this request came from your organization, so it refused a change to an API key. If you were updating an API key, the key did not change. If you were archiving a service account, it is archived, but some of its API keys are not. If you were removing a user, they are still a member, but they may be signed out and some of their API keys may be turned off. It is safe to send the same request again. If the error continues, contact Anthropic support and give them the `request_id` from this response.

- `sandbox_egress_restricted` (HTTP status 403)

  The request came from a Claude sandbox with restricted network access, which is not allowed to make this request. Send it from outside the sandbox, or from a sandbox with unrestricted network access.

- `concurrent_membership_change` (HTTP status 409)

  Another change to the organization's members is in progress. Retry the request once it completes.

### Example

```bash
curl https://api.anthropic.com/v1/organizations/users/$USER_ID \
    -X DELETE \
    -H 'anthropic-version: 2026-10-21' \
    -H "Authorization: Bearer $ANTHROPIC_API_KEY"
```

#### Response (200)

```json
{
  "id": "user_01WxYzAbCdEfGhJkMnPqRsTu",
  "type": "user_deleted",
  "user_id": "user_01WxYzAbCdEfGhJkMnPqRsTu"
}
```

## Domain types

### Cannot Remove Last Member Error Details

- `CannotRemoveLastMemberErrorDetails object`

  - `error_code: "cannot_remove_last_member"`

### Organization User

- `OrganizationUser object`

  - `type: "user"`

    Object type.

    For Users, this is always `"user"`.

    default: user

  - `id: string`

    ID of the User.

  - `added_at: string`

    RFC 3339 datetime string indicating when the User joined the Organization.

    format: date-time

  - `email: string`

    Email of the User.

  - `name: string`

    Name of the User.

  - `role: OrganizationRole`

    Organization role of the User.

    - `"admin"`

    - `"billing"`

    - `"claude_code_user"`

    - `"developer"`

    - `"managed"`

    - `"membership_admin"`

    - `"owner"`

    - `"primary_owner"`

    - `"user"`

### User Remove Response

- `UserRemoveResponse object`

  - `type: "user_deleted"`

    Deleted object type.

    For Users, this is always `"user_deleted"`.

    default: user_deleted

  - `user_id: string`

    ID of the User.

  - `id: string`

    **Deprecated**: Use `user_id` instead; `id` always has the same value.

    ID of the User.

## Errors

### cannot_remove_last_member

HTTP status 400

- `error_code: "cannot_remove_last_member"`

  The user is the organization's only member. Add another member before removing this one.

  - `details: CannotRemoveLastMemberErrorDetails`

    - `error_code: "cannot_remove_last_member"`