---
title: Users
url: https://platform.claude.com/docs/en/api/organization/analytics/users
---

# Users

## List User Activity

**GET** `/v1/organizations/analytics/users`

Get per-user activity for a given day, with cursor-based pagination.

Returns activity metrics for each user in the organization, sorted by email
address. Use `group_by[]` for per-RBAC-group aggregates, or `filter[]` to
scope results to specific members, groups, or a chat project. Available
to organizations on a Claude Enterprise plan. Requires an API key with
the `read:analytics` scope.

### Query parameters

- `date: optional string`

  UTC date in YYYY-MM-DD format. The day to get user activity for. Data is typically available with a 1-day lag (varies by query; the error for a too-recent date names the latest available day) and may be revised by a few percent over the following days. No earlier than 2026-01-01.

  format: date

- `ending_date: optional string`

  UTC date in YYYY-MM-DD format. End of the date range (exclusive); only valid with `starting_date`. Data is typically available with a 1-day lag (varies by query; the error for a too-recent date names the latest available day), so this can be at most today — which is also the default when omitted, resolved once when the first page is served and reused for the rest of the pagination sequence. At most 366 days after `starting_date`.

  format: date

- `"filter[]": optional array of string`

  Filters as `dimension:value`, e.g. `filter[]=rbac_group_id:{id}`. Repeat the param for OR within a dimension and across dimensions for AND. Supported dimensions on this endpoint: `project_id`, `rbac_group_id`, `user_id`. Value forms: `project_id` takes a tagged project id (`claude_proj_...`); `rbac_group_id` takes the tagged id (`rbac_group_...`, as emitted in responses and by the spend-limits API) or a bare group UUID, and matches users who held the group at any point during each covered UTC day (time-of-usage attribution); `user_id` takes a tagged user id (`user_...`), as emitted in responses. An unsupported dimension returns 400. At most 100 entries. A `project_id` filter limits each member's row to their claude.ai chat activity in that project and cannot be combined with `group_by[]` or an `rbac_group_id` filter. On these rows, every count in `chat_cowork_unified_metrics.sessions` is 0, because sessions are not measured per project. On any day a member sent a chat message in Chat and Cowork unified, all of that member's project activity for the day is counted in `chat_cowork_unified_metrics.chat` instead of `chat_metrics`.

  maxItems: 100

- `"group_by[]": optional array of AnalyticsUserGroupBy`

  Dimensions to break results out by (e.g. `group_by[]=rbac_group_id`). Supported on this endpoint: `rbac_group_id`. Rows are already per-member, so the one supported grouping aggregates them per RBAC group instead. Grouped rows carry the requested dimension values as additional fields and paginate like ungrouped responses via `next_page`; an unsupported dimension returns 400. `rbac_group_id` attributes a user to every group they held at any point during each covered UTC day, so grouped rows are not an exclusive partition and can sum above org-level totals. At most 100 entries.

  maxItems: 100

- `limit: optional number`

  Number of results per page (1-1000, default 100).

  minimum: 1, maximum: 1000

- `order: optional AnalyticsOrder`

  Sort direction: `asc` or `desc`. Defaults to `asc` for the endpoint's sort column and to `desc` when `order_by` names a metric (a top-N ranking). Applies to `order_by`, or to the endpoint's default sort field when `order_by` is omitted.

  - `"asc"`

  - `"desc"`

- `order_by: optional string`

  Sort field. Supported on this endpoint: `email_address`, `chat_cowork_unified_metrics.chat.message_count`, `chat_cowork_unified_metrics.sessions.action_count`, `chat_cowork_unified_metrics.sessions.artifacts_created_count`, `chat_cowork_unified_metrics.sessions.file_edit_count`, `chat_cowork_unified_metrics.sessions.message_count`, `chat_metrics.distinct_skills_used_count`, `chat_metrics.message_count`, `claude_code_metrics.core_metrics.artifacts_created_count`, `claude_code_metrics.core_metrics.commit_count`, `claude_code_metrics.core_metrics.distinct_session_count`, `claude_code_metrics.core_metrics.lines_of_code.added_count`, `claude_code_metrics.core_metrics.lines_of_code.removed_count`, `claude_code_metrics.core_metrics.pull_request_count`, `cowork_metrics.action_count`, `cowork_metrics.artifacts_created_count`, `cowork_metrics.distinct_connectors_used_count`, `cowork_metrics.distinct_plugins_used_count`, `cowork_metrics.distinct_session_count`, `cowork_metrics.file_edit_count`, `cowork_metrics.message_count`, `design_metrics.distinct_projects_used_count`, `design_metrics.distinct_session_count`, `design_metrics.message_count`, `last_activity_date`, `office_metrics.excel.distinct_session_count`, `office_metrics.excel.message_count`, `office_metrics.outlook.distinct_session_count`, `office_metrics.outlook.message_count`, `office_metrics.powerpoint.distinct_session_count`, `office_metrics.powerpoint.message_count`, `office_metrics.word.distinct_session_count`, `office_metrics.word.message_count`, `web_search_count`. An unsupported value returns 400. The default is `email_address`. Sending it, or `order` without `order_by`, returns 400 if the request also has `group_by[]`. `last_activity_date` can be used only with `starting_date`. The `chat_cowork_unified_metrics` values can be used only where Chat and Cowork unified is available. With a `project_id` filter, the only metrics supported are `chat_metrics.message_count`, `chat_cowork_unified_metrics.chat.message_count`, and `last_activity_date`.

- `page: optional string`

  Opaque cursor from a previous response's `next_page` field.

- `starting_date: optional string`

  UTC date in YYYY-MM-DD format. Start of a date range (inclusive). Enables rollup mode: one row per entity aggregated over the whole range — addable counters are summed across days, and a distinct count is never summed where summing could double-count (a field's range value is recomputed exactly over the window, approximate with typical error under 2%, null, or — for the creation-event counts, whose per-day values cannot overlap — a per-day sum that is itself exact; each field's own description says which). Use either `date` or `starting_date`, not both. Data is typically available with a 1-day lag (varies by query; the error for a too-recent date names the latest available day) and may be revised by a few percent over the following days. No earlier than 2026-01-01.

  format: date

### Headers

- `"anthropic-version": optional string`

  The version of the Claude API you want to use.

  Read more about versioning and our version history [here](https://platform.claude.com/docs/en/api/versioning?sdk=http).

### Returns

- `data: array of AnalyticsUserActivity`

  - `chat_metrics: AnalyticsChatMetrics`

    Claude.ai activity metrics for a single user on a given day.

    - `connectors_used_count: number`

      Number of MCP connector invocations.

    - `distinct_artifacts_created_count: number`

      Number of distinct artifacts created. Exact in date-range mode: a creation belongs to exactly one day, so the per-day counts never overlap and their sum over the window is the exact count of distinct creations in it.

    - `distinct_connectors_used_count: number or null`

      Distinct claude.ai connectors this user used. Excludes calls whose connector could not be identified and all calls from organizations with zero data retention. Approximate (typical error <2%) in date-range mode. Null on aggregated rows where a distinct count cannot be computed.

    - `distinct_conversation_count: number or null`

      Number of distinct conversations the user participated in. Approximate (typical error <2%) in date-range mode. Null on aggregated rows where a distinct count cannot be computed.

    - `distinct_files_uploaded_count: number or null`

      Number of distinct files linked to the user. This includes files they upload and images Claude's tools return while it works, but usually not files Claude delivers to them in Chat. An image or PDF uploaded to a chat while code execution and file creation is on often counts as two files. Long text pasted into Chat usually counts as one file. Approximate (typical error <2%) in date-range mode. Null on aggregated rows where a distinct count cannot be computed.

    - `distinct_projects_created_count: number`

      Number of distinct projects created. Exact in date-range mode: a creation belongs to exactly one day, so the per-day counts never overlap and their sum over the window is the exact count of distinct creations in it.

    - `distinct_projects_used_count: number or null`

      Number of distinct projects used. Approximate (typical error <2%) in date-range mode. Null on aggregated rows where a distinct count cannot be computed.

    - `distinct_shared_artifacts_viewed_count: number or null`

      Number of distinct shared artifacts the user viewed. Approximate (typical error <2%) in date-range mode. Null on aggregated rows where a distinct count cannot be computed.

    - `distinct_skills_used_count: number or null`

      Number of distinct skills used. Approximate (typical error <2%) in date-range mode. Null on aggregated rows where a distinct count cannot be computed.

    - `message_count: number`

      Number of messages sent

    - `shared_conversations_viewed_count: number`

      Number of times the user opened a shared conversation in a project

    - `thinking_message_count: number`

      Number of messages that used extended thinking

  - `claude_apps_tagged_request_count: number or null`

    Number of the user's requests to Claude models that ran under a tag, across all products. A request in a project counts if the project has a tag. Any other request counts if its chat or session has one. A recent day's count can still grow. Null if tags aren't available to the organization, the date range is over 31 days, rows are grouped, the request filters by `rbac_group_id` or `project_id`, or the counts can't be read.

  - `claude_code_metrics: AnalyticsClaudeCodeMetrics`

    Claude Code activity metrics for a single user on a given day.

    - `core_metrics: AnalyticsCoreCodeMetrics`

      Core Claude Code activity metrics for a single user on a given day.

      - `artifacts_created_count: number`

        Number of artifacts created in Claude Code sessions: an artifact counts once, on the day a session first saves it. Counted from 2026-08-17; 0 on earlier days. Exact in date-range mode: a creation belongs to exactly one day, so the per-day counts never overlap and their sum over the window is the exact count of distinct creations in it.

      - `commit_count: number`

        Number of commits made via Claude Code

      - `distinct_session_count: number or null`

        Number of distinct Claude Code sessions. On aggregated rows and in date-range mode: summed per-day distinct counts. A session essentially never spans a UTC day, so the sum is in practice the true distinct count.

      - `lines_of_code: AnalyticsLinesOfCode`

        Lines of code added and removed via Claude Code.

        - `added_count: number`

          Lines of code added

        - `removed_count: number`

          Lines of code removed

      - `pull_request_count: number`

        Number of pull requests created via Claude Code

    - `tool_actions: AnalyticsToolActions`

      Per-tool accepted/rejected counts for Claude Code file modification tools.

      - `edit_tool: AnalyticsToolActionCounts`

        Accepted/rejected counts for a single Claude Code tool type.

        - `accepted_count: number`

          Number of tool proposals accepted

        - `rejected_count: number`

          Number of tool proposals rejected

      - `multi_edit_tool: AnalyticsToolActionCounts`

        Accepted/rejected counts for a single Claude Code tool type.

      - `notebook_edit_tool: AnalyticsToolActionCounts`

        Accepted/rejected counts for a single Claude Code tool type.

      - `write_tool: AnalyticsToolActionCounts`

        Accepted/rejected counts for a single Claude Code tool type.

  - `connector_file_download_count: number or null`

    Number of completed connector file downloads by the user, into any product. File content that a connector takes or returns inside a tool call does not count, which leaves out the Google Drive, Gmail and Microsoft 365 connectors. A transfer on a day when the user had no other activity is not reported. Null if the organization has a customer-managed encryption key, on a row filtered by project, when no covered day was measured, and when the value cannot be read for the request. Counted from 2026-12-14; a date range that starts earlier covers only the days since.

  - `connector_file_upload_count: number or null`

    Number of completed connector file uploads by the user, from any product. File content that a connector takes or returns inside a tool call does not count, which leaves out the Google Drive, Gmail and Microsoft 365 connectors. A transfer on a day when the user had no other activity is not reported. Null if the organization has a customer-managed encryption key, on a row filtered by project, when no covered day was measured, and when the value cannot be read for the request. Counted from 2026-12-14; a date range that starts earlier covers only the days since.

  - `cowork_metrics: AnalyticsCoworkMetrics`

    Cowork activity metrics for a single user on a given day.

    - `action_count: number`

      Number of tool actions completed in Cowork sessions

    - `artifacts_created_count: number`

      Number of artifacts created in Cowork sessions: an artifact counts once, on the day a session first saves it. Counted from 2026-08-17; 0 on earlier days. Exact in date-range mode: a creation belongs to exactly one day, so the per-day counts never overlap and their sum over the window is the exact count of distinct creations in it.

    - `connectors_used_count: number`

      Total number of connector invocations in Cowork sessions

    - `dispatch_turn_count: number`

      Number of Dispatch (background agent) turns completed

    - `distinct_connectors_used_count: number or null`

      Number of distinct connectors used in Cowork sessions. Approximate (typical error <2%) in date-range mode. Null on aggregated rows where a distinct count cannot be computed.

    - `distinct_plugins_used_count: number or null`

      Number of distinct plugins used in Cowork sessions. Null while Cowork plugin-use metrics are not enabled for this organization. Approximate (typical error <2%) in date-range mode. Null on aggregated rows where a distinct count cannot be computed.

    - `distinct_session_count: number or null`

      Number of distinct Cowork sessions. Approximate (typical error <2%) in date-range mode. Null on aggregated rows where a distinct count cannot be computed.

    - `distinct_skills_used_count: number or null`

      Number of distinct skills used in Cowork sessions. Approximate (typical error <2%) in date-range mode. Null on aggregated rows where a distinct count cannot be computed.

    - `edit_tool_count: number or null`

      Number of successful Edit tool calls in Cowork sessions. Null while the file-edit metrics are not enabled for this organization.

    - `file_edit_count: number or null`

      Number of successful file-edit tool calls (Edit, MultiEdit, Write, NotebookEdit) in Cowork sessions. Null, never 0, while the file-edit metrics are not enabled for this organization.

    - `message_count: number`

      Number of messages sent in Cowork sessions

    - `multi_edit_tool_count: number or null`

      Number of successful MultiEdit tool calls in Cowork sessions. Null while the file-edit metrics are not enabled for this organization.

    - `notebook_edit_tool_count: number or null`

      Number of successful NotebookEdit tool calls in Cowork sessions. Null while the file-edit metrics are not enabled for this organization.

    - `plugins_used_count: number or null`

      Total number of plugin invocations in Cowork sessions. Null while Cowork plugin-use metrics are not enabled for this organization.

    - `sessions_with_file_edits_count: number or null`

      Number of distinct Cowork sessions with at least one successful file-edit tool call. Null while the file-edit metrics are not enabled for this organization. Approximate (typical error <2%) in date-range mode. Null on aggregated rows where a distinct count cannot be computed.

    - `skills_used_count: number`

      Total number of skill invocations in Cowork sessions

    - `write_tool_count: number or null`

      Number of successful Write tool calls in Cowork sessions. Null while the file-edit metrics are not enabled for this organization.

  - `design_metrics: AnalyticsDesignMetrics`

    Claude Design activity metrics for a single user on a given day.

    - `distinct_projects_created_count: number`

      Number of distinct Claude Design projects created. Exact in date-range mode: a creation belongs to exactly one day, so the per-day counts never overlap and their sum over the window is the exact count of distinct creations in it.

    - `distinct_projects_used_count: number or null`

      Number of distinct Claude Design projects the user worked in. Approximate (typical error <2%) in date-range mode. Null on aggregated rows where a distinct count cannot be computed.

    - `distinct_session_count: number or null`

      Number of distinct Claude Design sessions. Approximate (typical error <2%) in date-range mode. Null on aggregated rows where a distinct count cannot be computed.

    - `message_count: number`

      Number of messages sent in Claude Design sessions

  - `distinct_user_count: number or null`

    Number of distinct active users represented by this row. Only set for grouped rollups (`group_by[]`); null for per-user rows. In date-range mode, recomputed as an exact distinct count of the group's active members over the requested window, never a sum of per-day values.

  - `office_metrics: AnalyticsOfficeMetrics`

    Office Agent activity metrics for a single user on a given day, broken out by Office product.

    - `excel: AnalyticsOfficeProductMetrics`

      Office Agent activity metrics for a single user on a given day within one Office product.

      - `connectors_used_count: number`

        Number of MCP connector invocations

      - `distinct_connectors_used_count: number or null`

        Number of distinct MCP connectors used. Approximate (typical error <2%) in date-range mode. Null on aggregated rows where a distinct count cannot be computed.

      - `distinct_session_count: number or null`

        Number of distinct Office Agent sessions. Approximate (typical error <2%) in date-range mode. Null on aggregated rows where a distinct count cannot be computed.

      - `distinct_skills_used_count: number or null`

        Number of distinct skills used. Approximate (typical error <2%) in date-range mode. Null on aggregated rows where a distinct count cannot be computed.

      - `message_count: number`

        Number of messages sent

      - `skills_used_count: number`

        Number of skill invocations

    - `outlook: AnalyticsOfficeProductMetrics`

      Office Agent activity metrics for a single user on a given day within one Office product.

    - `powerpoint: AnalyticsOfficeProductMetrics`

      Office Agent activity metrics for a single user on a given day within one Office product.

    - `word: AnalyticsOfficeProductMetrics`

      Office Agent activity metrics for a single user on a given day within one Office product.

  - `science_metrics: AnalyticsScienceMetrics`

    Claude Science activity metrics for a single user on a given day.

    - `delegation_count: number`

      Number of delegations (handoffs to a specialized agent) in Claude Science sessions

    - `distinct_session_count: number or null`

      Number of distinct Claude Science sessions. Approximate (typical error <2%) in date-range mode. Null on aggregated rows where a distinct count cannot be computed.

    - `message_count: number`

      Number of messages sent in Claude Science sessions

    - `remote_compute_job_count: number`

      Number of remote compute jobs launched from Claude Science sessions

    - `skills_used_count: number`

      Total number of skill invocations in Claude Science sessions

  - `user: AnalyticsUser or null`

    The user this row describes. Null on rows aggregated across users.

    - `type: "user"`

      Object type. Always `user`.

      default: user

    - `id: string`

      Tagged user identifier (e.g. `user_...`)

    - `email_address: string`

      Email address of the user

  - `web_search_count: number`

    Number of web searches performed

  - `chat_cowork_unified_metrics: optional AnalyticsChatCoworkUnifiedMetrics or null`

    Activity recorded while the member had Chat and Cowork unified (Cowork's features inside claude.ai chat) turned on, split into `chat` (chat activity) and `sessions` (Cowork activity). Omitted from the response where Chat and Cowork unified is not available.

    - `chat: AnalyticsChatCoworkUnifiedChatMetrics`

      Chat activity recorded while members had Chat and Cowork unified turned
      on.

      - `connectors_used_count: number`

        Same measure as `chat_metrics.connectors_used_count`, for activity recorded while members had Chat and Cowork unified turned on.

      - `distinct_artifacts_created_count: number`

        Same measure as `chat_metrics.distinct_artifacts_created_count`, for activity recorded while members had Chat and Cowork unified turned on. Exact in date-range mode: a creation belongs to exactly one day, so the per-day counts never overlap and their sum over the window is the exact count of distinct creations in it.

      - `distinct_connectors_used_count: number or null`

        Same measure as `chat_metrics.distinct_connectors_used_count`, for activity recorded while members had Chat and Cowork unified turned on. Approximate (typical error <2%) in date-range mode. Null on aggregated rows where a distinct count cannot be computed.

      - `distinct_conversation_count: number or null`

        Number of distinct chat conversations the user participated in while they had Chat and Cowork unified turned on. A chat can be left out on a day when all its messages count in `sessions.message_count`. Approximate (typical error <2%) in date-range mode. Null on aggregated rows where a distinct count cannot be computed.

      - `distinct_files_uploaded_count: number or null`

        Number of distinct files linked to the user while they had Chat and Cowork unified turned on, such as files they upload and images Claude's tools return while it works. Unlike `chat_metrics.distinct_files_uploaded_count`, it often includes files Claude delivers to them in Chat. Long text pasted into Chat usually counts as one file. Approximate (typical error <2%) in date-range mode. Null on aggregated rows where a distinct count cannot be computed.

      - `distinct_projects_created_count: number`

        Same measure as `chat_metrics.distinct_projects_created_count`, for activity recorded while members had Chat and Cowork unified turned on. Exact in date-range mode: a creation belongs to exactly one day, so the per-day counts never overlap and their sum over the window is the exact count of distinct creations in it.

      - `distinct_projects_used_count: number or null`

        Same measure as `chat_metrics.distinct_projects_used_count`, for activity recorded while members had Chat and Cowork unified turned on. Approximate (typical error <2%) in date-range mode. Null on aggregated rows where a distinct count cannot be computed.

      - `distinct_shared_artifacts_viewed_count: number or null`

        Always null: shared-artifact views are not currently measured.

      - `distinct_skills_used_count: number or null`

        Same measure as `chat_metrics.distinct_skills_used_count`, for activity recorded while members had Chat and Cowork unified turned on. Approximate (typical error <2%) in date-range mode. Null on aggregated rows where a distinct count cannot be computed.

      - `message_count: number`

        Number of chat messages sent while members had Chat and Cowork unified
        turned on. A chat can start counting as a Cowork session, for example when
        Claude runs code or edits a file in it. Later messages in that chat can then
        count in `sessions.message_count` instead of here. So don't compare this
        count directly with `chat_metrics.message_count`.

      - `shared_conversations_viewed_count: number`

        Same measure as `chat_metrics.shared_conversations_viewed_count`, for activity recorded while members had Chat and Cowork unified turned on.

      - `thinking_message_count: number`

        Number of chat messages that used extended thinking while members had
        Chat and Cowork unified turned on. It leaves out messages that count in
        `sessions.message_count`, and `sessions` has no thinking count.

    - `sessions: AnalyticsChatCoworkUnifiedSessionsMetrics`

      Cowork session activity recorded while members had Chat and Cowork
      unified turned on.

      - `action_count: number`

        Same measure as `cowork_metrics.action_count`, for activity recorded while members had Chat and Cowork unified turned on.

      - `artifacts_created_count: number`

        Same measure as `cowork_metrics.artifacts_created_count`, for activity recorded while members had Chat and Cowork unified turned on. Exact in date-range mode: a creation belongs to exactly one day, so the per-day counts never overlap and their sum over the window is the exact count of distinct creations in it.

      - `connectors_used_count: number`

        Same measure as `cowork_metrics.connectors_used_count`, for activity recorded while members had Chat and Cowork unified turned on.

      - `dispatch_turn_count: number`

        Same measure as `cowork_metrics.dispatch_turn_count`, for activity recorded while members had Chat and Cowork unified turned on.

      - `distinct_connectors_used_count: number or null`

        Same measure as `cowork_metrics.distinct_connectors_used_count`, for activity recorded while members had Chat and Cowork unified turned on. Approximate (typical error <2%) in date-range mode. Null on aggregated rows where a distinct count cannot be computed.

      - `distinct_plugins_used_count: number or null`

        Same measure as `cowork_metrics.distinct_plugins_used_count`, for activity recorded while members had Chat and Cowork unified turned on. Approximate (typical error <2%) in date-range mode. Null on aggregated rows where a distinct count cannot be computed.

      - `distinct_session_count: number or null`

        Same measure as `cowork_metrics.distinct_session_count`, for activity recorded while members had Chat and Cowork unified turned on. Approximate (typical error <2%) in date-range mode. Null on aggregated rows where a distinct count cannot be computed.

      - `distinct_skills_used_count: number or null`

        Same measure as `cowork_metrics.distinct_skills_used_count`, for activity recorded while members had Chat and Cowork unified turned on. Approximate (typical error <2%) in date-range mode. Null on aggregated rows where a distinct count cannot be computed.

      - `edit_tool_count: number or null`

        Same measure as `cowork_metrics.edit_tool_count`, for activity recorded while members had Chat and Cowork unified turned on.

      - `file_edit_count: number or null`

        Same measure as `cowork_metrics.file_edit_count`, for activity recorded while members had Chat and Cowork unified turned on.

      - `message_count: number`

        Same measure as `cowork_metrics.message_count`, for activity recorded while members had Chat and Cowork unified turned on.

      - `multi_edit_tool_count: number or null`

        Same measure as `cowork_metrics.multi_edit_tool_count`, for activity recorded while members had Chat and Cowork unified turned on. Claude no longer has a multi-edit tool, so expect 0 when not null; each edit is now a separate Edit tool call, counted in `edit_tool_count` and `file_edit_count`.

      - `notebook_edit_tool_count: number or null`

        Same measure as `cowork_metrics.notebook_edit_tool_count`, for activity recorded while members had Chat and Cowork unified turned on.

      - `plugins_used_count: number or null`

        Same measure as `cowork_metrics.plugins_used_count`, for activity recorded while members had Chat and Cowork unified turned on.

      - `sessions_with_file_edits_count: number or null`

        Same measure as `cowork_metrics.sessions_with_file_edits_count`, for activity recorded while members had Chat and Cowork unified turned on. Approximate (typical error <2%) in date-range mode. Null on aggregated rows where a distinct count cannot be computed.

      - `skills_used_count: number`

        Same measure as `cowork_metrics.skills_used_count`, for activity recorded while members had Chat and Cowork unified turned on.

      - `write_tool_count: number or null`

        Same measure as `cowork_metrics.write_tool_count`, for activity recorded while members had Chat and Cowork unified turned on.

  - `claude_tag_metrics: optional AnalyticsClaudeTagMetrics or null`

    Claude Tag activity in Slack by a user who has linked a Claude account. Activity by Slack users who have not linked an account appears only in the `/summaries` Claude Tag counts, so these rows do not add up to those counts. Omitted from the response on deployments that do not offer Claude Tag reporting.

    - `active_day_count: number or null`

      1 on a day the user was active in Claude Tag in Slack, otherwise 0. Summed over the window in date-range mode, so it is the number of active days; on grouped rows, the total of each member's active days. Null when Claude Tag data cannot be read for the request. Otherwise, 0 on a row filtered by project, and null on any other row when no covered day was measured.

    - `active_message_count: number or null`

      Number of the user's Slack messages that made them active: @-mentions, direct messages, group direct message asks, and thread posts Claude answered. Other messages are not counted. Null when Claude Tag data cannot be read for the request. Otherwise, 0 on a row filtered by project, and null on any other row when no covered day was measured.

  - `last_activity_date: optional string or null`

    Most recent UTC day (YYYY-MM-DD) on which the user had any counted activity, within the requested window: equal to the requested `date` in single-day mode, and to the latest active day from `starting_date` (inclusive) to `ending_date` (exclusive) in date-range rollup mode — never a day earlier than the window start. On filtered requests (`filter[]`) only days matching the filter count: with `filter[]=rbac_group_id:{id}` it is the last day the user was active while a member of that group, consistent with the row's other metrics. On grouped (`group_by[]`) rows it is the latest day any member of the group was active (the requested `date` in single-day mode). Omitted from the response while last-activity reporting is not enabled for this organization.

    format: date

  - `rbac_group_id: optional string or null`

    Tagged RBAC group identifier (`rbac_group_...`), matching the spend-limits API spelling. Present only when the request grouped by `rbac_group_id`.

  - `rbac_group_name: optional string or null`

    Resolved RBAC group display name, alongside `rbac_group_id` when name resolution is available. Null if the group has been deleted or its name could not be resolved; `rbac_group_id` remains the stable key.

- `next_page: string or null`

  Opaque cursor for the next page, or null if no more results

### Example

```bash
curl https://api.anthropic.com/v1/organizations/analytics/users \
    -H 'anthropic-version: 2026-10-21' \
    -H "Authorization: Bearer $ANTHROPIC_API_KEY"
```

#### Response (200)

```json
{
  "data": [
    {
      "chat_metrics": {
        "connectors_used_count": 0,
        "distinct_artifacts_created_count": 0,
        "distinct_connectors_used_count": 0,
        "distinct_conversation_count": 0,
        "distinct_files_uploaded_count": 0,
        "distinct_projects_created_count": 0,
        "distinct_projects_used_count": 0,
        "distinct_shared_artifacts_viewed_count": 0,
        "distinct_skills_used_count": 0,
        "message_count": 0,
        "shared_conversations_viewed_count": 0,
        "thinking_message_count": 0
      },
      "claude_apps_tagged_request_count": 0,
      "claude_code_metrics": {
        "core_metrics": {
          "artifacts_created_count": 0,
          "commit_count": 0,
          "distinct_session_count": 0,
          "lines_of_code": {
            "added_count": 0,
            "removed_count": 0
          },
          "pull_request_count": 0
        },
        "tool_actions": {
          "edit_tool": {
            "accepted_count": 0,
            "rejected_count": 0
          },
          "multi_edit_tool": {
            "accepted_count": 0,
            "rejected_count": 0
          },
          "notebook_edit_tool": {
            "accepted_count": 0,
            "rejected_count": 0
          },
          "write_tool": {
            "accepted_count": 0,
            "rejected_count": 0
          }
        }
      },
      "connector_file_download_count": 0,
      "connector_file_upload_count": 0,
      "cowork_metrics": {
        "action_count": 0,
        "artifacts_created_count": 0,
        "connectors_used_count": 0,
        "dispatch_turn_count": 0,
        "distinct_connectors_used_count": 0,
        "distinct_plugins_used_count": 0,
        "distinct_session_count": 0,
        "distinct_skills_used_count": 0,
        "edit_tool_count": 0,
        "file_edit_count": 0,
        "message_count": 0,
        "multi_edit_tool_count": 0,
        "notebook_edit_tool_count": 0,
        "plugins_used_count": 0,
        "sessions_with_file_edits_count": 0,
        "skills_used_count": 0,
        "write_tool_count": 0
      },
      "design_metrics": {
        "distinct_projects_created_count": 0,
        "distinct_projects_used_count": 0,
        "distinct_session_count": 0,
        "message_count": 0
      },
      "distinct_user_count": 0,
      "office_metrics": {
        "excel": {
          "connectors_used_count": 0,
          "distinct_connectors_used_count": 0,
          "distinct_session_count": 0,
          "distinct_skills_used_count": 0,
          "message_count": 0,
          "skills_used_count": 0
        },
        "outlook": {
          "connectors_used_count": 0,
          "distinct_connectors_used_count": 0,
          "distinct_session_count": 0,
          "distinct_skills_used_count": 0,
          "message_count": 0,
          "skills_used_count": 0
        },
        "powerpoint": {
          "connectors_used_count": 0,
          "distinct_connectors_used_count": 0,
          "distinct_session_count": 0,
          "distinct_skills_used_count": 0,
          "message_count": 0,
          "skills_used_count": 0
        },
        "word": {
          "connectors_used_count": 0,
          "distinct_connectors_used_count": 0,
          "distinct_session_count": 0,
          "distinct_skills_used_count": 0,
          "message_count": 0,
          "skills_used_count": 0
        }
      },
      "science_metrics": {
        "delegation_count": 0,
        "distinct_session_count": 0,
        "message_count": 0,
        "remote_compute_job_count": 0,
        "skills_used_count": 0
      },
      "user": {
        "id": "id",
        "email_address": "email_address",
        "type": "user"
      },
      "web_search_count": 0,
      "chat_cowork_unified_metrics": {
        "chat": {
          "connectors_used_count": 0,
          "distinct_artifacts_created_count": 0,
          "distinct_connectors_used_count": 0,
          "distinct_conversation_count": 0,
          "distinct_files_uploaded_count": 0,
          "distinct_projects_created_count": 0,
          "distinct_projects_used_count": 0,
          "distinct_shared_artifacts_viewed_count": 0,
          "distinct_skills_used_count": 0,
          "message_count": 0,
          "shared_conversations_viewed_count": 0,
          "thinking_message_count": 0
        },
        "sessions": {
          "action_count": 0,
          "artifacts_created_count": 0,
          "connectors_used_count": 0,
          "dispatch_turn_count": 0,
          "distinct_connectors_used_count": 0,
          "distinct_plugins_used_count": 0,
          "distinct_session_count": 0,
          "distinct_skills_used_count": 0,
          "edit_tool_count": 0,
          "file_edit_count": 0,
          "message_count": 0,
          "multi_edit_tool_count": 0,
          "notebook_edit_tool_count": 0,
          "plugins_used_count": 0,
          "sessions_with_file_edits_count": 0,
          "skills_used_count": 0,
          "write_tool_count": 0
        }
      },
      "claude_tag_metrics": {
        "active_day_count": 0,
        "active_message_count": 0
      },
      "last_activity_date": "2019-12-27",
      "rbac_group_id": "rbac_group_id",
      "rbac_group_name": "rbac_group_name"
    }
  ],
  "next_page": "next_page"
}
```