---
title: Validate External Key
url: https://platform.claude.com/docs/en/api/organization/external_keys/validate
---

# Validate External Key

**POST** `/v1/organizations/external_keys/{external_key_id}/validate`

Validate an external key config against the customer's KMS.

Anthropic performs an encrypt/decrypt roundtrip against the configured
KMS key and waits up to 30 seconds for the result. The response status is
`success` if the roundtrip succeeded, or `failure` with an error
message if it failed or timed out.

## Path parameters

- `external_key_id: string`

  ID of the External Key.

  maxLength: 2048

## Headers

- `"anthropic-version": optional string`

  The version of the Claude API you want to use.

  Read more about versioning and our version history [here](https://platform.claude.com/docs/en/api/versioning?sdk=http).

## Returns

- `type: "external_key_validation"`

  default: external_key_validation

- `error: string or null`

  Error message when status is `failure`. Null otherwise.

- `status: "failure" or "success"`

  `success` — encrypt/decrypt roundtrip succeeded. `failure` — the roundtrip failed or timed out; see `error`.

  - `"failure"`

  - `"success"`

## Errors

Any method can also return the general [HTTP errors](https://platform.claude.com/docs/en/api/errors?sdk=http).

Each code below is the value of `error.details.error_code` in the response body.

- `sandbox_egress_restricted` (HTTP status 403)

  The request came from a Claude sandbox with restricted network access, which is not allowed to make this request. Send it from outside the sandbox, or from a sandbox with unrestricted network access.

## Example

```bash
curl https://api.anthropic.com/v1/organizations/external_keys/$EXTERNAL_KEY_ID/validate \
    -X POST \
    -H 'Content-Length: 0' \
    -H 'anthropic-version: 2026-10-21' \
    -H "Authorization: Bearer $ANTHROPIC_API_KEY"
```

### Response (200)

```json
{
  "error": "error",
  "status": "failure",
  "type": "external_key_validation"
}
```

## Example (Google Cloud, Anthropic managed)

```bash
curl https://claude.googleapis.com/v1/projects/$ANTHROPIC_GOOGLE_CLOUD_PROJECT/locations/global/claudeOrganization/invoke/v1/organizations/external_keys/$EXTERNAL_KEY_ID/validate \
    -X POST \
    -H 'Content-Length: 0' \
    -H 'anthropic-version: 2026-10-21' \
    -H "Authorization: Bearer $(gcloud auth application-default print-access-token)"
```