---
title: Validate Plugin Marketplace Archive
url: https://platform.claude.com/docs/en/api/organization/plugin_marketplaces/validate_archive
---

# Validate Plugin Marketplace Archive

**POST** `/v1/organizations/plugin_marketplaces/validate_archive`

Check whether a plugin marketplace, uploaded as a `.zip` of the marketplace
directory, would synchronize into claude.ai, without connecting or storing it.

To check a public GitHub repository instead, use Validate Plugin Marketplace Repository.

The report says whether `marketplace.json` is well-formed, which plugins a
synchronization would skip and why, and which plugins have warnings. An archive that cannot be read as a marketplace is reported, not refused: the response is a report with `valid: false`.
Plugin sources outside the marketplace
are fetched anonymously from GitHub, so a private one is reported as not found or as
needing a GitHub sign-in; a source on any other host is not fetched here, and the
report notes that it will be checked when the marketplace actually synchronizes.

Nothing is recorded on the Compliance API activity feed.

For a worked example, see [Validate marketplace content](https://platform.claude.com/docs/en/manage-claude/plugins-api?sdk=http#validate-marketplace-content)
in the Plugins API guide.

**Accepted credentials:** an Admin API key with the `read:plugins` or `write:plugins` scope; `read:org_audit` and `read:compliance_org_data` do not grant it.

**Rate limit:** 10 requests per minute per organization, shared by both validation endpoints. Each request also counts toward the 300 per minute that Plugins API `GET` requests share.

The `anthropic-beta: ce-plugins-2026-09-01` header is accepted but not required. A request without it must send `anthropic-version`. The Plugins API is available to Claude Enterprise organizations only. It is not available to Claude Platform (Claude Console) organizations, or to organizations with HIPAA readiness enabled.

## Headers

- `"anthropic-version": optional string`

  The version of the Claude API you want to use.

  Read more about versioning and our version history [here](https://platform.claude.com/docs/en/api/versioning?sdk=http).

## Body parameters (form-data)

- `archive: file`

  A .zip of the marketplace directory (its contents at the root, or wrapped in one folder as a Git host's download produces), sent as a file part with a filename; DEFLATE- or STORE-compressed, at most 32 MB. A part sent without a filename, a second archive part, or any other form field is a 400; a larger archive is a 413.

  format: binary

## Returns

- `PluginMarketplaceValidationReport object`

  The outcome of validating plugin marketplace content: a report, not a
  stored object, so nothing in it can be retrieved afterwards.

  - `type: "plugin_marketplace_validation_report"`

    Always `plugin_marketplace_validation_report`.

    default: plugin_marketplace_validation_report

  - `commit_sha: string or null`

    The full SHA of the commit that was validated: for a repository, the commit that was read; for an uploaded archive, the commit recorded in the archive's comment (as a Git host's download writes it; not verified), else null.

  - `manifest_error: string or null`

    Set when nothing could be validated: the repository or archive could not be read, or marketplace.json is missing, malformed or over a limit. Null otherwise.

  - `manifest_error_code: string or null`

    A stable identifier for `manifest_error`; null when that is. For these codes, try the same request again later: `marketplace_host_rate_limited`, `marketplace_host_server_error`, `marketplace_host_timeout`, `marketplace_host_unreachable`, `marketplace_repo_access_denied`, `marketplace_validate_deadline_exceeded`, `marketplace_validate_network_error`. Any other code usually means something to fix, which `manifest_error` describes. More codes may be added. `marketplace_validate_deadline_exceeded` can recur when plugin sources outside the marketplace are too many or too large.

  - `plugin_errors: array of PluginMarketplaceValidationPluginErrorObject`

    One entry per plugin a synchronization would skip entirely, keyed by the plugin's name in marketplace.json.

    - `error: string`

      Why the plugin would be skipped by a synchronization.

    - `error_code: string`

      A stable identifier for the reason — the value to branch on. For these codes, try the same request again later: `marketplace_host_rate_limited`, `marketplace_host_server_error`, `marketplace_host_timeout`, `marketplace_host_unreachable`, `marketplace_repo_access_denied`, `marketplace_sync_transient_fetch_budget_exhausted`. Any other code usually means something to fix, which `error` describes. More codes may be added.

    - `name: string`

      The plugin's name, as its entry in marketplace.json declares it.

  - `plugin_warnings: array of PluginMarketplaceValidationPluginWarnings`

    One entry per plugin that has warnings, keyed by the plugin's name in marketplace.json.

    - `name: string`

      The plugin's name, as its entry in marketplace.json declares it.

    - `warnings: array of PluginMarketplaceValidationPluginWarning`

      The plugin's warnings.

      - `error_code: string`

        A stable identifier for the kind of warning. `message` says what to do, if anything. More codes may be added.

      - `message: string`

        What the warning is about, such as what would be left out and why.

  - `ref: string or null`

    For a repository, the branch that was read by name: the one requested, or else the branch a synchronization of this repository is set to read. Null when no branch is named or set and the repository's default branch was read, for a request by commit SHA, and for an uploaded archive.

  - `total_plugin_count: number`

    How many plugins marketplace.json declares; 0 when it could not be read.

  - `valid: boolean`

    True when marketplace.json is well-formed and no plugin would be skipped; warnings never make it false.

## Errors

Any method can also return the general [HTTP errors](https://platform.claude.com/docs/en/api/errors?sdk=http).

Each code below is the value of `error.details.error_code` in the response body.

- `unsupported_charset` (HTTP status 400)

  The request's `Content-Type` header names a charset other than UTF-8, ISO-8859-1 or US-ASCII. Send the request with no charset, or with one of these.

- `sandbox_egress_restricted` (HTTP status 403)

  The request came from a Claude sandbox with restricted network access, which is not allowed to make this request. Send it from outside the sandbox, or from a sandbox with unrestricted network access.

## Example

```bash
curl https://api.anthropic.com/v1/organizations/plugin_marketplaces/validate_archive \
    -H 'Content-Type: multipart/form-data' \
    -H 'anthropic-version: 2026-10-21' \
    -H "Authorization: Bearer $ANTHROPIC_API_KEY" \
    -F 'archive=@/path/to/archive'
```

### Response (200)

```json
{
  "commit_sha": "9fceb02d0ae598e95dc970b74767f19372d61af8",
  "manifest_error": "manifest_error",
  "manifest_error_code": "marketplace_sync_manifest_not_found",
  "plugin_errors": [
    {
      "error": "error",
      "error_code": "marketplace_sync_plugin_missing_manifest",
      "name": "name"
    }
  ],
  "plugin_warnings": [
    {
      "name": "name",
      "warnings": [
        {
          "error_code": "marketplace_sync_zipball_symlink_dangling",
          "message": "message"
        }
      ]
    }
  ],
  "ref": "main",
  "total_plugin_count": 0,
  "type": "plugin_marketplace_validation_report",
  "valid": false
}
```