---
title: Validate Plugin Marketplace Repository
url: https://platform.claude.com/docs/en/api/organization/plugin_marketplaces/validate_repository
---

# Validate Plugin Marketplace Repository

**POST** `/v1/organizations/plugin_marketplaces/validate_repository`

Check whether a plugin marketplace held in a public GitHub repository would
synchronize into claude.ai, without connecting or storing it.

To check a `.zip` of the marketplace directory instead, use Validate Plugin Marketplace Archive.

The report says whether `marketplace.json` is well-formed, which plugins a
synchronization would skip and why, and which plugins have warnings. A repository that is missing, private, or has no such branch or commit is reported, not refused: the response is a report with `valid: false`.
Plugin sources outside the marketplace
are fetched anonymously from GitHub, so a private one is reported as not found or as
needing a GitHub sign-in; a source on any other host is not fetched here, and the
report notes that it will be checked when the marketplace actually synchronizes.

Nothing is recorded on the Compliance API activity feed.

For a worked example, see [Validate marketplace content](https://platform.claude.com/docs/en/manage-claude/plugins-api?sdk=http#validate-marketplace-content)
in the Plugins API guide.

**Accepted credentials:** an Admin API key with the `read:plugins` or `write:plugins` scope; `read:org_audit` and `read:compliance_org_data` do not grant it.

**Rate limit:** 10 requests per minute per organization, shared by both validation endpoints. Each request also counts toward the 300 per minute that Plugins API `GET` requests share.

The `anthropic-beta: ce-plugins-2026-09-01` header is accepted but not required. A request without it must send `anthropic-version`. The Plugins API is available to Claude Enterprise organizations only. It is not available to Claude Platform (Claude Console) organizations, or to organizations with HIPAA readiness enabled.

## Headers

- `"anthropic-version": optional string`

  The version of the Claude API you want to use.

  Read more about versioning and our version history [here](https://platform.claude.com/docs/en/api/versioning?sdk=http).

## Body parameters

- `repository_url: string`

  The `https://` URL of a public repository on github.com that holds the marketplace. A URL longer than 2,048 characters, on any other host or scheme, with a port other than 443 or 80, with credentials in it, or that does not name exactly `owner/repo` (a trailing `.git` or `/` is accepted) is a 400. A private or missing repository is reported in the response, not refused.

  minLength: 1

- `ref: optional string or null`

  The branch to validate the tip of, or the full 40-character SHA of the commit to validate. When omitted, the branch a synchronization would read (usually the repository's default branch); if that is not the default branch, the report's `ref` says which branch was read. An empty string, a value longer than 255 characters, or one that contains `..` or a character other than ASCII letters, digits, `.`, `_`, `-`, `+`, and `/`, is a 400. Any other value that is not a 40-character SHA is read as a branch name; if the repository has no such branch, the response is a report with `valid: false`, not a 400.

  minLength: 1

## Returns

- `PluginMarketplaceValidationReport object`

  The outcome of validating plugin marketplace content: a report, not a
  stored object, so nothing in it can be retrieved afterwards.

  - `type: "plugin_marketplace_validation_report"`

    Always `plugin_marketplace_validation_report`.

    default: plugin_marketplace_validation_report

  - `commit_sha: string or null`

    The full SHA of the commit that was validated: for a repository, the commit that was read; for an uploaded archive, the commit recorded in the archive's comment (as a Git host's download writes it; not verified), else null.

  - `manifest_error: string or null`

    Set when nothing could be validated: the repository or archive could not be read, or marketplace.json is missing, malformed or over a limit. Null otherwise.

  - `manifest_error_code: string or null`

    A stable identifier for `manifest_error`; null when that is. For these codes, try the same request again later: `marketplace_host_rate_limited`, `marketplace_host_server_error`, `marketplace_host_timeout`, `marketplace_host_unreachable`, `marketplace_repo_access_denied`, `marketplace_validate_deadline_exceeded`, `marketplace_validate_network_error`. Any other code usually means something to fix, which `manifest_error` describes. More codes may be added. `marketplace_validate_deadline_exceeded` can recur when plugin sources outside the marketplace are too many or too large.

  - `plugin_errors: array of PluginMarketplaceValidationPluginErrorObject`

    One entry per plugin a synchronization would skip entirely, keyed by the plugin's name in marketplace.json.

    - `error: string`

      Why the plugin would be skipped by a synchronization.

    - `error_code: string`

      A stable identifier for the reason — the value to branch on. For these codes, try the same request again later: `marketplace_host_rate_limited`, `marketplace_host_server_error`, `marketplace_host_timeout`, `marketplace_host_unreachable`, `marketplace_repo_access_denied`, `marketplace_sync_transient_fetch_budget_exhausted`. Any other code usually means something to fix, which `error` describes. More codes may be added.

    - `name: string`

      The plugin's name, as its entry in marketplace.json declares it.

  - `plugin_warnings: array of PluginMarketplaceValidationPluginWarnings`

    One entry per plugin that has warnings, keyed by the plugin's name in marketplace.json.

    - `name: string`

      The plugin's name, as its entry in marketplace.json declares it.

    - `warnings: array of PluginMarketplaceValidationPluginWarning`

      The plugin's warnings.

      - `error_code: string`

        A stable identifier for the kind of warning. `message` says what to do, if anything. More codes may be added.

      - `message: string`

        What the warning is about, such as what would be left out and why.

  - `ref: string or null`

    For a repository, the branch that was read by name: the one requested, or else the branch a synchronization of this repository is set to read. Null when no branch is named or set and the repository's default branch was read, for a request by commit SHA, and for an uploaded archive.

  - `total_plugin_count: number`

    How many plugins marketplace.json declares; 0 when it could not be read.

  - `valid: boolean`

    True when marketplace.json is well-formed and no plugin would be skipped; warnings never make it false.

## Errors

Any method can also return the general [HTTP errors](https://platform.claude.com/docs/en/api/errors?sdk=http).

Each code below is the value of `error.details.error_code` in the response body.

- `sandbox_egress_restricted` (HTTP status 403)

  The request came from a Claude sandbox with restricted network access, which is not allowed to make this request. Send it from outside the sandbox, or from a sandbox with unrestricted network access.

## Example

```bash
curl https://api.anthropic.com/v1/organizations/plugin_marketplaces/validate_repository \
    -H 'Content-Type: application/json' \
    -H 'anthropic-version: 2026-10-21' \
    -H "Authorization: Bearer $ANTHROPIC_API_KEY" \
    -d '{
          "repository_url": "https://github.com/example-org/example-marketplace",
          "ref": "main"
        }'
```

### Response (200)

```json
{
  "commit_sha": "9fceb02d0ae598e95dc970b74767f19372d61af8",
  "manifest_error": "manifest_error",
  "manifest_error_code": "marketplace_sync_manifest_not_found",
  "plugin_errors": [
    {
      "error": "error",
      "error_code": "marketplace_sync_plugin_missing_manifest",
      "name": "name"
    }
  ],
  "plugin_warnings": [
    {
      "name": "name",
      "warnings": [
        {
          "error_code": "marketplace_sync_zipball_symlink_dangling",
          "message": "message"
        }
      ]
    }
  ],
  "ref": "main",
  "total_plugin_count": 0,
  "type": "plugin_marketplace_validation_report",
  "valid": false
}
```