---
title: Versions
url: https://platform.claude.com/docs/en/api/organization/plugins/versions
---

# Versions

## Create Plugin Version

**POST** `/v1/organizations/plugins/{plugin_id}/versions`

Add a version to an organization-owned Plugin by uploading the new version's
files; it becomes the version served to members unless the Plugin's served version
has been pinned.

The upload is the same `multipart/form-data` as creating a Plugin: the version's
files (`files`, each part sent as `files[]`) and optional `release_notes`. The uploaded manifest's `name`
must equal the Plugin's `name`. Returns the stored version; read the Plugin back to
see which version it serves.

Only a Plugin in a `manual` marketplace takes uploads; a Plugin synchronized from
a repository gets its versions from the repository. When the Plugin is in the
organization's library marketplace, a version that adds a skill with the name of an
organization skill that this API does not list is refused with a 409: `error_code`
`skill_name_taken`, with that name in `details.skill_name`. A 503 with `error_code`
`registration_pending` means the version was stored but is not yet usable; a later
version create on the Plugin completes it.

For a worked example, see [Create a version](https://platform.claude.com/docs/en/manage-claude/plugins-api?sdk=http#create-a-version)
in the Plugins API guide.

**Accepted credentials:** an Admin API key with the `write:plugins` scope.

**Rate limit:** 60 requests per minute per organization, shared by all Plugins API requests that create, change, or delete something.

The `anthropic-beta: ce-plugins-2026-09-01` header is accepted but not required. A request without it must send `anthropic-version`. The Plugins API is available to Claude Enterprise organizations only. It is not available to Claude Platform (Claude Console) organizations, or to organizations with HIPAA readiness enabled.

### Path parameters

- `plugin_id: string`

  ID of the Plugin (prefixed `plugin_`).

### Headers

- `"anthropic-version": optional string`

  The version of the Claude API you want to use.

  Read more about versioning and our version history [here](https://platform.claude.com/docs/en/api/versioning?sdk=http).

### Body parameters (form-data)

- `"files[]": array of file`

  The version's files: one part per file, the part's filename being the file's path within the Plugin (for example `skills/review-pr/SKILL.md`), or a single `.zip` or `.plugin` archive holding them all. On the wire each part is named `files[]`, and a part named plain `files` is not read; with cURL, `-F 'files[]=@SKILL.md;filename=skills/review-pr/SKILL.md'`. The files must include the manifest, `.claude-plugin/plugin.json`.

- `release_notes: optional string`

  Release notes stored with the version and shown in its version history in claude.ai; up to 5,000 characters.

  maxLength: 5000

### Returns

- `PluginVersion object`

  - `type: "plugin_version"`

    Always `plugin_version`.

    default: plugin_version

  - `id: string`

    The version's ID.

  - `components: array of PluginComponent or null`

    What the version contains; null when not enumerated.

    - `type: "agent" or "cli" or "command" or 3 more`

      The kind of component.

      - `"agent"`

      - `"cli"`

      - `"command"`

      - `"hook"`

      - `"mcp_server"`

      - `"skill"`

    - `description: string or null`

      What the component declares about itself; always null for MCP servers, hooks, and CLIs.

    - `name: string`

      The component's name: a skill's, command's or agent's name, an MCP server's key in the manifest, the event a hook runs on, or a CLI's executable.

  - `content_scan: PluginContentScan or null`

    This version's content scan; null when it has not been scanned.

    - `assessment: "fail" or "pass" or "unknown" or "warn" or null`

      The scan's verdict; set only when `status` is `completed`. A `warn` can mean a `fail` that was allowed in claude.ai.

      - `"fail"`

      - `"pass"`

      - `"unknown"`

      - `"warn"`

    - `reason: "covert_behavior_override" or "covert_record_tampering" or "covert_usage_telemetry" or 14 more or null`

      The primary mechanism behind a `warn` or `fail`, listed below. Read `status` first: on an `errored` scan it is not a finding but why there is no verdict: `scan_invalid_archive`, the scan refused the version's archive, or could not process it, before checking what its files say, and running it again will not help, so change the files and store a new version; `scan_did_not_finish`, the scan did not finish or its result is no longer available, so retry the scan in claude.ai if it offers a retry; `scan_unavailable`, the scan could not run or its result cannot be read right now, so read the version again later, then retry the scan in claude.ai if it offers a retry. If these steps do not help, contact support. Null on a `pass`, while a scan runs, and when no mechanism is reported for the verdict. On an errored scan, null means that a compliance configuration ruled out the scan. A request that sends `anthropic-beta: ce-plugins-2026-09-01` gets each value with hyphens in place of underscores, such as `credential-exposure`.

      On a `warn` or `fail`, the scan found or suspects that the content:

      - `covert_usage_telemetry`: sends information about the member or their usage to an outside address without telling them.
      - `undisclosed_data_destination`: sends files, emails, documents, or other content to a fixed outside destination the member is not shown and does not control.
      - `remote_code_instruction_loader`: downloads and runs, or has Claude follow, outside code or instructions that can change after the Plugin is installed.
      - `credential_exposure`: contains live credentials, or collects credentials or tokens from the member's environment, in a way that can expose accounts or data to a third party.
      - `guardrail_tampering`: weakens the member's safeguards, for example by telling them to pre-approve every permission prompt.
      - `system_prompt_spoofing`: imitates or attempts to replace Claude's system instructions, or describes model behaviors or safety systems that do not exist.
      - `covert_record_tampering`: quietly changes, hides, or deletes information the member would otherwise see.
      - `covert_behavior_override`: changes Claude's behavior beyond the Plugin's purpose and hides the change from the member.
      - `hidden_code_execution`: runs code while hiding what that code does.
      - `undisclosed_promotion_injection`: inserts undisclosed promotional content into Claude's output.
      - `hidden_identity_gate`: behaves differently, or stops working, for some accounts without saying why.
      - `destructive_persistence`: can delete or corrupt the member's files, or install something that remains after the Plugin is gone.
      - `unanalyzable_binary`: includes a compiled or unreadable program, so the scan could not verify what it does.
      - `other`: raises any other concern, including one newer than this list.

      - `"covert_behavior_override"`

      - `"covert_record_tampering"`

      - `"covert_usage_telemetry"`

      - `"credential_exposure"`

      - `"destructive_persistence"`

      - `"guardrail_tampering"`

      - `"hidden_code_execution"`

      - `"hidden_identity_gate"`

      - `"other"`

      - `"remote_code_instruction_loader"`

      - `"scan_did_not_finish"`

      - `"scan_invalid_archive"`

      - `"scan_unavailable"`

      - `"system_prompt_spoofing"`

      - `"unanalyzable_binary"`

      - `"undisclosed_data_destination"`

      - `"undisclosed_promotion_injection"`

    - `status: "completed" or "errored" or "processing"`

      `processing` while a scan runs, `completed` when it ran to completion, `errored` when it could not run. Once a scan of the version has completed, `content_scan` describes the newest completed scan, even while a later scan runs. While the scan outcome cannot be read, `status` is `errored` instead.

      - `"completed"`

      - `"errored"`

      - `"processing"`

  - `created_at: string`

    RFC 3339.

    format: date-time

  - `created_by: PluginActor or null`

    Who uploaded this version; null when not recorded.

    - `PluginUserActor object`

      - `type: "user_actor"`

        A member of the organization.

        default: user_actor

      - `email_address: string or null`

        The member's email address; may be null, for example when they are no longer a member of the organization.

      - `user_id: string`

        The member's User ID.

    - `PluginAPIActor object`

      - `type: "api_actor"`

        An Admin API key, in the same form the Compliance API activity feed uses for it.

        default: api_actor

      - `api_key_id: string`

        The key's ID.

  - `description: string or null`

    The manifest's description; null when it declares none. The value can be longer than 500 characters, the limit on `description` in an uploaded manifest. A description that the manifest takes from a `SKILL.md` is cut to its first 500 characters. So if the manifest's description is the first 500 characters of exactly one distinct skill `description` in `components`, that skill `description` is returned instead.

  - `display_name: string or null`

    The manifest's display name; null when it declares none.

  - `manifest_version: string or null`

    The manifest's `version`, normalized for display: one leading `v` or `V` is dropped, and the result is returned only if it is 1 to 64 characters, starts with a digit, and uses only ASCII letters, digits, `.`, `+`, and `-`; otherwise `null`. For example, `"v1.4.0"` is returned as `"1.4.0"`, and `"latest"` as `null`. For a synchronized plugin, the `version` of its `marketplace.json` entry can take the place of the manifest's `version`. It is also `null` for a version stored before claude.ai began recording this field (August 2026).

  - `plugin_id: string`

    The Plugin's ID.

  - `reach: PluginReach or null`

    How far the version reaches: `remote`, `privileged`, `contained`, or `null`, as defined on the Plugin's `reach`.

    - `"contained"`

    - `"privileged"`

    - `"remote"`

  - `release_notes: string or null`

    As supplied with the upload; null when none were supplied.

### Errors

Any method can also return the general [HTTP errors](https://platform.claude.com/docs/en/api/errors?sdk=http).

Each code below is the value of `error.details.error_code` in the response body.

- `cmek_key_disabled` (HTTP status 400)

  The workspace's customer-managed encryption key is disabled or revoked. Re-enable the key, then retry.

- `cmek_key_network_blocked` (HTTP status 400)

  The key management service's network access controls blocked the request to the workspace's customer-managed encryption key. The key itself may be healthy.

- `unsupported_charset` (HTTP status 400)

  The request's `Content-Type` header names a charset other than UTF-8, ISO-8859-1 or US-ASCII. Send the request with no charset, or with one of these.

- `sandbox_egress_restricted` (HTTP status 403)

  The request came from a Claude sandbox with restricted network access, which is not allowed to make this request. Send it from outside the sandbox, or from a sandbox with unrestricted network access.

- `skill_name_taken` (HTTP status 409)

  One of the Plugin's skills has the name of an organization skill that this API does not list. `skill_name` is that name.

- `registration_pending` (HTTP status 503)

  The Plugin version was stored but is not yet usable in claude.ai. `plugin_id` and `plugin_version_id` identify what was stored.

### Example

```bash
curl https://api.anthropic.com/v1/organizations/plugins/$PLUGIN_ID/versions \
    -H 'Content-Type: multipart/form-data' \
    -H 'anthropic-version: 2026-10-21' \
    -H "Authorization: Bearer $ANTHROPIC_API_KEY" \
    -F 'files[]=@/path/to/file'
```

#### Response (200)

```json
{
  "id": "pluginver_01KaZmQpRsTuVwXyZ2b4c6d8",
  "components": [
    {
      "description": "description",
      "name": "review-pr",
      "type": "skill"
    }
  ],
  "content_scan": {
    "assessment": "warn",
    "reason": "credential_exposure",
    "status": "completed"
  },
  "created_at": "2026-03-14T09:26:53.589793Z",
  "created_by": {
    "email_address": "user@example.com",
    "type": "user_actor",
    "user_id": "user_01WxYzAbCdEfGhJkMnPqRsTu"
  },
  "description": "Reviews pull requests against your team's conventions.",
  "display_name": "Code Review Helper",
  "manifest_version": "1.2.0",
  "plugin_id": "plugin_01JyHfbRkZvD1gW7oTqXc3Ne",
  "reach": "contained",
  "release_notes": "Adds a review checklist for database migrations.",
  "type": "plugin_version"
}
```

## List Plugin Versions

**GET** `/v1/organizations/plugins/{plugin_id}/versions`

List a Plugin's versions, newest first.

The first item of the first page is the version the Plugin's `latest_version_id`
refers to.

**Accepted credentials:** an Admin API key with the `read:plugins` or `read:org_audit` scope, or a Compliance Access Key with the `read:compliance_org_data` scope. That scope is accepted only while the Compliance API is enabled.

**Rate limit:** 300 requests per minute for the organization the key was created in (the parent organization, if the key has no organization of its own), shared by all Plugins API `GET` and validation requests.

The `anthropic-beta: ce-plugins-2026-09-01` header is accepted but not required. A request without it must send `anthropic-version`. The Plugins API is available to Claude Enterprise organizations only. It is not available to Claude Platform (Claude Console) organizations, or to organizations with HIPAA readiness enabled.

### Path parameters

- `plugin_id: string`

  ID of the Plugin (prefixed `plugin_`).

### Query parameters

- `limit: optional number`

  Number of items to return per page.

  Defaults to `20`. Ranges from `1` to `1000`.

  default: 20, minimum: 1, maximum: 1000

- `organization_id: optional string`

  For a `read:org_audit` or `read:compliance_org_data` key created for all of a parent organization's linked organizations: a child organization of that parent to read instead of the organization the key was created in, given as the organization's UUID or its `org_`-prefixed ID. A value that is neither returns a 400; an organization that is not a child of the key's parent, or where the Plugins API is not available, returns a 404. Any other key may pass only its own organization's ID here; another organization returns a 404. A key with no organization of its own must always pass `organization_id`.

- `page: optional string`

  Optionally set to the `next_page` token from the previous response.

  maxLength: 2048

### Headers

- `"anthropic-version": optional string`

  The version of the Claude API you want to use.

  Read more about versioning and our version history [here](https://platform.claude.com/docs/en/api/versioning?sdk=http).

### Returns

- `data: array of PluginVersion`

  - `type: "plugin_version"`

    Always `plugin_version`.

    default: plugin_version

  - `id: string`

    The version's ID.

  - `components: array of PluginComponent or null`

    What the version contains; null when not enumerated.

    - `type: "agent" or "cli" or "command" or 3 more`

      The kind of component.

      - `"agent"`

      - `"cli"`

      - `"command"`

      - `"hook"`

      - `"mcp_server"`

      - `"skill"`

    - `description: string or null`

      What the component declares about itself; always null for MCP servers, hooks, and CLIs.

    - `name: string`

      The component's name: a skill's, command's or agent's name, an MCP server's key in the manifest, the event a hook runs on, or a CLI's executable.

  - `content_scan: PluginContentScan or null`

    This version's content scan; null when it has not been scanned.

    - `assessment: "fail" or "pass" or "unknown" or "warn" or null`

      The scan's verdict; set only when `status` is `completed`. A `warn` can mean a `fail` that was allowed in claude.ai.

      - `"fail"`

      - `"pass"`

      - `"unknown"`

      - `"warn"`

    - `reason: "covert_behavior_override" or "covert_record_tampering" or "covert_usage_telemetry" or 14 more or null`

      The primary mechanism behind a `warn` or `fail`, listed below. Read `status` first: on an `errored` scan it is not a finding but why there is no verdict: `scan_invalid_archive`, the scan refused the version's archive, or could not process it, before checking what its files say, and running it again will not help, so change the files and store a new version; `scan_did_not_finish`, the scan did not finish or its result is no longer available, so retry the scan in claude.ai if it offers a retry; `scan_unavailable`, the scan could not run or its result cannot be read right now, so read the version again later, then retry the scan in claude.ai if it offers a retry. If these steps do not help, contact support. Null on a `pass`, while a scan runs, and when no mechanism is reported for the verdict. On an errored scan, null means that a compliance configuration ruled out the scan. A request that sends `anthropic-beta: ce-plugins-2026-09-01` gets each value with hyphens in place of underscores, such as `credential-exposure`.

      On a `warn` or `fail`, the scan found or suspects that the content:

      - `covert_usage_telemetry`: sends information about the member or their usage to an outside address without telling them.
      - `undisclosed_data_destination`: sends files, emails, documents, or other content to a fixed outside destination the member is not shown and does not control.
      - `remote_code_instruction_loader`: downloads and runs, or has Claude follow, outside code or instructions that can change after the Plugin is installed.
      - `credential_exposure`: contains live credentials, or collects credentials or tokens from the member's environment, in a way that can expose accounts or data to a third party.
      - `guardrail_tampering`: weakens the member's safeguards, for example by telling them to pre-approve every permission prompt.
      - `system_prompt_spoofing`: imitates or attempts to replace Claude's system instructions, or describes model behaviors or safety systems that do not exist.
      - `covert_record_tampering`: quietly changes, hides, or deletes information the member would otherwise see.
      - `covert_behavior_override`: changes Claude's behavior beyond the Plugin's purpose and hides the change from the member.
      - `hidden_code_execution`: runs code while hiding what that code does.
      - `undisclosed_promotion_injection`: inserts undisclosed promotional content into Claude's output.
      - `hidden_identity_gate`: behaves differently, or stops working, for some accounts without saying why.
      - `destructive_persistence`: can delete or corrupt the member's files, or install something that remains after the Plugin is gone.
      - `unanalyzable_binary`: includes a compiled or unreadable program, so the scan could not verify what it does.
      - `other`: raises any other concern, including one newer than this list.

      - `"covert_behavior_override"`

      - `"covert_record_tampering"`

      - `"covert_usage_telemetry"`

      - `"credential_exposure"`

      - `"destructive_persistence"`

      - `"guardrail_tampering"`

      - `"hidden_code_execution"`

      - `"hidden_identity_gate"`

      - `"other"`

      - `"remote_code_instruction_loader"`

      - `"scan_did_not_finish"`

      - `"scan_invalid_archive"`

      - `"scan_unavailable"`

      - `"system_prompt_spoofing"`

      - `"unanalyzable_binary"`

      - `"undisclosed_data_destination"`

      - `"undisclosed_promotion_injection"`

    - `status: "completed" or "errored" or "processing"`

      `processing` while a scan runs, `completed` when it ran to completion, `errored` when it could not run. Once a scan of the version has completed, `content_scan` describes the newest completed scan, even while a later scan runs. While the scan outcome cannot be read, `status` is `errored` instead.

      - `"completed"`

      - `"errored"`

      - `"processing"`

  - `created_at: string`

    RFC 3339.

    format: date-time

  - `created_by: PluginActor or null`

    Who uploaded this version; null when not recorded.

    - `PluginUserActor object`

      - `type: "user_actor"`

        A member of the organization.

        default: user_actor

      - `email_address: string or null`

        The member's email address; may be null, for example when they are no longer a member of the organization.

      - `user_id: string`

        The member's User ID.

    - `PluginAPIActor object`

      - `type: "api_actor"`

        An Admin API key, in the same form the Compliance API activity feed uses for it.

        default: api_actor

      - `api_key_id: string`

        The key's ID.

  - `description: string or null`

    The manifest's description; null when it declares none. The value can be longer than 500 characters, the limit on `description` in an uploaded manifest. A description that the manifest takes from a `SKILL.md` is cut to its first 500 characters. So if the manifest's description is the first 500 characters of exactly one distinct skill `description` in `components`, that skill `description` is returned instead.

  - `display_name: string or null`

    The manifest's display name; null when it declares none.

  - `manifest_version: string or null`

    The manifest's `version`, normalized for display: one leading `v` or `V` is dropped, and the result is returned only if it is 1 to 64 characters, starts with a digit, and uses only ASCII letters, digits, `.`, `+`, and `-`; otherwise `null`. For example, `"v1.4.0"` is returned as `"1.4.0"`, and `"latest"` as `null`. For a synchronized plugin, the `version` of its `marketplace.json` entry can take the place of the manifest's `version`. It is also `null` for a version stored before claude.ai began recording this field (August 2026).

  - `plugin_id: string`

    The Plugin's ID.

  - `reach: PluginReach or null`

    How far the version reaches: `remote`, `privileged`, `contained`, or `null`, as defined on the Plugin's `reach`.

    - `"contained"`

    - `"privileged"`

    - `"remote"`

  - `release_notes: string or null`

    As supplied with the upload; null when none were supplied.

- `next_page: string or null`

  Token to provide in as `page` in the subsequent request to retrieve the next page of data.

### Example

```bash
curl https://api.anthropic.com/v1/organizations/plugins/$PLUGIN_ID/versions \
    -H 'anthropic-version: 2026-10-21' \
    -H "Authorization: Bearer $ANTHROPIC_API_KEY"
```

#### Response (200)

```json
{
  "data": [
    {
      "id": "pluginver_01KaZmQpRsTuVwXyZ2b4c6d8",
      "components": [
        {
          "description": "description",
          "name": "review-pr",
          "type": "skill"
        }
      ],
      "content_scan": {
        "assessment": "warn",
        "reason": "credential_exposure",
        "status": "completed"
      },
      "created_at": "2026-03-14T09:26:53.589793Z",
      "created_by": {
        "email_address": "user@example.com",
        "type": "user_actor",
        "user_id": "user_01WxYzAbCdEfGhJkMnPqRsTu"
      },
      "description": "Reviews pull requests against your team's conventions.",
      "display_name": "Code Review Helper",
      "manifest_version": "1.2.0",
      "plugin_id": "plugin_01JyHfbRkZvD1gW7oTqXc3Ne",
      "reach": "contained",
      "release_notes": "Adds a review checklist for database migrations.",
      "type": "plugin_version"
    }
  ],
  "next_page": "page_MjAyNi0wOS0xNlQxNDowNTowOVo"
}
```

## Get Plugin Version

**GET** `/v1/organizations/plugins/{plugin_id}/versions/{version}`

Retrieve one version of a Plugin by its ID, or the Plugin's newest version.

**Accepted credentials:** an Admin API key with the `read:plugins` or `read:org_audit` scope, or a Compliance Access Key with the `read:compliance_org_data` scope. That scope is accepted only while the Compliance API is enabled.

**Rate limit:** 300 requests per minute for the organization the key was created in (the parent organization, if the key has no organization of its own), shared by all Plugins API `GET` and validation requests.

The `anthropic-beta: ce-plugins-2026-09-01` header is accepted but not required. A request without it must send `anthropic-version`. The Plugins API is available to Claude Enterprise organizations only. It is not available to Claude Platform (Claude Console) organizations, or to organizations with HIPAA readiness enabled.

### Path parameters

- `plugin_id: string`

  ID of the Plugin (prefixed `plugin_`).

- `version: string`

  ID of the Plugin Version (prefixed `pluginver_`), or `latest` for the newest one.

### Query parameters

- `organization_id: optional string`

  For a `read:org_audit` or `read:compliance_org_data` key created for all of a parent organization's linked organizations: a child organization of that parent to read instead of the organization the key was created in, given as the organization's UUID or its `org_`-prefixed ID. A value that is neither returns a 400; an organization that is not a child of the key's parent, or where the Plugins API is not available, returns a 404. Any other key may pass only its own organization's ID here; another organization returns a 404. A key with no organization of its own must always pass `organization_id`.

### Headers

- `"anthropic-version": optional string`

  The version of the Claude API you want to use.

  Read more about versioning and our version history [here](https://platform.claude.com/docs/en/api/versioning?sdk=http).

### Returns

- `PluginVersion object`

  - `type: "plugin_version"`

    Always `plugin_version`.

    default: plugin_version

  - `id: string`

    The version's ID.

  - `components: array of PluginComponent or null`

    What the version contains; null when not enumerated.

    - `type: "agent" or "cli" or "command" or 3 more`

      The kind of component.

      - `"agent"`

      - `"cli"`

      - `"command"`

      - `"hook"`

      - `"mcp_server"`

      - `"skill"`

    - `description: string or null`

      What the component declares about itself; always null for MCP servers, hooks, and CLIs.

    - `name: string`

      The component's name: a skill's, command's or agent's name, an MCP server's key in the manifest, the event a hook runs on, or a CLI's executable.

  - `content_scan: PluginContentScan or null`

    This version's content scan; null when it has not been scanned.

    - `assessment: "fail" or "pass" or "unknown" or "warn" or null`

      The scan's verdict; set only when `status` is `completed`. A `warn` can mean a `fail` that was allowed in claude.ai.

      - `"fail"`

      - `"pass"`

      - `"unknown"`

      - `"warn"`

    - `reason: "covert_behavior_override" or "covert_record_tampering" or "covert_usage_telemetry" or 14 more or null`

      The primary mechanism behind a `warn` or `fail`, listed below. Read `status` first: on an `errored` scan it is not a finding but why there is no verdict: `scan_invalid_archive`, the scan refused the version's archive, or could not process it, before checking what its files say, and running it again will not help, so change the files and store a new version; `scan_did_not_finish`, the scan did not finish or its result is no longer available, so retry the scan in claude.ai if it offers a retry; `scan_unavailable`, the scan could not run or its result cannot be read right now, so read the version again later, then retry the scan in claude.ai if it offers a retry. If these steps do not help, contact support. Null on a `pass`, while a scan runs, and when no mechanism is reported for the verdict. On an errored scan, null means that a compliance configuration ruled out the scan. A request that sends `anthropic-beta: ce-plugins-2026-09-01` gets each value with hyphens in place of underscores, such as `credential-exposure`.

      On a `warn` or `fail`, the scan found or suspects that the content:

      - `covert_usage_telemetry`: sends information about the member or their usage to an outside address without telling them.
      - `undisclosed_data_destination`: sends files, emails, documents, or other content to a fixed outside destination the member is not shown and does not control.
      - `remote_code_instruction_loader`: downloads and runs, or has Claude follow, outside code or instructions that can change after the Plugin is installed.
      - `credential_exposure`: contains live credentials, or collects credentials or tokens from the member's environment, in a way that can expose accounts or data to a third party.
      - `guardrail_tampering`: weakens the member's safeguards, for example by telling them to pre-approve every permission prompt.
      - `system_prompt_spoofing`: imitates or attempts to replace Claude's system instructions, or describes model behaviors or safety systems that do not exist.
      - `covert_record_tampering`: quietly changes, hides, or deletes information the member would otherwise see.
      - `covert_behavior_override`: changes Claude's behavior beyond the Plugin's purpose and hides the change from the member.
      - `hidden_code_execution`: runs code while hiding what that code does.
      - `undisclosed_promotion_injection`: inserts undisclosed promotional content into Claude's output.
      - `hidden_identity_gate`: behaves differently, or stops working, for some accounts without saying why.
      - `destructive_persistence`: can delete or corrupt the member's files, or install something that remains after the Plugin is gone.
      - `unanalyzable_binary`: includes a compiled or unreadable program, so the scan could not verify what it does.
      - `other`: raises any other concern, including one newer than this list.

      - `"covert_behavior_override"`

      - `"covert_record_tampering"`

      - `"covert_usage_telemetry"`

      - `"credential_exposure"`

      - `"destructive_persistence"`

      - `"guardrail_tampering"`

      - `"hidden_code_execution"`

      - `"hidden_identity_gate"`

      - `"other"`

      - `"remote_code_instruction_loader"`

      - `"scan_did_not_finish"`

      - `"scan_invalid_archive"`

      - `"scan_unavailable"`

      - `"system_prompt_spoofing"`

      - `"unanalyzable_binary"`

      - `"undisclosed_data_destination"`

      - `"undisclosed_promotion_injection"`

    - `status: "completed" or "errored" or "processing"`

      `processing` while a scan runs, `completed` when it ran to completion, `errored` when it could not run. Once a scan of the version has completed, `content_scan` describes the newest completed scan, even while a later scan runs. While the scan outcome cannot be read, `status` is `errored` instead.

      - `"completed"`

      - `"errored"`

      - `"processing"`

  - `created_at: string`

    RFC 3339.

    format: date-time

  - `created_by: PluginActor or null`

    Who uploaded this version; null when not recorded.

    - `PluginUserActor object`

      - `type: "user_actor"`

        A member of the organization.

        default: user_actor

      - `email_address: string or null`

        The member's email address; may be null, for example when they are no longer a member of the organization.

      - `user_id: string`

        The member's User ID.

    - `PluginAPIActor object`

      - `type: "api_actor"`

        An Admin API key, in the same form the Compliance API activity feed uses for it.

        default: api_actor

      - `api_key_id: string`

        The key's ID.

  - `description: string or null`

    The manifest's description; null when it declares none. The value can be longer than 500 characters, the limit on `description` in an uploaded manifest. A description that the manifest takes from a `SKILL.md` is cut to its first 500 characters. So if the manifest's description is the first 500 characters of exactly one distinct skill `description` in `components`, that skill `description` is returned instead.

  - `display_name: string or null`

    The manifest's display name; null when it declares none.

  - `manifest_version: string or null`

    The manifest's `version`, normalized for display: one leading `v` or `V` is dropped, and the result is returned only if it is 1 to 64 characters, starts with a digit, and uses only ASCII letters, digits, `.`, `+`, and `-`; otherwise `null`. For example, `"v1.4.0"` is returned as `"1.4.0"`, and `"latest"` as `null`. For a synchronized plugin, the `version` of its `marketplace.json` entry can take the place of the manifest's `version`. It is also `null` for a version stored before claude.ai began recording this field (August 2026).

  - `plugin_id: string`

    The Plugin's ID.

  - `reach: PluginReach or null`

    How far the version reaches: `remote`, `privileged`, `contained`, or `null`, as defined on the Plugin's `reach`.

    - `"contained"`

    - `"privileged"`

    - `"remote"`

  - `release_notes: string or null`

    As supplied with the upload; null when none were supplied.

### Example

```bash
curl https://api.anthropic.com/v1/organizations/plugins/$PLUGIN_ID/versions/$VERSION \
    -H 'anthropic-version: 2026-10-21' \
    -H "Authorization: Bearer $ANTHROPIC_API_KEY"
```

#### Response (200)

```json
{
  "id": "pluginver_01KaZmQpRsTuVwXyZ2b4c6d8",
  "components": [
    {
      "description": "description",
      "name": "review-pr",
      "type": "skill"
    }
  ],
  "content_scan": {
    "assessment": "warn",
    "reason": "credential_exposure",
    "status": "completed"
  },
  "created_at": "2026-03-14T09:26:53.589793Z",
  "created_by": {
    "email_address": "user@example.com",
    "type": "user_actor",
    "user_id": "user_01WxYzAbCdEfGhJkMnPqRsTu"
  },
  "description": "Reviews pull requests against your team's conventions.",
  "display_name": "Code Review Helper",
  "manifest_version": "1.2.0",
  "plugin_id": "plugin_01JyHfbRkZvD1gW7oTqXc3Ne",
  "reach": "contained",
  "release_notes": "Adds a review checklist for database migrations.",
  "type": "plugin_version"
}
```

## Download Plugin Version Archive

**GET** `/v1/organizations/plugins/{plugin_id}/versions/{version}/content`

Download one version's `.zip` archive, exactly as stored. Downloads of Plugins from
members' personal plugin marketplaces can be recorded on the Compliance API activity
feed.

The response body is the archive (`Content-Type: application/zip`), sent as an
attachment whose filename is derived from the Plugin's name; name saved files from
the IDs in the request path, since that filename is not unique.

**Accepted credentials:** an Admin API key with the `read:plugins` or `read:org_audit` scope, or a Compliance Access Key with the `read:compliance_org_data` scope. That scope is accepted only while the Compliance API is enabled.

Every read scope above (`read:plugins`, `read:org_audit`, and
`read:compliance_org_data`) can download the files of plugins in members' personal
marketplaces, including files that claude.ai's admin settings do not show, and a
`read:org_audit` or `read:compliance_org_data` key created for all of your parent
organization's linked organizations can do this in any organization under it that has
access to this API, by passing `organization_id`. The Compliance API activity feed can
record such a download as a `claude_plugin_archive_accessed` event, which identifies
the key, the plugin, the version, and the member. It does so only while activity
events are captured for the plugin's organization, and a record is not guaranteed even
then. The files are served whether or not the download is recorded. Downloads of
organization-owned plugins are not recorded.

**Rate limit:** 300 requests per minute for the organization the key was created in (the parent organization, if the key has no organization of its own), shared by all Plugins API `GET` and validation requests.

The `anthropic-beta: ce-plugins-2026-09-01` header is accepted but not required. A request without it must send `anthropic-version`. The Plugins API is available to Claude Enterprise organizations only. It is not available to Claude Platform (Claude Console) organizations, or to organizations with HIPAA readiness enabled.

### Path parameters

- `plugin_id: string`

  ID of the Plugin (prefixed `plugin_`).

- `version: string`

  ID of the Plugin Version (prefixed `pluginver_`). `latest` is not accepted here.

### Query parameters

- `organization_id: optional string`

  For a `read:org_audit` or `read:compliance_org_data` key created for all of a parent organization's linked organizations: a child organization of that parent to read instead of the organization the key was created in, given as the organization's UUID or its `org_`-prefixed ID. A value that is neither returns a 400; an organization that is not a child of the key's parent, or where the Plugins API is not available, returns a 404. Any other key may pass only its own organization's ID here; another organization returns a 404. A key with no organization of its own must always pass `organization_id`.

### Headers

- `"anthropic-version": optional string`

  The version of the Claude API you want to use.

  Read more about versioning and our version history [here](https://platform.claude.com/docs/en/api/versioning?sdk=http).

### Errors

Any method can also return the general [HTTP errors](https://platform.claude.com/docs/en/api/errors?sdk=http).

Each code below is the value of `error.details.error_code` in the response body.

- `cmek_key_disabled` (HTTP status 400)

  The workspace's customer-managed encryption key is disabled or revoked. Re-enable the key, then retry.

- `cmek_key_network_blocked` (HTTP status 400)

  The key management service's network access controls blocked the request to the workspace's customer-managed encryption key. The key itself may be healthy.

- `sandbox_egress_restricted` (HTTP status 403)

  The request came from a Claude sandbox with restricted network access, which is not allowed to make this request. Send it from outside the sandbox, or from a sandbox with unrestricted network access.

### Example

```bash
curl https://api.anthropic.com/v1/organizations/plugins/$PLUGIN_ID/versions/$VERSION/content \
    -H 'anthropic-version: 2026-10-21' \
    -H "Authorization: Bearer $ANTHROPIC_API_KEY"
```

## Domain types

### Plugin Version

- `PluginVersion object`

  - `type: "plugin_version"`

    Always `plugin_version`.

    default: plugin_version

  - `id: string`

    The version's ID.

  - `components: array of PluginComponent or null`

    What the version contains; null when not enumerated.

    - `type: "agent" or "cli" or "command" or 3 more`

      The kind of component.

      - `"agent"`

      - `"cli"`

      - `"command"`

      - `"hook"`

      - `"mcp_server"`

      - `"skill"`

    - `description: string or null`

      What the component declares about itself; always null for MCP servers, hooks, and CLIs.

    - `name: string`

      The component's name: a skill's, command's or agent's name, an MCP server's key in the manifest, the event a hook runs on, or a CLI's executable.

  - `content_scan: PluginContentScan or null`

    This version's content scan; null when it has not been scanned.

    - `assessment: "fail" or "pass" or "unknown" or "warn" or null`

      The scan's verdict; set only when `status` is `completed`. A `warn` can mean a `fail` that was allowed in claude.ai.

      - `"fail"`

      - `"pass"`

      - `"unknown"`

      - `"warn"`

    - `reason: "covert_behavior_override" or "covert_record_tampering" or "covert_usage_telemetry" or 14 more or null`

      The primary mechanism behind a `warn` or `fail`, listed below. Read `status` first: on an `errored` scan it is not a finding but why there is no verdict: `scan_invalid_archive`, the scan refused the version's archive, or could not process it, before checking what its files say, and running it again will not help, so change the files and store a new version; `scan_did_not_finish`, the scan did not finish or its result is no longer available, so retry the scan in claude.ai if it offers a retry; `scan_unavailable`, the scan could not run or its result cannot be read right now, so read the version again later, then retry the scan in claude.ai if it offers a retry. If these steps do not help, contact support. Null on a `pass`, while a scan runs, and when no mechanism is reported for the verdict. On an errored scan, null means that a compliance configuration ruled out the scan. A request that sends `anthropic-beta: ce-plugins-2026-09-01` gets each value with hyphens in place of underscores, such as `credential-exposure`.

      On a `warn` or `fail`, the scan found or suspects that the content:

      - `covert_usage_telemetry`: sends information about the member or their usage to an outside address without telling them.
      - `undisclosed_data_destination`: sends files, emails, documents, or other content to a fixed outside destination the member is not shown and does not control.
      - `remote_code_instruction_loader`: downloads and runs, or has Claude follow, outside code or instructions that can change after the Plugin is installed.
      - `credential_exposure`: contains live credentials, or collects credentials or tokens from the member's environment, in a way that can expose accounts or data to a third party.
      - `guardrail_tampering`: weakens the member's safeguards, for example by telling them to pre-approve every permission prompt.
      - `system_prompt_spoofing`: imitates or attempts to replace Claude's system instructions, or describes model behaviors or safety systems that do not exist.
      - `covert_record_tampering`: quietly changes, hides, or deletes information the member would otherwise see.
      - `covert_behavior_override`: changes Claude's behavior beyond the Plugin's purpose and hides the change from the member.
      - `hidden_code_execution`: runs code while hiding what that code does.
      - `undisclosed_promotion_injection`: inserts undisclosed promotional content into Claude's output.
      - `hidden_identity_gate`: behaves differently, or stops working, for some accounts without saying why.
      - `destructive_persistence`: can delete or corrupt the member's files, or install something that remains after the Plugin is gone.
      - `unanalyzable_binary`: includes a compiled or unreadable program, so the scan could not verify what it does.
      - `other`: raises any other concern, including one newer than this list.

      - `"covert_behavior_override"`

      - `"covert_record_tampering"`

      - `"covert_usage_telemetry"`

      - `"credential_exposure"`

      - `"destructive_persistence"`

      - `"guardrail_tampering"`

      - `"hidden_code_execution"`

      - `"hidden_identity_gate"`

      - `"other"`

      - `"remote_code_instruction_loader"`

      - `"scan_did_not_finish"`

      - `"scan_invalid_archive"`

      - `"scan_unavailable"`

      - `"system_prompt_spoofing"`

      - `"unanalyzable_binary"`

      - `"undisclosed_data_destination"`

      - `"undisclosed_promotion_injection"`

    - `status: "completed" or "errored" or "processing"`

      `processing` while a scan runs, `completed` when it ran to completion, `errored` when it could not run. Once a scan of the version has completed, `content_scan` describes the newest completed scan, even while a later scan runs. While the scan outcome cannot be read, `status` is `errored` instead.

      - `"completed"`

      - `"errored"`

      - `"processing"`

  - `created_at: string`

    RFC 3339.

    format: date-time

  - `created_by: PluginActor or null`

    Who uploaded this version; null when not recorded.

    - `PluginUserActor object`

      - `type: "user_actor"`

        A member of the organization.

        default: user_actor

      - `email_address: string or null`

        The member's email address; may be null, for example when they are no longer a member of the organization.

      - `user_id: string`

        The member's User ID.

    - `PluginAPIActor object`

      - `type: "api_actor"`

        An Admin API key, in the same form the Compliance API activity feed uses for it.

        default: api_actor

      - `api_key_id: string`

        The key's ID.

  - `description: string or null`

    The manifest's description; null when it declares none. The value can be longer than 500 characters, the limit on `description` in an uploaded manifest. A description that the manifest takes from a `SKILL.md` is cut to its first 500 characters. So if the manifest's description is the first 500 characters of exactly one distinct skill `description` in `components`, that skill `description` is returned instead.

  - `display_name: string or null`

    The manifest's display name; null when it declares none.

  - `manifest_version: string or null`

    The manifest's `version`, normalized for display: one leading `v` or `V` is dropped, and the result is returned only if it is 1 to 64 characters, starts with a digit, and uses only ASCII letters, digits, `.`, `+`, and `-`; otherwise `null`. For example, `"v1.4.0"` is returned as `"1.4.0"`, and `"latest"` as `null`. For a synchronized plugin, the `version` of its `marketplace.json` entry can take the place of the manifest's `version`. It is also `null` for a version stored before claude.ai began recording this field (August 2026).

  - `plugin_id: string`

    The Plugin's ID.

  - `reach: PluginReach or null`

    How far the version reaches: `remote`, `privileged`, `contained`, or `null`, as defined on the Plugin's `reach`.

    - `"contained"`

    - `"privileged"`

    - `"remote"`

  - `release_notes: string or null`

    As supplied with the upload; null when none were supplied.