---
title: Workspaces
url: https://platform.claude.com/docs/en/api/organization/federation/rules/workspaces
---

# Workspaces

## Add Federation Rule Workspace

**POST** `/v1/organizations/federation_rules/{federation_rule_id}/workspaces`

**Requires an OAuth access token with the `org:admin` scope**, from `ant auth login --scope org:admin` or a workload identity federation rule; Admin API keys are not accepted. See [Manage WIF with the Admin API](https://platform.claude.com/docs/en/manage-claude/wif-admin-api?sdk=http).

Enable a federation rule for a workspace.

Idempotent; re-enabling returns the existing enablement. The rule and
workspace must both belong to your organization. Membership of the
rule's target service account in this workspace is not checked at
enablement: token exchange into this workspace is rejected unless the
target is a member (it is implicitly a member of the default workspace).
Archived rules are rejected with 400. With an OAuth token, you can
manage rules whose `oauth_scope` is `workspace:developer` or
`workspace:inference`. For other scopes, you may need a Console session. See
[Permissions and
constraints](https://platform.claude.com/docs/en/manage-claude/wif-admin-api?sdk=http#permissions-and-constraints).

### Path parameters

- `federation_rule_id: string`

  ID of the federation rule.

### Headers

- `"anthropic-version": optional string`

  The version of the Claude API you want to use.

  Read more about versioning and our version history [here](https://platform.claude.com/docs/en/api/versioning?sdk=http).

### Body parameters

- `workspace_id: string`

  Tagged ID of the workspace to enable this rule for.

### Returns

- `FederationRuleWorkspace object`

  - `type: "federation_rule_workspace"`

    default: federation_rule_workspace

  - `created_at: string`

    When this workspace was enabled for the rule.

    format: date-time

  - `created_by_actor_id: string or null`

    Tagged ID (`user_...` or `svac_...`) of the actor that enabled this workspace for the rule, if known.

  - `federation_rule_id: string`

    Tagged ID of the federation rule.

  - `workspace_id: string`

    Tagged ID of the workspace this rule is enabled for.

  - `workspace_name: string or null`

    Workspace display name. Populated when listing; null in the enable response.

### Errors

Any method can also return the general [HTTP errors](https://platform.claude.com/docs/en/api/errors?sdk=http).

Each code below is the value of `error.details.error_code` in the response body.

- `sandbox_egress_restricted` (HTTP status 403)

  The request came from a Claude sandbox with restricted network access, which is not allowed to make this request. Send it from outside the sandbox, or from a sandbox with unrestricted network access.

### Example

```bash
curl https://api.anthropic.com/v1/organizations/federation_rules/$FEDERATION_RULE_ID/workspaces \
    -H 'Content-Type: application/json' \
    -H 'anthropic-version: 2026-10-21' \
    -H "Authorization: Bearer $ANTHROPIC_API_KEY" \
    -d '{
          "workspace_id": "wrkspc_01AbCdEfGhJkLmNpQrStUvWx"
        }'
```

#### Response (200)

```json
{
  "created_at": "2024-10-30T23:58:27.427722Z",
  "created_by_actor_id": "created_by_actor_id",
  "federation_rule_id": "federation_rule_id",
  "type": "federation_rule_workspace",
  "workspace_id": "workspace_id",
  "workspace_name": "workspace_name"
}
```

## List Federation Rule Workspaces

**GET** `/v1/organizations/federation_rules/{federation_rule_id}/workspaces`

**Requires an OAuth access token with the `org:admin` scope**, from `ant auth login --scope org:admin` or a workload identity federation rule; Admin API keys are not accepted. See [Manage WIF with the Admin API](https://platform.claude.com/docs/en/manage-claude/wif-admin-api?sdk=http).

List workspaces where this federation rule is enabled.

Returns all workspace enablements in a single response; the `limit` and
`page` parameters are accepted but have no effect, and `next_page` is
always `null`. Returns explicit per-workspace enablements only; for
rules with `applies_to_all_workspaces` or a legacy single
`workspace_id`, check those fields on the rule itself.

### Path parameters

- `federation_rule_id: string`

  ID of the federation rule.

### Query parameters

- `limit: optional number`

  Number of results per page.

  default: 20, minimum: 1, maximum: 100

- `page: optional string`

  Opaque cursor from a previous response's `next_page`.

### Headers

- `"anthropic-version": optional string`

  The version of the Claude API you want to use.

  Read more about versioning and our version history [here](https://platform.claude.com/docs/en/api/versioning?sdk=http).

### Returns

- `data: array of FederationRuleWorkspace`

  - `type: "federation_rule_workspace"`

    default: federation_rule_workspace

  - `created_at: string`

    When this workspace was enabled for the rule.

    format: date-time

  - `created_by_actor_id: string or null`

    Tagged ID (`user_...` or `svac_...`) of the actor that enabled this workspace for the rule, if known.

  - `federation_rule_id: string`

    Tagged ID of the federation rule.

  - `workspace_id: string`

    Tagged ID of the workspace this rule is enabled for.

  - `workspace_name: string or null`

    Workspace display name. Populated when listing; null in the enable response.

- `next_page: string or null`

  Opaque cursor for the next page; null when there are no more results.

### Example

```bash
curl https://api.anthropic.com/v1/organizations/federation_rules/$FEDERATION_RULE_ID/workspaces \
    -H 'anthropic-version: 2026-10-21' \
    -H "Authorization: Bearer $ANTHROPIC_API_KEY"
```

#### Response (200)

```json
{
  "data": [
    {
      "created_at": "2024-10-30T23:58:27.427722Z",
      "created_by_actor_id": "created_by_actor_id",
      "federation_rule_id": "federation_rule_id",
      "type": "federation_rule_workspace",
      "workspace_id": "workspace_id",
      "workspace_name": "workspace_name"
    }
  ],
  "next_page": "next_page"
}
```

## Remove Federation Rule Workspace

**DELETE** `/v1/organizations/federation_rules/{federation_rule_id}/workspaces/{workspace_id}`

**Requires an OAuth access token with the `org:admin` scope**, from `ant auth login --scope org:admin` or a workload identity federation rule; Admin API keys are not accepted. See [Manage WIF with the Admin API](https://platform.claude.com/docs/en/manage-claude/wif-admin-api?sdk=http).

Disable a federation rule for a workspace.

Idempotent; succeeds even if the enablement was already removed. With an
OAuth token, you can manage rules whose `oauth_scope` is
`workspace:developer` or `workspace:inference`. For other scopes, you may
need a Console session. See [Permissions and
constraints](https://platform.claude.com/docs/en/manage-claude/wif-admin-api?sdk=http#permissions-and-constraints).

### Path parameters

- `federation_rule_id: string`

  ID of the federation rule.

- `workspace_id: string`

  ID of the workspace to disable for.

### Headers

- `"anthropic-version": optional string`

  The version of the Claude API you want to use.

  Read more about versioning and our version history [here](https://platform.claude.com/docs/en/api/versioning?sdk=http).

### Returns

- `type: "federation_rule_workspace_deleted"`

  default: federation_rule_workspace_deleted

- `federation_rule_id: string`

  Tagged ID of the federation rule.

- `workspace_id: string`

  Tagged ID of the workspace named in the delete request. Removal is idempotent.

### Errors

Any method can also return the general [HTTP errors](https://platform.claude.com/docs/en/api/errors?sdk=http).

Each code below is the value of `error.details.error_code` in the response body.

- `sandbox_egress_restricted` (HTTP status 403)

  The request came from a Claude sandbox with restricted network access, which is not allowed to make this request. Send it from outside the sandbox, or from a sandbox with unrestricted network access.

### Example

```bash
curl https://api.anthropic.com/v1/organizations/federation_rules/$FEDERATION_RULE_ID/workspaces/$WORKSPACE_ID \
    -X DELETE \
    -H 'anthropic-version: 2026-10-21' \
    -H "Authorization: Bearer $ANTHROPIC_API_KEY"
```

#### Response (200)

```json
{
  "federation_rule_id": "federation_rule_id",
  "type": "federation_rule_workspace_deleted",
  "workspace_id": "workspace_id"
}
```

## Domain types

### Workspace Remove Response

- `WorkspaceRemoveResponse object`

  - `type: "federation_rule_workspace_deleted"`

    default: federation_rule_workspace_deleted

  - `federation_rule_id: string`

    Tagged ID of the federation rule.

  - `workspace_id: string`

    Tagged ID of the workspace named in the delete request. Removal is idempotent.