---
title: Workspaces
url: https://platform.claude.com/docs/en/api/organization/service_accounts/workspaces
---

# Workspaces

## Add Workspace To Service Account

**POST** `/v1/organizations/service_accounts/{service_account_id}/workspaces`

**Requires an OAuth access token with the `org:admin` scope**, from `ant auth login --scope org:admin` or a workload identity federation rule; Admin API keys are not accepted. See [Manage WIF with the Admin API](https://platform.claude.com/docs/en/manage-claude/wif-admin-api?sdk=http).

Add a service account to a workspace with the given `workspace_role`.

Mirror of `POST /workspaces/{workspace_id}/service_accounts`, addressed
from the service-account side; both create the same membership. If the
service account is already an explicit member of the workspace, its
`workspace_role` is replaced with the value supplied here. Archived
workspaces return 400. Archived service accounts cannot be added and are
rejected.

### Path parameters

- `service_account_id: string`

  ID of the service account.

### Headers

- `"anthropic-version": optional string`

  The version of the Claude API you want to use.

  Read more about versioning and our version history [here](https://platform.claude.com/docs/en/api/versioning?sdk=http).

### Body parameters

- `workspace_id: string`

  Tagged workspace ID to add the service account to.

- `workspace_role: NoBillingWorkspaceRole`

  Role to assign to the service account in this workspace.

  - `"workspace_admin"`

  - `"workspace_developer"`

  - `"workspace_restricted_developer"`

  - `"workspace_user"`

### Returns

- `ServiceAccountWorkspaceMember object`

  - `type: "service_account_workspace_member"`

    default: service_account_workspace_member

  - `created_by_actor_id: string or null`

    Tagged ID (`user_...`/`svac_...`) of the actor who created this membership.

  - `implicit: boolean or null`

    True when this is the implicit default-workspace membership every service account has when no explicit membership exists. Implicit memberships have role `workspace_user` and cannot be removed.

  - `service_account_id: string`

    Tagged service account ID (`svac_...`).

  - `workspace_id: string`

    Tagged workspace ID (`wrkspc_...`).

  - `workspace_role: WorkspaceRole`

    Role of the service account in this workspace. Service accounts cannot hold the `workspace_billing` role.

    - `"workspace_admin"`

    - `"workspace_billing"`

    - `"workspace_developer"`

    - `"workspace_restricted_developer"`

    - `"workspace_user"`

### Errors

Any method can also return the general [HTTP errors](https://platform.claude.com/docs/en/api/errors?sdk=http).

Each code below is the value of `error.details.error_code` in the response body.

- `sandbox_egress_restricted` (HTTP status 403)

  The request came from a Claude sandbox with restricted network access, which is not allowed to make this request. Send it from outside the sandbox, or from a sandbox with unrestricted network access.

### Example

```bash
curl https://api.anthropic.com/v1/organizations/service_accounts/$SERVICE_ACCOUNT_ID/workspaces \
    -H 'Content-Type: application/json' \
    -H 'anthropic-version: 2026-10-21' \
    -H "Authorization: Bearer $ANTHROPIC_API_KEY" \
    -d '{
          "workspace_id": "workspace_id",
          "workspace_role": "workspace_admin"
        }'
```

#### Response (200)

```json
{
  "created_by_actor_id": "created_by_actor_id",
  "implicit": true,
  "service_account_id": "service_account_id",
  "type": "service_account_workspace_member",
  "workspace_id": "workspace_id",
  "workspace_role": "workspace_admin"
}
```

## List Workspaces For Service Account

**GET** `/v1/organizations/service_accounts/{service_account_id}/workspaces`

**Requires an OAuth access token with the `org:admin` scope**, from `ant auth login --scope org:admin` or a workload identity federation rule; Admin API keys are not accepted. See [Manage WIF with the Admin API](https://platform.claude.com/docs/en/manage-claude/wif-admin-api?sdk=http).

List the workspaces a service account is a member of.

Each entry includes the service account's `workspace_role` in that
workspace. Use `limit` and the `next_page` cursor to paginate. When the
service account has no explicit default-workspace membership, the
implicit (`implicit: true`) membership is returned as the first entry on
the first page; with `limit=1` the first page may return up to 2 entries
(the implicit entry plus one explicit membership) so a pagination cursor
can be derived. Memberships are returned only while
the service account is active. Without a `page` cursor, an archived
service account returns an empty list. A `page` cursor that does not
match an active membership returns a 400 invalid-request error. A cursor
stops matching when the membership is removed, the workspace is deleted,
or the service account is archived. Restart pagination from the first
page to recover.

### Path parameters

- `service_account_id: string`

  ID of the service account.

### Query parameters

- `limit: optional number`

  Number of results per page.

  default: 20, minimum: 1, maximum: 100

- `page: optional string`

  Opaque cursor from a previous response's `next_page`.

### Headers

- `"anthropic-version": optional string`

  The version of the Claude API you want to use.

  Read more about versioning and our version history [here](https://platform.claude.com/docs/en/api/versioning?sdk=http).

### Returns

- `data: array of ServiceAccountWorkspaceMember`

  - `type: "service_account_workspace_member"`

    default: service_account_workspace_member

  - `created_by_actor_id: string or null`

    Tagged ID (`user_...`/`svac_...`) of the actor who created this membership.

  - `implicit: boolean or null`

    True when this is the implicit default-workspace membership every service account has when no explicit membership exists. Implicit memberships have role `workspace_user` and cannot be removed.

  - `service_account_id: string`

    Tagged service account ID (`svac_...`).

  - `workspace_id: string`

    Tagged workspace ID (`wrkspc_...`).

  - `workspace_role: WorkspaceRole`

    Role of the service account in this workspace. Service accounts cannot hold the `workspace_billing` role.

    - `"workspace_admin"`

    - `"workspace_billing"`

    - `"workspace_developer"`

    - `"workspace_restricted_developer"`

    - `"workspace_user"`

- `next_page: string or null`

  Opaque cursor for the next page, or null if no more results.

### Example

```bash
curl https://api.anthropic.com/v1/organizations/service_accounts/$SERVICE_ACCOUNT_ID/workspaces \
    -H 'anthropic-version: 2026-10-21' \
    -H "Authorization: Bearer $ANTHROPIC_API_KEY"
```

#### Response (200)

```json
{
  "data": [
    {
      "created_by_actor_id": "created_by_actor_id",
      "implicit": true,
      "service_account_id": "service_account_id",
      "type": "service_account_workspace_member",
      "workspace_id": "workspace_id",
      "workspace_role": "workspace_admin"
    }
  ],
  "next_page": "next_page"
}
```

## Remove Workspace From Service Account

**DELETE** `/v1/organizations/service_accounts/{service_account_id}/workspaces/{workspace_id}`

**Requires an OAuth access token with the `org:admin` scope**, from `ant auth login --scope org:admin` or a workload identity federation rule; Admin API keys are not accepted. See [Manage WIF with the Admin API](https://platform.claude.com/docs/en/manage-claude/wif-admin-api?sdk=http).

Remove a service account from a workspace.

Mirror of `DELETE /workspaces/{workspace_id}/service_accounts/{service_account_id}`,
addressed from the service-account side. Removal is idempotent (returns
200 even if the membership was already removed). A DELETE against the
implicit default-workspace membership returns 200 but is a no-op and the
membership persists; deleting an explicit default-workspace row reverts
to the implicit `workspace_user` membership. Archived workspaces return
400.

### Path parameters

- `service_account_id: string`

  ID of the service account.

- `workspace_id: string`

  ID of the workspace.

### Headers

- `"anthropic-version": optional string`

  The version of the Claude API you want to use.

  Read more about versioning and our version history [here](https://platform.claude.com/docs/en/api/versioning?sdk=http).

### Returns

- `type: "service_account_workspace_member_deleted"`

  default: service_account_workspace_member_deleted

- `service_account_id: string`

  Tagged service account ID (`svac_...`) named in the delete request. Removal is idempotent; see the endpoint description for the implicit-membership no-op.

- `workspace_id: string`

  Tagged workspace ID (`wrkspc_...`) named in the delete request.

### Errors

Any method can also return the general [HTTP errors](https://platform.claude.com/docs/en/api/errors?sdk=http).

Each code below is the value of `error.details.error_code` in the response body.

- `sandbox_egress_restricted` (HTTP status 403)

  The request came from a Claude sandbox with restricted network access, which is not allowed to make this request. Send it from outside the sandbox, or from a sandbox with unrestricted network access.

### Example

```bash
curl https://api.anthropic.com/v1/organizations/service_accounts/$SERVICE_ACCOUNT_ID/workspaces/$WORKSPACE_ID \
    -X DELETE \
    -H 'anthropic-version: 2026-10-21' \
    -H "Authorization: Bearer $ANTHROPIC_API_KEY"
```

#### Response (200)

```json
{
  "service_account_id": "service_account_id",
  "type": "service_account_workspace_member_deleted",
  "workspace_id": "workspace_id"
}
```

## Domain types

### Workspace Remove Response

- `WorkspaceRemoveResponse object`

  - `type: "service_account_workspace_member_deleted"`

    default: service_account_workspace_member_deleted

  - `service_account_id: string`

    Tagged service account ID (`svac_...`) named in the delete request. Removal is idempotent; see the endpoint description for the implicit-membership no-op.

  - `workspace_id: string`

    Tagged workspace ID (`wrkspc_...`) named in the delete request.