---
title: Workspaces
url: https://platform.claude.com/docs/en/api/organization/workspaces
---

# Workspaces

## List Workspaces

**GET** `/v1/organizations/workspaces`

List Workspaces

### Query parameters

- `after_id: optional string`

  ID of the object to use as a cursor for pagination. When provided, returns the page of results immediately after this object.

- `before_id: optional string`

  ID of the object to use as a cursor for pagination. When provided, returns the page of results immediately before this object.

- `"ids[]": optional array of string`

  Only the Workspaces with these IDs, at most 100. `include_archived` and `include_default` still apply, and IDs of Workspaces the caller can't list are left out.

- `include_archived: optional boolean`

  Whether to include Workspaces that have been archived in the response

  default: false

- `include_default: optional boolean`

  Whether to include the organization's default Workspace in the response

  default: false

- `limit: optional number`

  Number of items to return per page.

  Defaults to `20`. Ranges from `1` to `1000`.

  default: 20, minimum: 1, maximum: 1000

- `"user_profile_ids[]": optional array of string`

  Only the Workspaces with one of these user profiles (`uprof_...`) attached. At most 10 IDs. `before_id` isn't accepted with this filter; page forward with `after_id`.

  maxItems: 10

### Headers

- `"anthropic-version": optional string`

  The version of the Claude API you want to use.

  Read more about versioning and our version history [here](https://platform.claude.com/docs/en/api/versioning?sdk=http).

### Returns

- `data: array of Workspace`

  - `type: "workspace"`

    Object type.

    For Workspaces, this is always `"workspace"`.

    default: workspace

  - `id: string`

    ID of the Workspace.

  - `archived_at: string or null`

    RFC 3339 datetime string indicating when the Workspace was archived, or `null` if the Workspace is not archived.

    format: date-time

  - `compartment_id: string`

    Identifier for this Workspace's encryption compartment. When you configure an
    AWS KMS customer-managed encryption key (CMEK) that isn't bound to a user
    profile, reference this value in your KMS key-policy condition so the key is
    scoped to this compartment. On GCP and Azure, Anthropic enforces the compartment
    binding automatically; you do not need to reference this value in your key
    configuration. See the CMEK integration guide for the required key
    configuration; unless your organization is on Claude Platform on AWS, it
    includes a separate value used during key validation. On Claude Platform on AWS
    there is no separate validation value: your organization's own key is validated
    against this Workspace's own value when it is attached, so if its key policy
    uses the compartment condition, add this value to it before attaching the key.

  - `created_at: string`

    RFC 3339 datetime string indicating when the Workspace was created.

    format: date-time

  - `data_residency: DataResidency`

    Data residency configuration.

    - `allowed_inference_geos: array of AllowedInferenceGeo or "unrestricted"`

      Permitted inference geo values. 'unrestricted' means all geos are allowed.

      - `Geos = array of AllowedInferenceGeo`

        - `"global"`

        - `"us"`

      - `"unrestricted"`

    - `default_inference_geo: "global" or "us"`

      Default inference geo applied when requests omit the parameter.

      - `"global"`

      - `"us"`

    - `workspace_geo: "us"`

      Geographic region for workspace data storage. Immutable after creation.

  - `display_color: string`

    Hex color code representing the Workspace in the Anthropic Console.

  - `external_key_id: string or null`

    ID of the customer-managed encryption key (CMEK) configuration to use for this
    Workspace. Setting this field requires CMEK to be enabled for your
    organization. When set, data stored for this Workspace is encrypted with the
    referenced key. Create key configurations with the External Keys API. On
    Claude Platform on AWS the value for an AWS KMS key is the key's ARN, and your
    organization's own key must be a single-Region key in the same Region as the
    Workspace. If that key is outside the Workspace's AWS account, it can be attached
    only by updating an active Workspace. On that platform the key is validated
    against this Workspace when it is attached, so a key-policy problem is reported
    as an error on this request. This field is write-once: once a key is attached to
    a Workspace it cannot be detached or replaced. To rotate key material, rotate
    the underlying key on your cloud KMS; the `external_key_id` stays the same.

  - `name: string`

    Name of the Workspace.

  - `tags: map[string]`

    User-defined tags as string key-value pairs. Keys may not begin with `anthropic`.

  - `user_profile_id: string or null`

    ID of the user profile attached to the Workspace, or null if it has none. Every inference request through a Workspace that has a user profile must name that profile.

- `first_id: string or null`

  First ID in the `data` list. Can be used as the `before_id` for the previous page.

- `has_more: boolean`

  Indicates if there are more results in the requested page direction.

- `last_id: string or null`

  Last ID in the `data` list. Can be used as the `after_id` for the next page.

### Example

```bash
curl https://api.anthropic.com/v1/organizations/workspaces \
    -H 'anthropic-version: 2026-10-21' \
    -H "Authorization: Bearer $ANTHROPIC_API_KEY"
```

#### Response (200)

```json
{
  "data": [
    {
      "id": "wrkspc_01AbCdEfGhJkLmNpQrStUvWx",
      "archived_at": "2024-11-01T23:59:27.427722Z",
      "compartment_id": "f8a7b6c5-4d3e-4f1a-8b9c-0d1e2f3a4b5c",
      "created_at": "2024-10-30T23:58:27.427722Z",
      "data_residency": {
        "allowed_inference_geos": "unrestricted",
        "default_inference_geo": "global",
        "workspace_geo": "us"
      },
      "display_color": "#6C5BB9",
      "external_key_id": "ekey_01SDCCSbTxrXDpWc1phhtcfK",
      "name": "Workspace Name",
      "tags": {
        "env": "prod",
        "team": "platform"
      },
      "type": "workspace",
      "user_profile_id": "uprof_01SDCCSbTxrXDpWc1phhtcfK"
    }
  ],
  "first_id": "first_id",
  "has_more": true,
  "last_id": "last_id"
}
```

### Example (Claude Platform on AWS)

```bash
curl https://aws-external-anthropic.$AWS_REGION.api.aws/v1/organizations/workspaces \
    -H 'anthropic-version: 2026-10-21' \
    --aws-sigv4 "aws:amz:$AWS_REGION:aws-external-anthropic" \
    --user "$AWS_ACCESS_KEY_ID:$AWS_SECRET_ACCESS_KEY" \
    -H "x-amz-security-token: $AWS_SESSION_TOKEN" \
    -H "anthropic-workspace-id: $ANTHROPIC_AWS_WORKSPACE_ID"
```

### Example (Google Cloud, Anthropic managed)

```bash
curl https://claude.googleapis.com/v1/projects/$ANTHROPIC_GOOGLE_CLOUD_PROJECT/locations/global/claudeOrganization/invoke/v1/organizations/workspaces \
    -H 'anthropic-version: 2026-10-21' \
    -H "Authorization: Bearer $(gcloud auth application-default print-access-token)"
```

## Create Workspace

**POST** `/v1/organizations/workspaces`

Create Workspace

### Headers

- `"anthropic-version": optional string`

  The version of the Claude API you want to use.

  Read more about versioning and our version history [here](https://platform.claude.com/docs/en/api/versioning?sdk=http).

### Body parameters

- `name: string`

  Name of the Workspace.

  minLength: 1, maxLength: 255

- `data_residency: optional DataResidencyCreateConfig or null`

  Data residency configuration for the workspace. If omitted, defaults to `workspace_geo: "us"`, `allowed_inference_geos: "unrestricted"`, and `default_inference_geo: "global"`.

  - `allowed_inference_geos: optional array of AllowedInferenceGeo or "unrestricted" or null`

    Permitted inference geo values. Defaults to 'unrestricted' if omitted, which allows all geos. Use the string 'unrestricted' to allow all geos, or a list of specific geos.

    - `Geos = array of AllowedInferenceGeo`

      - `"global"`

      - `"us"`

    - `"unrestricted"`

  - `default_inference_geo: optional "global" or "us" or null`

    Default inference geo applied when requests omit the parameter. Defaults to 'global' if omitted. Must be a member of `allowed_inference_geos` unless `allowed_inference_geos` is `"unrestricted"`.

    - `"global"`

    - `"us"`

  - `workspace_geo: optional "us" or null`

    Geographic region for workspace data storage. Immutable after creation. Defaults to 'us' if omitted.

- `display_color: optional string or null`

  Hex color code representing the Workspace in the Anthropic Console.

  maxLength: 7, pattern: ^#[0-9A-Fa-f]{6}$

- `external_key_id: optional string or null`

  ID of the customer-managed encryption key (CMEK) configuration to use for this
  Workspace. Setting this field requires CMEK to be enabled for your
  organization. When set, data stored for this Workspace is encrypted with the
  referenced key. Create key configurations with the External Keys API. On
  Claude Platform on AWS the value for an AWS KMS key is the key's ARN, and your
  organization's own key must be a single-Region key in the same Region as the
  Workspace. If that key is outside the Workspace's AWS account, it can be attached
  only by updating an active Workspace. On that platform the key is validated
  against this Workspace when it is attached, so a key-policy problem is reported
  as an error on this request. This field is write-once: once a key is attached to
  a Workspace it cannot be detached or replaced. To rotate key material, rotate
  the underlying key on your cloud KMS; the `external_key_id` stays the same.

- `tags: optional map[string] or null`

  User-defined tags as string key-value pairs. Keys may not begin with `anthropic`.

- `user_profile_id: optional string or null`

  ID of a user profile to attach to the Workspace. Every inference request through the Workspace must then name this user profile; the API rejects a request that names none or a different one. The user profile can't be replaced or removed later, and it can't be deleted until every Workspace that has it is archived.

### Returns

- `Workspace object`

  - `type: "workspace"`

    Object type.

    For Workspaces, this is always `"workspace"`.

    default: workspace

  - `id: string`

    ID of the Workspace.

  - `archived_at: string or null`

    RFC 3339 datetime string indicating when the Workspace was archived, or `null` if the Workspace is not archived.

    format: date-time

  - `compartment_id: string`

    Identifier for this Workspace's encryption compartment. When you configure an
    AWS KMS customer-managed encryption key (CMEK) that isn't bound to a user
    profile, reference this value in your KMS key-policy condition so the key is
    scoped to this compartment. On GCP and Azure, Anthropic enforces the compartment
    binding automatically; you do not need to reference this value in your key
    configuration. See the CMEK integration guide for the required key
    configuration; unless your organization is on Claude Platform on AWS, it
    includes a separate value used during key validation. On Claude Platform on AWS
    there is no separate validation value: your organization's own key is validated
    against this Workspace's own value when it is attached, so if its key policy
    uses the compartment condition, add this value to it before attaching the key.

  - `created_at: string`

    RFC 3339 datetime string indicating when the Workspace was created.

    format: date-time

  - `data_residency: DataResidency`

    Data residency configuration.

    - `allowed_inference_geos: array of AllowedInferenceGeo or "unrestricted"`

      Permitted inference geo values. 'unrestricted' means all geos are allowed.

      - `Geos = array of AllowedInferenceGeo`

        - `"global"`

        - `"us"`

      - `"unrestricted"`

    - `default_inference_geo: "global" or "us"`

      Default inference geo applied when requests omit the parameter.

      - `"global"`

      - `"us"`

    - `workspace_geo: "us"`

      Geographic region for workspace data storage. Immutable after creation.

  - `display_color: string`

    Hex color code representing the Workspace in the Anthropic Console.

  - `external_key_id: string or null`

    ID of the customer-managed encryption key (CMEK) configuration to use for this
    Workspace. Setting this field requires CMEK to be enabled for your
    organization. When set, data stored for this Workspace is encrypted with the
    referenced key. Create key configurations with the External Keys API. On
    Claude Platform on AWS the value for an AWS KMS key is the key's ARN, and your
    organization's own key must be a single-Region key in the same Region as the
    Workspace. If that key is outside the Workspace's AWS account, it can be attached
    only by updating an active Workspace. On that platform the key is validated
    against this Workspace when it is attached, so a key-policy problem is reported
    as an error on this request. This field is write-once: once a key is attached to
    a Workspace it cannot be detached or replaced. To rotate key material, rotate
    the underlying key on your cloud KMS; the `external_key_id` stays the same.

  - `name: string`

    Name of the Workspace.

  - `tags: map[string]`

    User-defined tags as string key-value pairs. Keys may not begin with `anthropic`.

  - `user_profile_id: string or null`

    ID of the user profile attached to the Workspace, or null if it has none. Every inference request through a Workspace that has a user profile must name that profile.

### Errors

Any method can also return the general [HTTP errors](https://platform.claude.com/docs/en/api/errors?sdk=http).

Each code below is the value of `error.details.error_code` in the response body.

- `access_transparency_required` (HTTP status 400)

  The request needs Access Transparency, which is off, and can't turn it on. The error's `message` says what to do next.

- `external_key_validation_failed` (HTTP status 400)

  The External Key failed Anthropic's validation, so the request was refused. The message gives the reason, if there is one.

- `external_key_validation_timed_out` (HTTP status 400)

  Anthropic's validation of the External Key did not finish in time, so the request was refused. Wait a moment, then send the request again.

- `key_profile_mismatch` (HTTP status 400)

  After this request, the External Key and the Workspace would not have the same user profile. A key and its Workspace must have the same user profile, or both have none.

- `user_profile_not_found` (HTTP status 400)

  The request depends on a user profile that does not exist in the organization or is no longer active. The request either names this user profile by ID, or names a resource, such as an External Key, that is bound to it.

- `workspace_policy_violation` (HTTP status 400)

  The request breaks the organization's Workspace Policy. The message says which rule it broke; an organization admin can see and change the policy in the Console.

- `sandbox_egress_restricted` (HTTP status 403)

  The request came from a Claude sandbox with restricted network access, which is not allowed to make this request. Send it from outside the sandbox, or from a sandbox with unrestricted network access.

- `external_key_changed` (HTTP status 409)

  The external key changed while the request was validating it. Send the request again.

- `workspace_created_incomplete` (HTTP status 503)

  The Workspace was created, but some of what the request asked for did not take effect, or may not have. Don't send the create again. The error's `message` says what to do with the Workspace at `workspace_id`.

### Example

```bash
curl https://api.anthropic.com/v1/organizations/workspaces \
    -H 'Content-Type: application/json' \
    -H 'anthropic-version: 2026-10-21' \
    -H "Authorization: Bearer $ANTHROPIC_API_KEY" \
    -d '{
          "name": "Workspace Name",
          "display_color": "#6C5BB9",
          "external_key_id": "ekey_01SDCCSbTxrXDpWc1phhtcfK",
          "tags": {
            "env": "prod",
            "team": "platform"
          },
          "user_profile_id": "uprof_01SDCCSbTxrXDpWc1phhtcfK"
        }'
```

#### Response (200)

```json
{
  "id": "wrkspc_01AbCdEfGhJkLmNpQrStUvWx",
  "archived_at": "2024-11-01T23:59:27.427722Z",
  "compartment_id": "f8a7b6c5-4d3e-4f1a-8b9c-0d1e2f3a4b5c",
  "created_at": "2024-10-30T23:58:27.427722Z",
  "data_residency": {
    "allowed_inference_geos": "unrestricted",
    "default_inference_geo": "global",
    "workspace_geo": "us"
  },
  "display_color": "#6C5BB9",
  "external_key_id": "ekey_01SDCCSbTxrXDpWc1phhtcfK",
  "name": "Workspace Name",
  "tags": {
    "env": "prod",
    "team": "platform"
  },
  "type": "workspace",
  "user_profile_id": "uprof_01SDCCSbTxrXDpWc1phhtcfK"
}
```

### Example (Claude Platform on AWS)

```bash
curl https://aws-external-anthropic.$AWS_REGION.api.aws/v1/organizations/workspaces \
    -H 'Content-Type: application/json' \
    -H 'anthropic-version: 2026-10-21' \
    --aws-sigv4 "aws:amz:$AWS_REGION:aws-external-anthropic" \
    --user "$AWS_ACCESS_KEY_ID:$AWS_SECRET_ACCESS_KEY" \
    -H "x-amz-security-token: $AWS_SESSION_TOKEN" \
    -H "anthropic-workspace-id: $ANTHROPIC_AWS_WORKSPACE_ID" \
    -d '{
          "name": "Workspace Name",
          "display_color": "#6C5BB9",
          "external_key_id": "ekey_01SDCCSbTxrXDpWc1phhtcfK",
          "tags": {
            "env": "prod",
            "team": "platform"
          },
          "user_profile_id": "uprof_01SDCCSbTxrXDpWc1phhtcfK"
        }'
```

### Example (Google Cloud, Anthropic managed)

```bash
curl https://claude.googleapis.com/v1/projects/$ANTHROPIC_GOOGLE_CLOUD_PROJECT/locations/global/claudeOrganization/invoke/v1/organizations/workspaces \
    -H 'Content-Type: application/json' \
    -H 'anthropic-version: 2026-10-21' \
    -H "Authorization: Bearer $(gcloud auth application-default print-access-token)" \
    -d '{
          "name": "Workspace Name",
          "display_color": "#6C5BB9",
          "external_key_id": "ekey_01SDCCSbTxrXDpWc1phhtcfK",
          "tags": {
            "env": "prod",
            "team": "platform"
          },
          "user_profile_id": "uprof_01SDCCSbTxrXDpWc1phhtcfK"
        }'
```

## Get Workspace

**GET** `/v1/organizations/workspaces/{workspace_id}`

Get Workspace

### Path parameters

- `workspace_id: string`

  ID of the Workspace.

### Headers

- `"anthropic-version": optional string`

  The version of the Claude API you want to use.

  Read more about versioning and our version history [here](https://platform.claude.com/docs/en/api/versioning?sdk=http).

### Returns

- `Workspace object`

  - `type: "workspace"`

    Object type.

    For Workspaces, this is always `"workspace"`.

    default: workspace

  - `id: string`

    ID of the Workspace.

  - `archived_at: string or null`

    RFC 3339 datetime string indicating when the Workspace was archived, or `null` if the Workspace is not archived.

    format: date-time

  - `compartment_id: string`

    Identifier for this Workspace's encryption compartment. When you configure an
    AWS KMS customer-managed encryption key (CMEK) that isn't bound to a user
    profile, reference this value in your KMS key-policy condition so the key is
    scoped to this compartment. On GCP and Azure, Anthropic enforces the compartment
    binding automatically; you do not need to reference this value in your key
    configuration. See the CMEK integration guide for the required key
    configuration; unless your organization is on Claude Platform on AWS, it
    includes a separate value used during key validation. On Claude Platform on AWS
    there is no separate validation value: your organization's own key is validated
    against this Workspace's own value when it is attached, so if its key policy
    uses the compartment condition, add this value to it before attaching the key.

  - `created_at: string`

    RFC 3339 datetime string indicating when the Workspace was created.

    format: date-time

  - `data_residency: DataResidency`

    Data residency configuration.

    - `allowed_inference_geos: array of AllowedInferenceGeo or "unrestricted"`

      Permitted inference geo values. 'unrestricted' means all geos are allowed.

      - `Geos = array of AllowedInferenceGeo`

        - `"global"`

        - `"us"`

      - `"unrestricted"`

    - `default_inference_geo: "global" or "us"`

      Default inference geo applied when requests omit the parameter.

      - `"global"`

      - `"us"`

    - `workspace_geo: "us"`

      Geographic region for workspace data storage. Immutable after creation.

  - `display_color: string`

    Hex color code representing the Workspace in the Anthropic Console.

  - `external_key_id: string or null`

    ID of the customer-managed encryption key (CMEK) configuration to use for this
    Workspace. Setting this field requires CMEK to be enabled for your
    organization. When set, data stored for this Workspace is encrypted with the
    referenced key. Create key configurations with the External Keys API. On
    Claude Platform on AWS the value for an AWS KMS key is the key's ARN, and your
    organization's own key must be a single-Region key in the same Region as the
    Workspace. If that key is outside the Workspace's AWS account, it can be attached
    only by updating an active Workspace. On that platform the key is validated
    against this Workspace when it is attached, so a key-policy problem is reported
    as an error on this request. This field is write-once: once a key is attached to
    a Workspace it cannot be detached or replaced. To rotate key material, rotate
    the underlying key on your cloud KMS; the `external_key_id` stays the same.

  - `name: string`

    Name of the Workspace.

  - `tags: map[string]`

    User-defined tags as string key-value pairs. Keys may not begin with `anthropic`.

  - `user_profile_id: string or null`

    ID of the user profile attached to the Workspace, or null if it has none. Every inference request through a Workspace that has a user profile must name that profile.

### Example

```bash
curl https://api.anthropic.com/v1/organizations/workspaces/$WORKSPACE_ID \
    -H 'anthropic-version: 2026-10-21' \
    -H "Authorization: Bearer $ANTHROPIC_API_KEY"
```

#### Response (200)

```json
{
  "id": "wrkspc_01AbCdEfGhJkLmNpQrStUvWx",
  "archived_at": "2024-11-01T23:59:27.427722Z",
  "compartment_id": "f8a7b6c5-4d3e-4f1a-8b9c-0d1e2f3a4b5c",
  "created_at": "2024-10-30T23:58:27.427722Z",
  "data_residency": {
    "allowed_inference_geos": "unrestricted",
    "default_inference_geo": "global",
    "workspace_geo": "us"
  },
  "display_color": "#6C5BB9",
  "external_key_id": "ekey_01SDCCSbTxrXDpWc1phhtcfK",
  "name": "Workspace Name",
  "tags": {
    "env": "prod",
    "team": "platform"
  },
  "type": "workspace",
  "user_profile_id": "uprof_01SDCCSbTxrXDpWc1phhtcfK"
}
```

### Example (Claude Platform on AWS)

```bash
curl https://aws-external-anthropic.$AWS_REGION.api.aws/v1/organizations/workspaces/$WORKSPACE_ID \
    -H 'anthropic-version: 2026-10-21' \
    --aws-sigv4 "aws:amz:$AWS_REGION:aws-external-anthropic" \
    --user "$AWS_ACCESS_KEY_ID:$AWS_SECRET_ACCESS_KEY" \
    -H "x-amz-security-token: $AWS_SESSION_TOKEN" \
    -H "anthropic-workspace-id: $ANTHROPIC_AWS_WORKSPACE_ID"
```

### Example (Google Cloud, Anthropic managed)

```bash
curl https://claude.googleapis.com/v1/projects/$ANTHROPIC_GOOGLE_CLOUD_PROJECT/locations/global/claudeOrganization/invoke/v1/organizations/workspaces/$WORKSPACE_ID \
    -H 'anthropic-version: 2026-10-21' \
    -H "Authorization: Bearer $(gcloud auth application-default print-access-token)"
```

## Update Workspace

**POST** `/v1/organizations/workspaces/{workspace_id}`

Update Workspace

### Path parameters

- `workspace_id: string`

### Headers

- `"anthropic-version": optional string`

  The version of the Claude API you want to use.

  Read more about versioning and our version history [here](https://platform.claude.com/docs/en/api/versioning?sdk=http).

### Body parameters

- `data_residency: optional DataResidencyUpdateConfig or null`

  Data residency configuration for the workspace.

  - `allowed_inference_geos: optional array of AllowedInferenceGeo or "unrestricted" or null`

    Permitted inference geo values. Use 'unrestricted' to allow all geos, or a list of specific geos.

    - `Geos = array of AllowedInferenceGeo`

      - `"global"`

      - `"us"`

    - `"unrestricted"`

  - `default_inference_geo: optional "global" or "us" or null`

    Default inference geo applied when requests omit the parameter. Must be a member of `allowed_inference_geos` unless `allowed_inference_geos` is `"unrestricted"`.

    - `"global"`

    - `"us"`

- `display_color: optional string`

  Hex color code representing the Workspace in the Anthropic Console.

  maxLength: 7, pattern: ^#[0-9A-Fa-f]{6}$

- `external_key_id: optional string`

  ID of the customer-managed encryption key (CMEK) configuration to use for this
  Workspace. Setting this field requires CMEK to be enabled for your
  organization. When set, data stored for this Workspace is encrypted with the
  referenced key. Create key configurations with the External Keys API. On
  Claude Platform on AWS the value for an AWS KMS key is the key's ARN, and your
  organization's own key must be a single-Region key in the same Region as the
  Workspace. If that key is outside the Workspace's AWS account, it can be attached
  only by updating an active Workspace. On that platform the key is validated
  against this Workspace when it is attached, so a key-policy problem is reported
  as an error on this request. This field is write-once: once a key is attached to
  a Workspace it cannot be detached or replaced. To rotate key material, rotate
  the underlying key on your cloud KMS; the `external_key_id` stays the same.

- `name: optional string`

  Name of the Workspace.

  minLength: 1, maxLength: 255

- `tags: optional map[string] or null`

  User-defined tags as string key-value pairs. Keys may not begin with `anthropic`.

- `user_profile_id: optional string`

  ID of a user profile to attach to the Workspace. Every inference request through the Workspace must then name this user profile; the API rejects a request that names none or a different one. Once set, it can't be replaced or removed (sending the same ID again changes nothing), and the user profile can't be deleted until every Workspace that has it is archived. It can't be set on a Workspace whose External Key isn't bound to this user profile. The default Workspace can't have a user profile.

### Returns

- `Workspace object`

  - `type: "workspace"`

    Object type.

    For Workspaces, this is always `"workspace"`.

    default: workspace

  - `id: string`

    ID of the Workspace.

  - `archived_at: string or null`

    RFC 3339 datetime string indicating when the Workspace was archived, or `null` if the Workspace is not archived.

    format: date-time

  - `compartment_id: string`

    Identifier for this Workspace's encryption compartment. When you configure an
    AWS KMS customer-managed encryption key (CMEK) that isn't bound to a user
    profile, reference this value in your KMS key-policy condition so the key is
    scoped to this compartment. On GCP and Azure, Anthropic enforces the compartment
    binding automatically; you do not need to reference this value in your key
    configuration. See the CMEK integration guide for the required key
    configuration; unless your organization is on Claude Platform on AWS, it
    includes a separate value used during key validation. On Claude Platform on AWS
    there is no separate validation value: your organization's own key is validated
    against this Workspace's own value when it is attached, so if its key policy
    uses the compartment condition, add this value to it before attaching the key.

  - `created_at: string`

    RFC 3339 datetime string indicating when the Workspace was created.

    format: date-time

  - `data_residency: DataResidency`

    Data residency configuration.

    - `allowed_inference_geos: array of AllowedInferenceGeo or "unrestricted"`

      Permitted inference geo values. 'unrestricted' means all geos are allowed.

      - `Geos = array of AllowedInferenceGeo`

        - `"global"`

        - `"us"`

      - `"unrestricted"`

    - `default_inference_geo: "global" or "us"`

      Default inference geo applied when requests omit the parameter.

      - `"global"`

      - `"us"`

    - `workspace_geo: "us"`

      Geographic region for workspace data storage. Immutable after creation.

  - `display_color: string`

    Hex color code representing the Workspace in the Anthropic Console.

  - `external_key_id: string or null`

    ID of the customer-managed encryption key (CMEK) configuration to use for this
    Workspace. Setting this field requires CMEK to be enabled for your
    organization. When set, data stored for this Workspace is encrypted with the
    referenced key. Create key configurations with the External Keys API. On
    Claude Platform on AWS the value for an AWS KMS key is the key's ARN, and your
    organization's own key must be a single-Region key in the same Region as the
    Workspace. If that key is outside the Workspace's AWS account, it can be attached
    only by updating an active Workspace. On that platform the key is validated
    against this Workspace when it is attached, so a key-policy problem is reported
    as an error on this request. This field is write-once: once a key is attached to
    a Workspace it cannot be detached or replaced. To rotate key material, rotate
    the underlying key on your cloud KMS; the `external_key_id` stays the same.

  - `name: string`

    Name of the Workspace.

  - `tags: map[string]`

    User-defined tags as string key-value pairs. Keys may not begin with `anthropic`.

  - `user_profile_id: string or null`

    ID of the user profile attached to the Workspace, or null if it has none. Every inference request through a Workspace that has a user profile must name that profile.

### Errors

Any method can also return the general [HTTP errors](https://platform.claude.com/docs/en/api/errors?sdk=http).

Each code below is the value of `error.details.error_code` in the response body.

- `access_transparency_required` (HTTP status 400)

  The request needs Access Transparency, which is off, and can't turn it on. The error's `message` says what to do next.

- `baa_confirmation_required` (HTTP status 400)

  The organization has a Business Associate Agreement (BAA), which does not cover Enterprise Frontier Safeguards, so the request changed nothing. Make the change in the Claude Console and confirm that no protected health information (PHI) will be sent to the Workspace.

- `external_key_validation_failed` (HTTP status 400)

  The External Key failed Anthropic's validation, so the request was refused. The message gives the reason, if there is one.

- `external_key_validation_timed_out` (HTTP status 400)

  Anthropic's validation of the External Key did not finish in time, so the request was refused. Wait a moment, then send the request again.

- `key_profile_mismatch` (HTTP status 400)

  After this request, the External Key and the Workspace would not have the same user profile. A key and its Workspace must have the same user profile, or both have none.

- `storage_profile_mismatch` (HTTP status 400)

  The Workspace's storage and its user profile don't match: the Workspace and its storage must have the same user profile, or both have none.

- `user_profile_cleared` (HTTP status 400)

  An earlier delete of a user profile removed it from the Workspace, and a user profile can't be attached to that Workspace again. Create a new Workspace for the user profile.

- `user_profile_not_found` (HTTP status 400)

  The request depends on a user profile that does not exist in the organization or is no longer active. The request either names this user profile by ID, or names a resource, such as an External Key, that is bound to it.

- `workspace_policy_violation` (HTTP status 400)

  The request breaks the organization's Workspace Policy. The message says which rule it broke; an organization admin can see and change the policy in the Console.

- `sandbox_egress_restricted` (HTTP status 403)

  The request came from a Claude sandbox with restricted network access, which is not allowed to make this request. Send it from outside the sandbox, or from a sandbox with unrestricted network access.

- `external_key_changed` (HTTP status 409)

  The external key changed while the request was validating it. Send the request again.

- `change_outcome_unknown` (HTTP status 503)

  Some of the request's changes may have been saved and others not. Send the same request again to finish it; changes already saved aren't repeated.

### Example

```bash
curl https://api.anthropic.com/v1/organizations/workspaces/$WORKSPACE_ID \
    -H 'Content-Type: application/json' \
    -H 'anthropic-version: 2026-10-21' \
    -H "Authorization: Bearer $ANTHROPIC_API_KEY" \
    -d '{
          "display_color": "#6C5BB9",
          "external_key_id": "ekey_01SDCCSbTxrXDpWc1phhtcfK",
          "name": "Workspace Name",
          "tags": {
            "env": "prod",
            "team": "platform"
          },
          "user_profile_id": "uprof_01SDCCSbTxrXDpWc1phhtcfK"
        }'
```

#### Response (200)

```json
{
  "id": "wrkspc_01AbCdEfGhJkLmNpQrStUvWx",
  "archived_at": "2024-11-01T23:59:27.427722Z",
  "compartment_id": "f8a7b6c5-4d3e-4f1a-8b9c-0d1e2f3a4b5c",
  "created_at": "2024-10-30T23:58:27.427722Z",
  "data_residency": {
    "allowed_inference_geos": "unrestricted",
    "default_inference_geo": "global",
    "workspace_geo": "us"
  },
  "display_color": "#6C5BB9",
  "external_key_id": "ekey_01SDCCSbTxrXDpWc1phhtcfK",
  "name": "Workspace Name",
  "tags": {
    "env": "prod",
    "team": "platform"
  },
  "type": "workspace",
  "user_profile_id": "uprof_01SDCCSbTxrXDpWc1phhtcfK"
}
```

### Example (Claude Platform on AWS)

```bash
curl https://aws-external-anthropic.$AWS_REGION.api.aws/v1/organizations/workspaces/$WORKSPACE_ID \
    -H 'Content-Type: application/json' \
    -H 'anthropic-version: 2026-10-21' \
    --aws-sigv4 "aws:amz:$AWS_REGION:aws-external-anthropic" \
    --user "$AWS_ACCESS_KEY_ID:$AWS_SECRET_ACCESS_KEY" \
    -H "x-amz-security-token: $AWS_SESSION_TOKEN" \
    -H "anthropic-workspace-id: $ANTHROPIC_AWS_WORKSPACE_ID" \
    -d '{
          "display_color": "#6C5BB9",
          "external_key_id": "ekey_01SDCCSbTxrXDpWc1phhtcfK",
          "name": "Workspace Name",
          "tags": {
            "env": "prod",
            "team": "platform"
          },
          "user_profile_id": "uprof_01SDCCSbTxrXDpWc1phhtcfK"
        }'
```

### Example (Google Cloud, Anthropic managed)

```bash
curl https://claude.googleapis.com/v1/projects/$ANTHROPIC_GOOGLE_CLOUD_PROJECT/locations/global/claudeOrganization/invoke/v1/organizations/workspaces/$WORKSPACE_ID \
    -H 'Content-Type: application/json' \
    -H 'anthropic-version: 2026-10-21' \
    -H "Authorization: Bearer $(gcloud auth application-default print-access-token)" \
    -d '{
          "display_color": "#6C5BB9",
          "external_key_id": "ekey_01SDCCSbTxrXDpWc1phhtcfK",
          "name": "Workspace Name",
          "tags": {
            "env": "prod",
            "team": "platform"
          },
          "user_profile_id": "uprof_01SDCCSbTxrXDpWc1phhtcfK"
        }'
```

## Archive Workspace

**POST** `/v1/organizations/workspaces/{workspace_id}/archive`

Archive Workspace

### Path parameters

- `workspace_id: string`

### Headers

- `"anthropic-version": optional string`

  The version of the Claude API you want to use.

  Read more about versioning and our version history [here](https://platform.claude.com/docs/en/api/versioning?sdk=http).

### Returns

- `Workspace object`

  - `type: "workspace"`

    Object type.

    For Workspaces, this is always `"workspace"`.

    default: workspace

  - `id: string`

    ID of the Workspace.

  - `archived_at: string or null`

    RFC 3339 datetime string indicating when the Workspace was archived, or `null` if the Workspace is not archived.

    format: date-time

  - `compartment_id: string`

    Identifier for this Workspace's encryption compartment. When you configure an
    AWS KMS customer-managed encryption key (CMEK) that isn't bound to a user
    profile, reference this value in your KMS key-policy condition so the key is
    scoped to this compartment. On GCP and Azure, Anthropic enforces the compartment
    binding automatically; you do not need to reference this value in your key
    configuration. See the CMEK integration guide for the required key
    configuration; unless your organization is on Claude Platform on AWS, it
    includes a separate value used during key validation. On Claude Platform on AWS
    there is no separate validation value: your organization's own key is validated
    against this Workspace's own value when it is attached, so if its key policy
    uses the compartment condition, add this value to it before attaching the key.

  - `created_at: string`

    RFC 3339 datetime string indicating when the Workspace was created.

    format: date-time

  - `data_residency: DataResidency`

    Data residency configuration.

    - `allowed_inference_geos: array of AllowedInferenceGeo or "unrestricted"`

      Permitted inference geo values. 'unrestricted' means all geos are allowed.

      - `Geos = array of AllowedInferenceGeo`

        - `"global"`

        - `"us"`

      - `"unrestricted"`

    - `default_inference_geo: "global" or "us"`

      Default inference geo applied when requests omit the parameter.

      - `"global"`

      - `"us"`

    - `workspace_geo: "us"`

      Geographic region for workspace data storage. Immutable after creation.

  - `display_color: string`

    Hex color code representing the Workspace in the Anthropic Console.

  - `external_key_id: string or null`

    ID of the customer-managed encryption key (CMEK) configuration to use for this
    Workspace. Setting this field requires CMEK to be enabled for your
    organization. When set, data stored for this Workspace is encrypted with the
    referenced key. Create key configurations with the External Keys API. On
    Claude Platform on AWS the value for an AWS KMS key is the key's ARN, and your
    organization's own key must be a single-Region key in the same Region as the
    Workspace. If that key is outside the Workspace's AWS account, it can be attached
    only by updating an active Workspace. On that platform the key is validated
    against this Workspace when it is attached, so a key-policy problem is reported
    as an error on this request. This field is write-once: once a key is attached to
    a Workspace it cannot be detached or replaced. To rotate key material, rotate
    the underlying key on your cloud KMS; the `external_key_id` stays the same.

  - `name: string`

    Name of the Workspace.

  - `tags: map[string]`

    User-defined tags as string key-value pairs. Keys may not begin with `anthropic`.

  - `user_profile_id: string or null`

    ID of the user profile attached to the Workspace, or null if it has none. Every inference request through a Workspace that has a user profile must name that profile.

### Errors

Any method can also return the general [HTTP errors](https://platform.claude.com/docs/en/api/errors?sdk=http).

Each code below is the value of `error.details.error_code` in the response body.

- `sandbox_egress_restricted` (HTTP status 403)

  The request came from a Claude sandbox with restricted network access, which is not allowed to make this request. Send it from outside the sandbox, or from a sandbox with unrestricted network access.

- `storage_attached_during_archive` (HTTP status 409)

  The Workspace was archived, but External Storage was attached to it during the archive and is still attached. To detach it, archive the Workspace again as a caller with the `data-controls:external-storage:attach` permission.

### Example

```bash
curl https://api.anthropic.com/v1/organizations/workspaces/$WORKSPACE_ID/archive \
    -X POST \
    -H 'Content-Length: 0' \
    -H 'anthropic-version: 2026-10-21' \
    -H "Authorization: Bearer $ANTHROPIC_API_KEY"
```

#### Response (200)

```json
{
  "id": "wrkspc_01AbCdEfGhJkLmNpQrStUvWx",
  "archived_at": "2024-11-01T23:59:27.427722Z",
  "compartment_id": "f8a7b6c5-4d3e-4f1a-8b9c-0d1e2f3a4b5c",
  "created_at": "2024-10-30T23:58:27.427722Z",
  "data_residency": {
    "allowed_inference_geos": "unrestricted",
    "default_inference_geo": "global",
    "workspace_geo": "us"
  },
  "display_color": "#6C5BB9",
  "external_key_id": "ekey_01SDCCSbTxrXDpWc1phhtcfK",
  "name": "Workspace Name",
  "tags": {
    "env": "prod",
    "team": "platform"
  },
  "type": "workspace",
  "user_profile_id": "uprof_01SDCCSbTxrXDpWc1phhtcfK"
}
```

### Example (Claude Platform on AWS)

```bash
curl https://aws-external-anthropic.$AWS_REGION.api.aws/v1/organizations/workspaces/$WORKSPACE_ID/archive \
    -X POST \
    -H 'anthropic-version: 2026-10-21' \
    --aws-sigv4 "aws:amz:$AWS_REGION:aws-external-anthropic" \
    --user "$AWS_ACCESS_KEY_ID:$AWS_SECRET_ACCESS_KEY" \
    -H "x-amz-security-token: $AWS_SESSION_TOKEN" \
    -H "anthropic-workspace-id: $ANTHROPIC_AWS_WORKSPACE_ID"
```

### Example (Google Cloud, Anthropic managed)

```bash
curl https://claude.googleapis.com/v1/projects/$ANTHROPIC_GOOGLE_CLOUD_PROJECT/locations/global/claudeOrganization/invoke/v1/organizations/workspaces/$WORKSPACE_ID/archive \
    -X POST \
    -H 'Content-Length: 0' \
    -H 'anthropic-version: 2026-10-21' \
    -H "Authorization: Bearer $(gcloud auth application-default print-access-token)"
```

## Domain types

### Allowed Inference Geo

- `AllowedInferenceGeo = "global" or "us"`

  - `"global"`

  - `"us"`

### BAA Confirmation Required Error Details

- `BAAConfirmationRequiredErrorDetails object`

  - `error_code: "baa_confirmation_required"`

### Data Residency

- `DataResidency object`

  - `allowed_inference_geos: array of AllowedInferenceGeo or "unrestricted"`

    Permitted inference geo values. 'unrestricted' means all geos are allowed.

    - `Geos = array of AllowedInferenceGeo`

      - `"global"`

      - `"us"`

    - `"unrestricted"`

  - `default_inference_geo: "global" or "us"`

    Default inference geo applied when requests omit the parameter.

    - `"global"`

    - `"us"`

  - `workspace_geo: "us"`

    Geographic region for workspace data storage. Immutable after creation.

### Data Residency Create Config

- `DataResidencyCreateConfig object`

  - `allowed_inference_geos: optional array of AllowedInferenceGeo or "unrestricted" or null`

    Permitted inference geo values. Defaults to 'unrestricted' if omitted, which allows all geos. Use the string 'unrestricted' to allow all geos, or a list of specific geos.

    - `Geos = array of AllowedInferenceGeo`

      - `"global"`

      - `"us"`

    - `"unrestricted"`

  - `default_inference_geo: optional "global" or "us" or null`

    Default inference geo applied when requests omit the parameter. Defaults to 'global' if omitted. Must be a member of `allowed_inference_geos` unless `allowed_inference_geos` is `"unrestricted"`.

    - `"global"`

    - `"us"`

  - `workspace_geo: optional "us" or null`

    Geographic region for workspace data storage. Immutable after creation. Defaults to 'us' if omitted.

### Data Residency Update Config

- `DataResidencyUpdateConfig object`

  - `allowed_inference_geos: optional array of AllowedInferenceGeo or "unrestricted" or null`

    Permitted inference geo values. Use 'unrestricted' to allow all geos, or a list of specific geos.

    - `Geos = array of AllowedInferenceGeo`

      - `"global"`

      - `"us"`

    - `"unrestricted"`

  - `default_inference_geo: optional "global" or "us" or null`

    Default inference geo applied when requests omit the parameter. Must be a member of `allowed_inference_geos` unless `allowed_inference_geos` is `"unrestricted"`.

    - `"global"`

    - `"us"`

### Key Profile Mismatch Error Details

- `KeyProfileMismatchErrorDetails object`

  - `error_code: "key_profile_mismatch"`

### No Billing Workspace Role

- `NoBillingWorkspaceRole = "workspace_admin" or "workspace_developer" or "workspace_restricted_developer" or "workspace_user"`

  - `"workspace_admin"`

  - `"workspace_developer"`

  - `"workspace_restricted_developer"`

  - `"workspace_user"`

### Storage Attached During Archive Error Details

- `StorageAttachedDuringArchiveErrorDetails object`

  - `error_code: "storage_attached_during_archive"`

### Storage Profile Mismatch Error Details

- `StorageProfileMismatchErrorDetails object`

  - `error_code: "storage_profile_mismatch"`

  - `field: string`

    The storage setting that doesn't match the Workspace's user profile.

### User Profile Cleared Error Details

- `UserProfileClearedErrorDetails object`

  - `error_code: "user_profile_cleared"`

### Workspace

- `Workspace object`

  - `type: "workspace"`

    Object type.

    For Workspaces, this is always `"workspace"`.

    default: workspace

  - `id: string`

    ID of the Workspace.

  - `archived_at: string or null`

    RFC 3339 datetime string indicating when the Workspace was archived, or `null` if the Workspace is not archived.

    format: date-time

  - `compartment_id: string`

    Identifier for this Workspace's encryption compartment. When you configure an
    AWS KMS customer-managed encryption key (CMEK) that isn't bound to a user
    profile, reference this value in your KMS key-policy condition so the key is
    scoped to this compartment. On GCP and Azure, Anthropic enforces the compartment
    binding automatically; you do not need to reference this value in your key
    configuration. See the CMEK integration guide for the required key
    configuration; unless your organization is on Claude Platform on AWS, it
    includes a separate value used during key validation. On Claude Platform on AWS
    there is no separate validation value: your organization's own key is validated
    against this Workspace's own value when it is attached, so if its key policy
    uses the compartment condition, add this value to it before attaching the key.

  - `created_at: string`

    RFC 3339 datetime string indicating when the Workspace was created.

    format: date-time

  - `data_residency: DataResidency`

    Data residency configuration.

    - `allowed_inference_geos: array of AllowedInferenceGeo or "unrestricted"`

      Permitted inference geo values. 'unrestricted' means all geos are allowed.

      - `Geos = array of AllowedInferenceGeo`

        - `"global"`

        - `"us"`

      - `"unrestricted"`

    - `default_inference_geo: "global" or "us"`

      Default inference geo applied when requests omit the parameter.

      - `"global"`

      - `"us"`

    - `workspace_geo: "us"`

      Geographic region for workspace data storage. Immutable after creation.

  - `display_color: string`

    Hex color code representing the Workspace in the Anthropic Console.

  - `external_key_id: string or null`

    ID of the customer-managed encryption key (CMEK) configuration to use for this
    Workspace. Setting this field requires CMEK to be enabled for your
    organization. When set, data stored for this Workspace is encrypted with the
    referenced key. Create key configurations with the External Keys API. On
    Claude Platform on AWS the value for an AWS KMS key is the key's ARN, and your
    organization's own key must be a single-Region key in the same Region as the
    Workspace. If that key is outside the Workspace's AWS account, it can be attached
    only by updating an active Workspace. On that platform the key is validated
    against this Workspace when it is attached, so a key-policy problem is reported
    as an error on this request. This field is write-once: once a key is attached to
    a Workspace it cannot be detached or replaced. To rotate key material, rotate
    the underlying key on your cloud KMS; the `external_key_id` stays the same.

  - `name: string`

    Name of the Workspace.

  - `tags: map[string]`

    User-defined tags as string key-value pairs. Keys may not begin with `anthropic`.

  - `user_profile_id: string or null`

    ID of the user profile attached to the Workspace, or null if it has none. Every inference request through a Workspace that has a user profile must name that profile.

### Workspace Created Incomplete Error Details

- `WorkspaceCreatedIncompleteErrorDetails object`

  - `error_code: "workspace_created_incomplete"`

  - `workspace_id: string`

    ID of the Workspace the request created.

### Workspace Member

- `WorkspaceMember object`

  - `type: "workspace_member"`

    Object type.

    For Workspace Members, this is always `"workspace_member"`.

    default: workspace_member

  - `user_id: string`

    ID of the User.

  - `workspace_id: string`

    ID of the Workspace.

  - `workspace_role: WorkspaceRole`

    Role of the Workspace Member.

    - `"workspace_admin"`

    - `"workspace_billing"`

    - `"workspace_developer"`

    - `"workspace_restricted_developer"`

    - `"workspace_user"`

### Workspace Member Limit Exceeded Error Details

- `WorkspaceMemberLimitExceededErrorDetails object`

  - `error_code: "workspace_member_limit_exceeded"`

### Workspace Policy Field

- `WorkspacePolicyField = "external_key_id"`

### Workspace Policy Violation Error Details

- `WorkspacePolicyViolationErrorDetails object`

  - `error_code: "workspace_policy_violation"`

  - `field: WorkspacePolicyField`

    The request field the broken rule applies to. Other values may be returned.

### Workspace Role

- `WorkspaceRole = "workspace_admin" or "workspace_billing" or "workspace_developer" or 2 more`

  - `"workspace_admin"`

  - `"workspace_billing"`

  - `"workspace_developer"`

  - `"workspace_restricted_developer"`

  - `"workspace_user"`

## Errors

### baa_confirmation_required

HTTP status 400

- `error_code: "baa_confirmation_required"`

  The organization has a Business Associate Agreement (BAA), which does not cover Enterprise Frontier Safeguards, so the request changed nothing. Make the change in the Claude Console and confirm that no protected health information (PHI) will be sent to the Workspace.

  - `details: BAAConfirmationRequiredErrorDetails`

    - `error_code: "baa_confirmation_required"`

### key_profile_mismatch

HTTP status 400

- `error_code: "key_profile_mismatch"`

  After this request, the External Key and the Workspace would not have the same user profile. A key and its Workspace must have the same user profile, or both have none.

  - `details: KeyProfileMismatchErrorDetails`

    - `error_code: "key_profile_mismatch"`

### storage_profile_mismatch

HTTP status 400

- `error_code: "storage_profile_mismatch"`

  The Workspace's storage and its user profile don't match: the Workspace and its storage must have the same user profile, or both have none.

  - `details: StorageProfileMismatchErrorDetails`

    - `error_code: "storage_profile_mismatch"`

    - `field: string`

      The storage setting that doesn't match the Workspace's user profile.

### user_profile_cleared

HTTP status 400

- `error_code: "user_profile_cleared"`

  An earlier delete of a user profile removed it from the Workspace, and a user profile can't be attached to that Workspace again. Create a new Workspace for the user profile.

  - `details: UserProfileClearedErrorDetails`

    - `error_code: "user_profile_cleared"`

### workspace_member_limit_exceeded

HTTP status 400

- `error_code: "workspace_member_limit_exceeded"`

  The workspace has reached the member limit that Anthropic set for it.

  - `details: WorkspaceMemberLimitExceededErrorDetails`

    - `error_code: "workspace_member_limit_exceeded"`

### workspace_policy_violation

HTTP status 400

- `error_code: "workspace_policy_violation"`

  The request breaks the organization's Workspace Policy. The message says which rule it broke; an organization admin can see and change the policy in the Console.

  - `details: WorkspacePolicyViolationErrorDetails`

    - `error_code: "workspace_policy_violation"`

    - `field: WorkspacePolicyField`

      The request field the broken rule applies to. Other values may be returned.

### storage_attached_during_archive

HTTP status 409

- `error_code: "storage_attached_during_archive"`

  The Workspace was archived, but External Storage was attached to it during the archive and is still attached. To detach it, archive the Workspace again as a caller with the `data-controls:external-storage:attach` permission.

  - `details: StorageAttachedDuringArchiveErrorDetails`

    - `error_code: "storage_attached_during_archive"`

### workspace_created_incomplete

HTTP status 503

- `error_code: "workspace_created_incomplete"`

  The Workspace was created, but some of what the request asked for did not take effect, or may not have. Don't send the create again. The error's `message` says what to do with the Workspace at `workspace_id`.

  - `details: WorkspaceCreatedIncompleteErrorDetails`

    - `error_code: "workspace_created_incomplete"`

    - `workspace_id: string`

      ID of the Workspace the request created.

## Workspaces › Rate Limits

### List Workspace Rate Limits

**GET** `/v1/organizations/workspaces/{workspace_id}/rate_limits`

List a workspace's rate limits.

By default, returns only the groups and limiter types that have a
workspace-level override. With `include_inherited=true`, returns every
group with organization-level limits the workspace can see, listing for
each the values it inherits from the organization as well as its own
overrides. Each value's `source` says which it is.

When `limit` is omitted, every matching entry is returned in a single
page; when `limit` truncates the result, follow `next_page` to fetch
the remaining entries.

#### Path parameters

- `workspace_id: string`

  The ID of the workspace.

#### Query parameters

- `group_type: optional "batch" or "files" or "model_group" or 3 more`

  Filter by group type.

  - `"batch"`

  - `"files"`

  - `"model_group"`

  - `"skills"`

  - `"token_count"`

  - `"web_search"`

- `include_inherited: optional boolean`

  Also list the limiter values the workspace inherits from the organization, including groups with no workspace-level override.

  default: false

- `limit: optional number`

  Maximum number of items to return per page. Ranges from `1` to `1000`.

  When omitted, every remaining entry is returned in a single page and `next_page` is `null`.

  minimum: 1, maximum: 1000

- `page: optional string`

  Opaque cursor from a previous response's `next_page`.

#### Headers

- `"anthropic-version": optional string`

  The version of the Claude API you want to use.

  Read more about versioning and our version history [here](https://platform.claude.com/docs/en/api/versioning?sdk=http).

#### Returns

- `data: array of WorkspaceRateLimit`

  Rate-limit entries for the workspace: one per group with at least one override, or, with `include_inherited` set to `true`, one per group the workspace can see that has organization-level limits.

  - `type: "workspace_rate_limit"`

    Object type. Always `workspace_rate_limit` for workspace rate-limit entries.

    default: workspace_rate_limit

  - `group: OrganizationRateLimitModelGroup or OrganizationRateLimitBatchGroup or OrganizationRateLimitTokenCountGroup or 3 more`

    The rate-limit group this entry's limits apply to.

    - `OrganizationRateLimitModelGroup object`

      - `type: "model_group"`

        Always `model_group`: a family of models.

        default: model_group

      - `id: string`

        Opaque identifier of the rate-limit group (for example, `rlg_01VPTCmyiu5ZLsWkcxYG2pY8`). It is the same in every organization and never changes, unlike the entry's own identifier, which differs per organization.

      - `display_name: string`

        Human-readable name of the model group (for example, `Claude Sonnet 4.x`). For display only; it may change.

    - `OrganizationRateLimitBatchGroup object`

      - `type: "batch"`

        Always `batch`: the Message Batches API.

        default: batch

      - `id: string`

        Opaque identifier of the rate-limit group (for example, `rlg_01VPTCmyiu5ZLsWkcxYG2pY8`). It is the same in every organization and never changes, unlike the entry's own identifier, which differs per organization.

    - `OrganizationRateLimitTokenCountGroup object`

      - `type: "token_count"`

        Always `token_count`: the Token Count API.

        default: token_count

      - `id: string`

        Opaque identifier of the rate-limit group (for example, `rlg_01VPTCmyiu5ZLsWkcxYG2pY8`). It is the same in every organization and never changes, unlike the entry's own identifier, which differs per organization.

    - `OrganizationRateLimitFilesGroup object`

      - `type: "files"`

        Always `files`: the Files API.

        default: files

      - `id: string`

        Opaque identifier of the rate-limit group (for example, `rlg_01VPTCmyiu5ZLsWkcxYG2pY8`). It is the same in every organization and never changes, unlike the entry's own identifier, which differs per organization.

    - `OrganizationRateLimitSkillsGroup object`

      - `type: "skills"`

        Always `skills`: the Skills API.

        default: skills

      - `id: string`

        Opaque identifier of the rate-limit group (for example, `rlg_01VPTCmyiu5ZLsWkcxYG2pY8`). It is the same in every organization and never changes, unlike the entry's own identifier, which differs per organization.

    - `OrganizationRateLimitWebSearchGroup object`

      - `type: "web_search"`

        Always `web_search`: the Messages API web search tool.

        default: web_search

      - `id: string`

        Opaque identifier of the rate-limit group (for example, `rlg_01VPTCmyiu5ZLsWkcxYG2pY8`). It is the same in every organization and never changes, unlike the entry's own identifier, which differs per organization.

  - `limits: array of WorkspaceRateLimitValue`

    The workspace's limiter values for this group. By default only the limiter types with a workspace-level override are listed. With `include_inherited` set to `true`, the limiter types the workspace inherits from the organization are listed too, each marked by `source`.

    - `type: string`

      The limiter type (for example, `requests_per_minute` or `input_tokens_per_minute_cache_aware`).

    - `org_limit: number or null`

      The organization-level value for the same limiter type, for reference. `null` when the organization has no limit configured for this limiter type.

    - `source: WorkspaceRateLimitWorkspaceSource or WorkspaceRateLimitOrganizationSource`

      Where `value` comes from. `organization` values are listed only when `include_inherited` is `true`, and then `value` equals `org_limit`.

      - `WorkspaceRateLimitWorkspaceSource object`

        - `type: "workspace"`

          Always `workspace`: a workspace-level override is stored.

          default: workspace

      - `WorkspaceRateLimitOrganizationSource object`

        - `type: "organization"`

          Always `organization`: no workspace-level override is stored, so the organization's value applies.

          default: organization

    - `value: number`

      The workspace's value for this limiter type: the workspace-level override when `source.type` is `workspace`, otherwise the organization's value.

  - `models: array of string or null`

    Model names this entry's limits apply to, including aliases. `null` when `group.type` is not `"model_group"`. The list covers the models this workspace has access to, so it can differ between workspaces.

  - `rate_limit_id: string`

    The `id` of the organization's RateLimit entry this entry applies to.

  - `workspace_id: string`

    ID of the Workspace this entry applies to.

- `next_page: string or null`

  Opaque cursor for the next page of results, or `null` when no entries remain beyond this response.

#### Example

```bash
curl https://api.anthropic.com/v1/organizations/workspaces/$WORKSPACE_ID/rate_limits \
    -H 'anthropic-version: 2026-10-21' \
    -H "Authorization: Bearer $ANTHROPIC_API_KEY"
```

##### Response (200)

```json
{
  "data": [
    {
      "group": {
        "id": "id",
        "display_name": "display_name",
        "type": "model_group"
      },
      "limits": [
        {
          "org_limit": 0,
          "source": {
            "type": "workspace"
          },
          "type": "type",
          "value": 0
        }
      ],
      "models": [
        "string"
      ],
      "rate_limit_id": "rate_limit_id",
      "type": "workspace_rate_limit",
      "workspace_id": "workspace_id"
    }
  ],
  "next_page": "next_page"
}
```

#### Example (Claude Platform on AWS)

```bash
curl https://aws-external-anthropic.$AWS_REGION.api.aws/v1/organizations/workspaces/$WORKSPACE_ID/rate_limits \
    -H 'anthropic-version: 2026-10-21' \
    --aws-sigv4 "aws:amz:$AWS_REGION:aws-external-anthropic" \
    --user "$AWS_ACCESS_KEY_ID:$AWS_SECRET_ACCESS_KEY" \
    -H "x-amz-security-token: $AWS_SESSION_TOKEN" \
    -H "anthropic-workspace-id: $ANTHROPIC_AWS_WORKSPACE_ID"
```

#### Example (Google Cloud, Anthropic managed)

```bash
curl https://claude.googleapis.com/v1/projects/$ANTHROPIC_GOOGLE_CLOUD_PROJECT/locations/global/claudeOrganization/invoke/v1/organizations/workspaces/$WORKSPACE_ID/rate_limits \
    -H 'anthropic-version: 2026-10-21' \
    -H "Authorization: Bearer $(gcloud auth application-default print-access-token)"
```

### Set Workspace Rate Limits

**POST** `/v1/organizations/workspaces/{workspace_id}/rate_limits/{rate_limit_id}`

Set or clear rate-limit overrides for one rate-limit group in a workspace.

Only the limiter types named in `limits` change: an integer `value` sets
that type's override and `null` clears it. Types not named keep their
current value. A value above the organization's own limit is stored, but
the organization limit still applies, so the lower of the two is
enforced.

Returns the targeted group's entry with this request applied, in the shape
`GET /v1/organizations/workspaces/{workspace_id}/rate_limits` returns.
Changes take effect within about an hour.

#### Path parameters

- `workspace_id: string`

  The ID of the workspace.

- `rate_limit_id: string`

  The `id` of the organization's rate-limit entry to set overrides for.

#### Headers

- `"anthropic-version": optional string`

  The version of the Claude API you want to use.

  Read more about versioning and our version history [here](https://platform.claude.com/docs/en/api/versioning?sdk=http).

#### Body parameters

- `limits: array of WorkspaceRateLimitUpdateValue`

  Limits to set or clear. Unspecified limit types are unchanged.

  minItems: 1, maxItems: 16

  - `type: WorkspaceRateLimitType`

    Rate limiter type. `input_tokens_per_minute` counts every input token, cache reads included. `input_tokens_per_minute_cache_aware` does not count cache reads, and on current models the organization's input-token limit usually has this type. A workspace limit of either type applies alongside the organization's limit, not in place of it. Because cache reads count toward an `input_tokens_per_minute` limit, it can reject requests that read mostly from the cache while the organization's limit still has room.

    - `"fast_itpmca"`

    - `"fast_otpm"`

    - `"input_tokens_per_minute"`

    - `"input_tokens_per_minute_cache_aware"`

    - `"output_tokens_per_minute"`

    - `"requests_per_minute"`

    - `"tokens_per_day"`

    - `"tokens_per_minute"`

    - `"tool_uses_per_second"`

  - `value: number or null`

    New limit value. Set to null to clear the workspace override and fall back to the organization limit.

    minimum: 0, maximum: 9007199254740991

#### Returns

- `WorkspaceRateLimit object`

  - `type: "workspace_rate_limit"`

    Object type. Always `workspace_rate_limit` for workspace rate-limit entries.

    default: workspace_rate_limit

  - `group: OrganizationRateLimitModelGroup or OrganizationRateLimitBatchGroup or OrganizationRateLimitTokenCountGroup or 3 more`

    The rate-limit group this entry's limits apply to.

    - `OrganizationRateLimitModelGroup object`

      - `type: "model_group"`

        Always `model_group`: a family of models.

        default: model_group

      - `id: string`

        Opaque identifier of the rate-limit group (for example, `rlg_01VPTCmyiu5ZLsWkcxYG2pY8`). It is the same in every organization and never changes, unlike the entry's own identifier, which differs per organization.

      - `display_name: string`

        Human-readable name of the model group (for example, `Claude Sonnet 4.x`). For display only; it may change.

    - `OrganizationRateLimitBatchGroup object`

      - `type: "batch"`

        Always `batch`: the Message Batches API.

        default: batch

      - `id: string`

        Opaque identifier of the rate-limit group (for example, `rlg_01VPTCmyiu5ZLsWkcxYG2pY8`). It is the same in every organization and never changes, unlike the entry's own identifier, which differs per organization.

    - `OrganizationRateLimitTokenCountGroup object`

      - `type: "token_count"`

        Always `token_count`: the Token Count API.

        default: token_count

      - `id: string`

        Opaque identifier of the rate-limit group (for example, `rlg_01VPTCmyiu5ZLsWkcxYG2pY8`). It is the same in every organization and never changes, unlike the entry's own identifier, which differs per organization.

    - `OrganizationRateLimitFilesGroup object`

      - `type: "files"`

        Always `files`: the Files API.

        default: files

      - `id: string`

        Opaque identifier of the rate-limit group (for example, `rlg_01VPTCmyiu5ZLsWkcxYG2pY8`). It is the same in every organization and never changes, unlike the entry's own identifier, which differs per organization.

    - `OrganizationRateLimitSkillsGroup object`

      - `type: "skills"`

        Always `skills`: the Skills API.

        default: skills

      - `id: string`

        Opaque identifier of the rate-limit group (for example, `rlg_01VPTCmyiu5ZLsWkcxYG2pY8`). It is the same in every organization and never changes, unlike the entry's own identifier, which differs per organization.

    - `OrganizationRateLimitWebSearchGroup object`

      - `type: "web_search"`

        Always `web_search`: the Messages API web search tool.

        default: web_search

      - `id: string`

        Opaque identifier of the rate-limit group (for example, `rlg_01VPTCmyiu5ZLsWkcxYG2pY8`). It is the same in every organization and never changes, unlike the entry's own identifier, which differs per organization.

  - `limits: array of WorkspaceRateLimitValue`

    The workspace's limiter values for this group. By default only the limiter types with a workspace-level override are listed. With `include_inherited` set to `true`, the limiter types the workspace inherits from the organization are listed too, each marked by `source`.

    - `type: string`

      The limiter type (for example, `requests_per_minute` or `input_tokens_per_minute_cache_aware`).

    - `org_limit: number or null`

      The organization-level value for the same limiter type, for reference. `null` when the organization has no limit configured for this limiter type.

    - `source: WorkspaceRateLimitWorkspaceSource or WorkspaceRateLimitOrganizationSource`

      Where `value` comes from. `organization` values are listed only when `include_inherited` is `true`, and then `value` equals `org_limit`.

      - `WorkspaceRateLimitWorkspaceSource object`

        - `type: "workspace"`

          Always `workspace`: a workspace-level override is stored.

          default: workspace

      - `WorkspaceRateLimitOrganizationSource object`

        - `type: "organization"`

          Always `organization`: no workspace-level override is stored, so the organization's value applies.

          default: organization

    - `value: number`

      The workspace's value for this limiter type: the workspace-level override when `source.type` is `workspace`, otherwise the organization's value.

  - `models: array of string or null`

    Model names this entry's limits apply to, including aliases. `null` when `group.type` is not `"model_group"`. The list covers the models this workspace has access to, so it can differ between workspaces.

  - `rate_limit_id: string`

    The `id` of the organization's RateLimit entry this entry applies to.

  - `workspace_id: string`

    ID of the Workspace this entry applies to.

#### Errors

Any method can also return the general [HTTP errors](https://platform.claude.com/docs/en/api/errors?sdk=http).

Each code below is the value of `error.details.error_code` in the response body.

- `sandbox_egress_restricted` (HTTP status 403)

  The request came from a Claude sandbox with restricted network access, which is not allowed to make this request. Send it from outside the sandbox, or from a sandbox with unrestricted network access.

#### Example

```bash
curl https://api.anthropic.com/v1/organizations/workspaces/$WORKSPACE_ID/rate_limits/$RATE_LIMIT_ID \
    -H 'Content-Type: application/json' \
    -H 'anthropic-version: 2026-10-21' \
    -H "Authorization: Bearer $ANTHROPIC_API_KEY" \
    -d '{
          "limits": [
            {
              "type": "fast_itpmca",
              "value": 0
            }
          ]
        }'
```

##### Response (200)

```json
{
  "group": {
    "id": "id",
    "display_name": "display_name",
    "type": "model_group"
  },
  "limits": [
    {
      "org_limit": 0,
      "source": {
        "type": "workspace"
      },
      "type": "type",
      "value": 0
    }
  ],
  "models": [
    "string"
  ],
  "rate_limit_id": "rate_limit_id",
  "type": "workspace_rate_limit",
  "workspace_id": "workspace_id"
}
```

#### Example (Claude Platform on AWS)

```bash
curl https://aws-external-anthropic.$AWS_REGION.api.aws/v1/organizations/workspaces/$WORKSPACE_ID/rate_limits/$RATE_LIMIT_ID \
    -H 'Content-Type: application/json' \
    -H 'anthropic-version: 2026-10-21' \
    --aws-sigv4 "aws:amz:$AWS_REGION:aws-external-anthropic" \
    --user "$AWS_ACCESS_KEY_ID:$AWS_SECRET_ACCESS_KEY" \
    -H "x-amz-security-token: $AWS_SESSION_TOKEN" \
    -H "anthropic-workspace-id: $ANTHROPIC_AWS_WORKSPACE_ID" \
    -d '{
          "limits": [
            {
              "type": "fast_itpmca",
              "value": 0
            }
          ]
        }'
```

## Workspaces › Members

### List Workspace Members

**GET** `/v1/organizations/workspaces/{workspace_id}/members`

List Workspace Members

#### Path parameters

- `workspace_id: string`

  ID of the Workspace.

#### Query parameters

- `after_id: optional string`

  ID of the object to use as a cursor for pagination. When provided, returns the page of results immediately after this object.

- `before_id: optional string`

  ID of the object to use as a cursor for pagination. When provided, returns the page of results immediately before this object.

- `limit: optional number`

  Number of items to return per page.

  Defaults to `20`. Ranges from `1` to `1000`.

  default: 20, minimum: 1, maximum: 1000

#### Headers

- `"anthropic-version": optional string`

  The version of the Claude API you want to use.

  Read more about versioning and our version history [here](https://platform.claude.com/docs/en/api/versioning?sdk=http).

#### Returns

- `data: array of WorkspaceMember`

  - `type: "workspace_member"`

    Object type.

    For Workspace Members, this is always `"workspace_member"`.

    default: workspace_member

  - `user_id: string`

    ID of the User.

  - `workspace_id: string`

    ID of the Workspace.

  - `workspace_role: WorkspaceRole`

    Role of the Workspace Member.

    - `"workspace_admin"`

    - `"workspace_billing"`

    - `"workspace_developer"`

    - `"workspace_restricted_developer"`

    - `"workspace_user"`

- `first_id: string or null`

  First ID in the `data` list. Can be used as the `before_id` for the previous page.

- `has_more: boolean`

  Indicates if there are more results in the requested page direction.

- `last_id: string or null`

  Last ID in the `data` list. Can be used as the `after_id` for the next page.

#### Example

```bash
curl https://api.anthropic.com/v1/organizations/workspaces/$WORKSPACE_ID/members \
    -H 'anthropic-version: 2026-10-21' \
    -H "Authorization: Bearer $ANTHROPIC_API_KEY"
```

##### Response (200)

```json
{
  "data": [
    {
      "type": "workspace_member",
      "user_id": "user_01WxYzAbCdEfGhJkMnPqRsTu",
      "workspace_id": "wrkspc_01AbCdEfGhJkLmNpQrStUvWx",
      "workspace_role": "workspace_admin"
    }
  ],
  "first_id": "first_id",
  "has_more": true,
  "last_id": "last_id"
}
```

### Create Workspace Member

**POST** `/v1/organizations/workspaces/{workspace_id}/members`

Create Workspace Member

#### Path parameters

- `workspace_id: string`

  ID of the Workspace.

#### Headers

- `"anthropic-version": optional string`

  The version of the Claude API you want to use.

  Read more about versioning and our version history [here](https://platform.claude.com/docs/en/api/versioning?sdk=http).

#### Body parameters

- `user_id: string`

  ID of the User.

- `workspace_role: NoBillingWorkspaceRole`

  Role of the new Workspace Member. Cannot be `workspace_billing`.

  - `"workspace_admin"`

  - `"workspace_developer"`

  - `"workspace_restricted_developer"`

  - `"workspace_user"`

#### Returns

- `WorkspaceMember object`

  - `type: "workspace_member"`

    Object type.

    For Workspace Members, this is always `"workspace_member"`.

    default: workspace_member

  - `user_id: string`

    ID of the User.

  - `workspace_id: string`

    ID of the Workspace.

  - `workspace_role: WorkspaceRole`

    Role of the Workspace Member.

    - `"workspace_admin"`

    - `"workspace_billing"`

    - `"workspace_developer"`

    - `"workspace_restricted_developer"`

    - `"workspace_user"`

#### Errors

Any method can also return the general [HTTP errors](https://platform.claude.com/docs/en/api/errors?sdk=http).

Each code below is the value of `error.details.error_code` in the response body.

- `workspace_member_limit_exceeded` (HTTP status 400)

  The workspace has reached the member limit that Anthropic set for it.

- `sandbox_egress_restricted` (HTTP status 403)

  The request came from a Claude sandbox with restricted network access, which is not allowed to make this request. Send it from outside the sandbox, or from a sandbox with unrestricted network access.

#### Example

```bash
curl https://api.anthropic.com/v1/organizations/workspaces/$WORKSPACE_ID/members \
    -H 'Content-Type: application/json' \
    -H 'anthropic-version: 2026-10-21' \
    -H "Authorization: Bearer $ANTHROPIC_API_KEY" \
    -d '{
          "user_id": "user_01WxYzAbCdEfGhJkMnPqRsTu",
          "workspace_role": "workspace_admin"
        }'
```

##### Response (200)

```json
{
  "type": "workspace_member",
  "user_id": "user_01WxYzAbCdEfGhJkMnPqRsTu",
  "workspace_id": "wrkspc_01AbCdEfGhJkLmNpQrStUvWx",
  "workspace_role": "workspace_admin"
}
```

### Get Workspace Member

**GET** `/v1/organizations/workspaces/{workspace_id}/members/{user_id}`

Get Workspace Member

#### Path parameters

- `workspace_id: string`

  ID of the Workspace.

- `user_id: string`

  ID of the User.

#### Headers

- `"anthropic-version": optional string`

  The version of the Claude API you want to use.

  Read more about versioning and our version history [here](https://platform.claude.com/docs/en/api/versioning?sdk=http).

#### Returns

- `WorkspaceMember object`

  - `type: "workspace_member"`

    Object type.

    For Workspace Members, this is always `"workspace_member"`.

    default: workspace_member

  - `user_id: string`

    ID of the User.

  - `workspace_id: string`

    ID of the Workspace.

  - `workspace_role: WorkspaceRole`

    Role of the Workspace Member.

    - `"workspace_admin"`

    - `"workspace_billing"`

    - `"workspace_developer"`

    - `"workspace_restricted_developer"`

    - `"workspace_user"`

#### Example

```bash
curl https://api.anthropic.com/v1/organizations/workspaces/$WORKSPACE_ID/members/$USER_ID \
    -H 'anthropic-version: 2026-10-21' \
    -H "Authorization: Bearer $ANTHROPIC_API_KEY"
```

##### Response (200)

```json
{
  "type": "workspace_member",
  "user_id": "user_01WxYzAbCdEfGhJkMnPqRsTu",
  "workspace_id": "wrkspc_01AbCdEfGhJkLmNpQrStUvWx",
  "workspace_role": "workspace_admin"
}
```

### Update Workspace Member

**POST** `/v1/organizations/workspaces/{workspace_id}/members/{user_id}`

Update Workspace Member

#### Path parameters

- `workspace_id: string`

  ID of the Workspace.

- `user_id: string`

  ID of the User.

#### Headers

- `"anthropic-version": optional string`

  The version of the Claude API you want to use.

  Read more about versioning and our version history [here](https://platform.claude.com/docs/en/api/versioning?sdk=http).

#### Body parameters

- `workspace_role: WorkspaceRole`

  New workspace role for the User.

  - `"workspace_admin"`

  - `"workspace_billing"`

  - `"workspace_developer"`

  - `"workspace_restricted_developer"`

  - `"workspace_user"`

#### Returns

- `WorkspaceMember object`

  - `type: "workspace_member"`

    Object type.

    For Workspace Members, this is always `"workspace_member"`.

    default: workspace_member

  - `user_id: string`

    ID of the User.

  - `workspace_id: string`

    ID of the Workspace.

  - `workspace_role: WorkspaceRole`

    Role of the Workspace Member.

    - `"workspace_admin"`

    - `"workspace_billing"`

    - `"workspace_developer"`

    - `"workspace_restricted_developer"`

    - `"workspace_user"`

#### Errors

Any method can also return the general [HTTP errors](https://platform.claude.com/docs/en/api/errors?sdk=http).

Each code below is the value of `error.details.error_code` in the response body.

- `workspace_member_limit_exceeded` (HTTP status 400)

  The workspace has reached the member limit that Anthropic set for it.

- `sandbox_egress_restricted` (HTTP status 403)

  The request came from a Claude sandbox with restricted network access, which is not allowed to make this request. Send it from outside the sandbox, or from a sandbox with unrestricted network access.

#### Example

```bash
curl https://api.anthropic.com/v1/organizations/workspaces/$WORKSPACE_ID/members/$USER_ID \
    -H 'Content-Type: application/json' \
    -H 'anthropic-version: 2026-10-21' \
    -H "Authorization: Bearer $ANTHROPIC_API_KEY" \
    -d '{
          "workspace_role": "workspace_admin"
        }'
```

##### Response (200)

```json
{
  "type": "workspace_member",
  "user_id": "user_01WxYzAbCdEfGhJkMnPqRsTu",
  "workspace_id": "wrkspc_01AbCdEfGhJkLmNpQrStUvWx",
  "workspace_role": "workspace_admin"
}
```

### Delete Workspace Member

**DELETE** `/v1/organizations/workspaces/{workspace_id}/members/{user_id}`

Delete Workspace Member

#### Path parameters

- `workspace_id: string`

  ID of the Workspace.

- `user_id: string`

  ID of the User.

#### Headers

- `"anthropic-version": optional string`

  The version of the Claude API you want to use.

  Read more about versioning and our version history [here](https://platform.claude.com/docs/en/api/versioning?sdk=http).

#### Returns

- `type: "workspace_member_deleted"`

  Deleted object type.

  For Workspace Members, this is always `"workspace_member_deleted"`.

  default: workspace_member_deleted

- `user_id: string`

  ID of the User.

- `workspace_id: string`

  ID of the Workspace.

#### Errors

Any method can also return the general [HTTP errors](https://platform.claude.com/docs/en/api/errors?sdk=http).

Each code below is the value of `error.details.error_code` in the response body.

- `sandbox_egress_restricted` (HTTP status 403)

  The request came from a Claude sandbox with restricted network access, which is not allowed to make this request. Send it from outside the sandbox, or from a sandbox with unrestricted network access.

#### Example

```bash
curl https://api.anthropic.com/v1/organizations/workspaces/$WORKSPACE_ID/members/$USER_ID \
    -X DELETE \
    -H 'anthropic-version: 2026-10-21' \
    -H "Authorization: Bearer $ANTHROPIC_API_KEY"
```

##### Response (200)

```json
{
  "type": "workspace_member_deleted",
  "user_id": "user_01WxYzAbCdEfGhJkMnPqRsTu",
  "workspace_id": "wrkspc_01AbCdEfGhJkLmNpQrStUvWx"
}
```

## Workspaces › Service Accounts

### List Service Account Workspace Members

**GET** `/v1/organizations/workspaces/{workspace_id}/service_accounts`

**Requires an OAuth access token with the `org:admin` scope**, from `ant auth login --scope org:admin` or a workload identity federation rule; Admin API keys are not accepted. See [Manage WIF with the Admin API](https://platform.claude.com/docs/en/manage-claude/wif-admin-api?sdk=http).

List the service accounts that are members of a workspace.

Each entry includes the service account's `workspace_role`. Use `limit`
and the `next_page` cursor to paginate. Archived workspaces return 400;
use `GET /service_accounts/{id}/workspaces` to audit memberships of an
archived workspace. The implicit default-workspace membership is not
included in this list. Memberships of archived service accounts are
omitted from the results.

#### Path parameters

- `workspace_id: string`

  ID of the workspace.

#### Query parameters

- `limit: optional number`

  Number of results per page.

  default: 20, minimum: 1, maximum: 100

- `page: optional string`

  Opaque cursor from a previous response's `next_page`.

#### Headers

- `"anthropic-version": optional string`

  The version of the Claude API you want to use.

  Read more about versioning and our version history [here](https://platform.claude.com/docs/en/api/versioning?sdk=http).

#### Returns

- `data: array of ServiceAccountWorkspaceMember`

  - `type: "service_account_workspace_member"`

    default: service_account_workspace_member

  - `created_by_actor_id: string or null`

    Tagged ID (`user_...`/`svac_...`) of the actor who created this membership.

  - `implicit: boolean or null`

    True when this is the implicit default-workspace membership every service account has when no explicit membership exists. Implicit memberships have role `workspace_user` and cannot be removed.

  - `service_account_id: string`

    Tagged service account ID (`svac_...`).

  - `workspace_id: string`

    Tagged workspace ID (`wrkspc_...`).

  - `workspace_role: WorkspaceRole`

    Role of the service account in this workspace. Service accounts cannot hold the `workspace_billing` role.

    - `"workspace_admin"`

    - `"workspace_billing"`

    - `"workspace_developer"`

    - `"workspace_restricted_developer"`

    - `"workspace_user"`

- `next_page: string or null`

  Opaque cursor for the next page, or null if no more results.

#### Example

```bash
curl https://api.anthropic.com/v1/organizations/workspaces/$WORKSPACE_ID/service_accounts \
    -H 'anthropic-version: 2026-10-21' \
    -H "Authorization: Bearer $ANTHROPIC_API_KEY"
```

##### Response (200)

```json
{
  "data": [
    {
      "created_by_actor_id": "created_by_actor_id",
      "implicit": true,
      "service_account_id": "service_account_id",
      "type": "service_account_workspace_member",
      "workspace_id": "workspace_id",
      "workspace_role": "workspace_admin"
    }
  ],
  "next_page": "next_page"
}
```

### Create Service Account Workspace Member

**POST** `/v1/organizations/workspaces/{workspace_id}/service_accounts`

**Requires an OAuth access token with the `org:admin` scope**, from `ant auth login --scope org:admin` or a workload identity federation rule; Admin API keys are not accepted. See [Manage WIF with the Admin API](https://platform.claude.com/docs/en/manage-claude/wif-admin-api?sdk=http).

Add a service account to a workspace with the given `workspace_role`.

The role determines what the service account can do in the workspace and
which workspace-scoped permissions it can be granted when authenticating
through federation. Every service account is already an implicit
`workspace_user` member of the default workspace; adding it explicitly
assigns a chosen role. If the service account is already an explicit
member of the workspace, its `workspace_role` is replaced with the
value supplied here. Archived workspaces return 400. Archived service
accounts cannot be added and are rejected.

#### Path parameters

- `workspace_id: string`

  ID of the workspace.

#### Headers

- `"anthropic-version": optional string`

  The version of the Claude API you want to use.

  Read more about versioning and our version history [here](https://platform.claude.com/docs/en/api/versioning?sdk=http).

#### Body parameters

- `service_account_id: string`

  Tagged service account ID to add.

- `workspace_role: NoBillingWorkspaceRole`

  Role to assign to the service account in this workspace.

  - `"workspace_admin"`

  - `"workspace_developer"`

  - `"workspace_restricted_developer"`

  - `"workspace_user"`

#### Returns

- `ServiceAccountWorkspaceMember object`

  - `type: "service_account_workspace_member"`

    default: service_account_workspace_member

  - `created_by_actor_id: string or null`

    Tagged ID (`user_...`/`svac_...`) of the actor who created this membership.

  - `implicit: boolean or null`

    True when this is the implicit default-workspace membership every service account has when no explicit membership exists. Implicit memberships have role `workspace_user` and cannot be removed.

  - `service_account_id: string`

    Tagged service account ID (`svac_...`).

  - `workspace_id: string`

    Tagged workspace ID (`wrkspc_...`).

  - `workspace_role: WorkspaceRole`

    Role of the service account in this workspace. Service accounts cannot hold the `workspace_billing` role.

    - `"workspace_admin"`

    - `"workspace_billing"`

    - `"workspace_developer"`

    - `"workspace_restricted_developer"`

    - `"workspace_user"`

#### Errors

Any method can also return the general [HTTP errors](https://platform.claude.com/docs/en/api/errors?sdk=http).

Each code below is the value of `error.details.error_code` in the response body.

- `sandbox_egress_restricted` (HTTP status 403)

  The request came from a Claude sandbox with restricted network access, which is not allowed to make this request. Send it from outside the sandbox, or from a sandbox with unrestricted network access.

#### Example

```bash
curl https://api.anthropic.com/v1/organizations/workspaces/$WORKSPACE_ID/service_accounts \
    -H 'Content-Type: application/json' \
    -H 'anthropic-version: 2026-10-21' \
    -H "Authorization: Bearer $ANTHROPIC_API_KEY" \
    -d '{
          "service_account_id": "svac_01SDCCSbTxrXDpWc1phhtcfK",
          "workspace_role": "workspace_admin"
        }'
```

##### Response (200)

```json
{
  "created_by_actor_id": "created_by_actor_id",
  "implicit": true,
  "service_account_id": "service_account_id",
  "type": "service_account_workspace_member",
  "workspace_id": "workspace_id",
  "workspace_role": "workspace_admin"
}
```

### Get Service Account Workspace Member

**GET** `/v1/organizations/workspaces/{workspace_id}/service_accounts/{service_account_id}`

**Requires an OAuth access token with the `org:admin` scope**, from `ant auth login --scope org:admin` or a workload identity federation rule; Admin API keys are not accepted. See [Manage WIF with the Admin API](https://platform.claude.com/docs/en/manage-claude/wif-admin-api?sdk=http).

Retrieve a service account's membership in a workspace.

Returns the membership record, including the service account's
`workspace_role` in this workspace. Archived workspaces return 400. For
the default workspace, returns the implicit (`implicit: true`)
membership when no explicit membership exists; an explicitly added
membership is returned with its assigned role. An archived service
account returns 404.

#### Path parameters

- `workspace_id: string`

  ID of the workspace.

- `service_account_id: string`

  ID of the service account.

#### Headers

- `"anthropic-version": optional string`

  The version of the Claude API you want to use.

  Read more about versioning and our version history [here](https://platform.claude.com/docs/en/api/versioning?sdk=http).

#### Returns

- `ServiceAccountWorkspaceMember object`

  - `type: "service_account_workspace_member"`

    default: service_account_workspace_member

  - `created_by_actor_id: string or null`

    Tagged ID (`user_...`/`svac_...`) of the actor who created this membership.

  - `implicit: boolean or null`

    True when this is the implicit default-workspace membership every service account has when no explicit membership exists. Implicit memberships have role `workspace_user` and cannot be removed.

  - `service_account_id: string`

    Tagged service account ID (`svac_...`).

  - `workspace_id: string`

    Tagged workspace ID (`wrkspc_...`).

  - `workspace_role: WorkspaceRole`

    Role of the service account in this workspace. Service accounts cannot hold the `workspace_billing` role.

    - `"workspace_admin"`

    - `"workspace_billing"`

    - `"workspace_developer"`

    - `"workspace_restricted_developer"`

    - `"workspace_user"`

#### Example

```bash
curl https://api.anthropic.com/v1/organizations/workspaces/$WORKSPACE_ID/service_accounts/$SERVICE_ACCOUNT_ID \
    -H 'anthropic-version: 2026-10-21' \
    -H "Authorization: Bearer $ANTHROPIC_API_KEY"
```

##### Response (200)

```json
{
  "created_by_actor_id": "created_by_actor_id",
  "implicit": true,
  "service_account_id": "service_account_id",
  "type": "service_account_workspace_member",
  "workspace_id": "workspace_id",
  "workspace_role": "workspace_admin"
}
```

### Update Service Account Workspace Member

**POST** `/v1/organizations/workspaces/{workspace_id}/service_accounts/{service_account_id}`

**Requires an OAuth access token with the `org:admin` scope**, from `ant auth login --scope org:admin` or a workload identity federation rule; Admin API keys are not accepted. See [Manage WIF with the Admin API](https://platform.claude.com/docs/en/manage-claude/wif-admin-api?sdk=http).

Change a service account's role in a workspace.

The new `workspace_role` replaces the current one. Only explicit
memberships can be updated; to set a role on the implicit
default-workspace membership, add the service account explicitly with
`POST /workspaces/{workspace_id}/service_accounts`. Archived workspaces
return 400. Archived service accounts cannot be updated and are
rejected.

#### Path parameters

- `workspace_id: string`

  ID of the workspace.

- `service_account_id: string`

  ID of the service account.

#### Headers

- `"anthropic-version": optional string`

  The version of the Claude API you want to use.

  Read more about versioning and our version history [here](https://platform.claude.com/docs/en/api/versioning?sdk=http).

#### Body parameters

- `workspace_role: NoBillingWorkspaceRole`

  New role for the service account in this workspace.

  - `"workspace_admin"`

  - `"workspace_developer"`

  - `"workspace_restricted_developer"`

  - `"workspace_user"`

#### Returns

- `ServiceAccountWorkspaceMember object`

  - `type: "service_account_workspace_member"`

    default: service_account_workspace_member

  - `created_by_actor_id: string or null`

    Tagged ID (`user_...`/`svac_...`) of the actor who created this membership.

  - `implicit: boolean or null`

    True when this is the implicit default-workspace membership every service account has when no explicit membership exists. Implicit memberships have role `workspace_user` and cannot be removed.

  - `service_account_id: string`

    Tagged service account ID (`svac_...`).

  - `workspace_id: string`

    Tagged workspace ID (`wrkspc_...`).

  - `workspace_role: WorkspaceRole`

    Role of the service account in this workspace. Service accounts cannot hold the `workspace_billing` role.

    - `"workspace_admin"`

    - `"workspace_billing"`

    - `"workspace_developer"`

    - `"workspace_restricted_developer"`

    - `"workspace_user"`

#### Errors

Any method can also return the general [HTTP errors](https://platform.claude.com/docs/en/api/errors?sdk=http).

Each code below is the value of `error.details.error_code` in the response body.

- `sandbox_egress_restricted` (HTTP status 403)

  The request came from a Claude sandbox with restricted network access, which is not allowed to make this request. Send it from outside the sandbox, or from a sandbox with unrestricted network access.

#### Example

```bash
curl https://api.anthropic.com/v1/organizations/workspaces/$WORKSPACE_ID/service_accounts/$SERVICE_ACCOUNT_ID \
    -H 'Content-Type: application/json' \
    -H 'anthropic-version: 2026-10-21' \
    -H "Authorization: Bearer $ANTHROPIC_API_KEY" \
    -d '{
          "workspace_role": "workspace_admin"
        }'
```

##### Response (200)

```json
{
  "created_by_actor_id": "created_by_actor_id",
  "implicit": true,
  "service_account_id": "service_account_id",
  "type": "service_account_workspace_member",
  "workspace_id": "workspace_id",
  "workspace_role": "workspace_admin"
}
```

### Delete Service Account Workspace Member

**DELETE** `/v1/organizations/workspaces/{workspace_id}/service_accounts/{service_account_id}`

**Requires an OAuth access token with the `org:admin` scope**, from `ant auth login --scope org:admin` or a workload identity federation rule; Admin API keys are not accepted. See [Manage WIF with the Admin API](https://platform.claude.com/docs/en/manage-claude/wif-admin-api?sdk=http).

Remove a service account from a workspace.

Removal is idempotent (returns 200 even if the membership was already
removed). A DELETE against the implicit default-workspace membership
returns 200 but is a no-op and the membership persists; deleting an
explicit default-workspace row reverts to the implicit `workspace_user`
membership. Archived workspaces return 400.

#### Path parameters

- `workspace_id: string`

  ID of the workspace.

- `service_account_id: string`

  ID of the service account.

#### Headers

- `"anthropic-version": optional string`

  The version of the Claude API you want to use.

  Read more about versioning and our version history [here](https://platform.claude.com/docs/en/api/versioning?sdk=http).

#### Returns

- `type: "service_account_workspace_member_deleted"`

  default: service_account_workspace_member_deleted

- `service_account_id: string`

  Tagged service account ID (`svac_...`) named in the delete request. Removal is idempotent; see the endpoint description for the implicit-membership no-op.

- `workspace_id: string`

  Tagged workspace ID (`wrkspc_...`) named in the delete request.

#### Errors

Any method can also return the general [HTTP errors](https://platform.claude.com/docs/en/api/errors?sdk=http).

Each code below is the value of `error.details.error_code` in the response body.

- `sandbox_egress_restricted` (HTTP status 403)

  The request came from a Claude sandbox with restricted network access, which is not allowed to make this request. Send it from outside the sandbox, or from a sandbox with unrestricted network access.

#### Example

```bash
curl https://api.anthropic.com/v1/organizations/workspaces/$WORKSPACE_ID/service_accounts/$SERVICE_ACCOUNT_ID \
    -X DELETE \
    -H 'anthropic-version: 2026-10-21' \
    -H "Authorization: Bearer $ANTHROPIC_API_KEY"
```

##### Response (200)

```json
{
  "service_account_id": "service_account_id",
  "type": "service_account_workspace_member_deleted",
  "workspace_id": "workspace_id"
}
```