---
title: Workspaces
url: https://platform.claude.com/docs/en/api/organization/telemetry_destinations/workspaces
---

# Workspaces

## List Telemetry Destination Workspaces

**GET** `/v1/organizations/telemetry_destinations/{destination_id}/workspaces`

List the workspaces on a destination's workspace list, newest entry first.

A destination whose `workspaces.type` is `all` doesn't have a list, so its page is empty. The list includes archived workspaces.

See the [OpenTelemetry export guide](https://platform.claude.com/docs/en/manage-claude/opentelemetry/api?sdk=http#choose-workspaces-for-a-destination) to learn more about choosing the workspaces of a destination.

### Path parameters

- `destination_id: string`

  ID of the destination (`tdst_...`).

### Query parameters

- `limit: optional number`

  Number of entries to return per page, between 1 and 1,000. Defaults to 20.

  format: int32

- `page: optional string`

  Opaque cursor from a previous response's `next_page`. Leave it out to get the first page.

### Headers

- `"anthropic-version": optional string`

  The version of the Claude API you want to use.

  Read more about versioning and our version history [here](https://platform.claude.com/docs/en/api/versioning?sdk=http).

### Returns

- `data: array of TelemetryDestinationWorkspace`

  Entries on this page, newest first.

  - `type: "telemetry_destination_workspace"`

  - `created_at: string`

    Time the workspace was added to the list.

    format: date-time

  - `telemetry_destination_id: string`

    ID of the telemetry destination (`tdst_...`).

  - `workspace_id: string`

    ID of the workspace (`wrkspc_...`).

- `next_page: string or null`

  Cursor for the next page. Null on the last page.

### Example

```bash
curl https://api.anthropic.com/v1/organizations/telemetry_destinations/$DESTINATION_ID/workspaces \
    -H 'anthropic-version: 2026-10-21' \
    -H "Authorization: Bearer $ANTHROPIC_API_KEY"
```

#### Response (200)

```json
{
  "data": [
    {
      "created_at": "2019-12-27T18:11:19.117Z",
      "telemetry_destination_id": "telemetry_destination_id",
      "type": "telemetry_destination_workspace",
      "workspace_id": "workspace_id"
    }
  ],
  "next_page": "next_page"
}
```

### Example (Claude Platform on AWS)

```bash
curl https://aws-external-anthropic.$AWS_REGION.api.aws/v1/organizations/telemetry_destinations/$DESTINATION_ID/workspaces \
    -H 'anthropic-version: 2026-10-21' \
    --aws-sigv4 "aws:amz:$AWS_REGION:aws-external-anthropic" \
    --user "$AWS_ACCESS_KEY_ID:$AWS_SECRET_ACCESS_KEY" \
    -H "x-amz-security-token: $AWS_SESSION_TOKEN" \
    -H "anthropic-workspace-id: $ANTHROPIC_AWS_WORKSPACE_ID"
```

### Example (Google Cloud, Anthropic managed)

```bash
curl https://claude.googleapis.com/v1/projects/$ANTHROPIC_GOOGLE_CLOUD_PROJECT/locations/global/claudeOrganization/invoke/v1/organizations/telemetry_destinations/$DESTINATION_ID/workspaces \
    -H 'anthropic-version: 2026-10-21' \
    -H "Authorization: Bearer $(gcloud auth application-default print-access-token)"
```

## Add a Telemetry Destination Workspace

**POST** `/v1/organizations/telemetry_destinations/{destination_id}/workspaces/{workspace_id}`

Add one workspace to a destination's workspace list.

Under `include` the workspace's spans start going to the destination. Under `exclude` they stop. A list holds at most 1,000 workspaces.

Adding a workspace that is already on the list changes nothing and returns the existing entry. An archived workspace that isn't on the list yet can't be added. A destination whose `workspaces.type` is `all` doesn't have a list, so the API returns 400. To change which workspaces such a destination covers, update its `workspaces`.

See the [OpenTelemetry export guide](https://platform.claude.com/docs/en/manage-claude/opentelemetry/api?sdk=http#choose-workspaces-for-a-destination) to learn more about choosing the workspaces of a destination.

### Path parameters

- `destination_id: string`

  ID of the destination (`tdst_...`).

- `workspace_id: string`

  ID of the workspace to add (`wrkspc_...`).

### Headers

- `"anthropic-version": optional string`

  The version of the Claude API you want to use.

  Read more about versioning and our version history [here](https://platform.claude.com/docs/en/api/versioning?sdk=http).

### Returns

- `TelemetryDestinationWorkspace object`

  A workspace on a telemetry destination's workspace list.

  Under `include`, the destination covers the workspace. Under `exclude`, the destination covers every workspace except this one. The entry doesn't have an `id`. Its `telemetry_destination_id` and `workspace_id` together identify it.

  - `type: "telemetry_destination_workspace"`

  - `created_at: string`

    Time the workspace was added to the list.

    format: date-time

  - `telemetry_destination_id: string`

    ID of the telemetry destination (`tdst_...`).

  - `workspace_id: string`

    ID of the workspace (`wrkspc_...`).

### Example

```bash
curl https://api.anthropic.com/v1/organizations/telemetry_destinations/$DESTINATION_ID/workspaces/$WORKSPACE_ID \
    -X POST \
    -H 'Content-Length: 0' \
    -H 'anthropic-version: 2026-10-21' \
    -H "Authorization: Bearer $ANTHROPIC_API_KEY"
```

#### Response (200)

```json
{
  "created_at": "2019-12-27T18:11:19.117Z",
  "telemetry_destination_id": "telemetry_destination_id",
  "type": "telemetry_destination_workspace",
  "workspace_id": "workspace_id"
}
```

### Example (Claude Platform on AWS)

```bash
curl https://aws-external-anthropic.$AWS_REGION.api.aws/v1/organizations/telemetry_destinations/$DESTINATION_ID/workspaces/$WORKSPACE_ID \
    -X POST \
    -H 'anthropic-version: 2026-10-21' \
    --aws-sigv4 "aws:amz:$AWS_REGION:aws-external-anthropic" \
    --user "$AWS_ACCESS_KEY_ID:$AWS_SECRET_ACCESS_KEY" \
    -H "x-amz-security-token: $AWS_SESSION_TOKEN" \
    -H "anthropic-workspace-id: $ANTHROPIC_AWS_WORKSPACE_ID"
```

### Example (Google Cloud, Anthropic managed)

```bash
curl https://claude.googleapis.com/v1/projects/$ANTHROPIC_GOOGLE_CLOUD_PROJECT/locations/global/claudeOrganization/invoke/v1/organizations/telemetry_destinations/$DESTINATION_ID/workspaces/$WORKSPACE_ID \
    -X POST \
    -H 'Content-Length: 0' \
    -H 'anthropic-version: 2026-10-21' \
    -H "Authorization: Bearer $(gcloud auth application-default print-access-token)"
```

## Remove a Telemetry Destination Workspace

**DELETE** `/v1/organizations/telemetry_destinations/{destination_id}/workspaces/{workspace_id}`

Remove one workspace from a destination's workspace list.

Under `include` the workspace's spans stop going to the destination. Under `exclude` they start. An archived workspace can be removed too.

The API returns 404 when the workspace isn't on the list. A destination whose `workspaces.type` is `all` doesn't have a list, so the API returns 400.

See the [OpenTelemetry export guide](https://platform.claude.com/docs/en/manage-claude/opentelemetry/api?sdk=http#choose-workspaces-for-a-destination) to learn more about choosing the workspaces of a destination.

### Path parameters

- `destination_id: string`

  ID of the destination (`tdst_...`).

- `workspace_id: string`

  ID of the workspace to remove (`wrkspc_...`).

### Headers

- `"anthropic-version": optional string`

  The version of the Claude API you want to use.

  Read more about versioning and our version history [here](https://platform.claude.com/docs/en/api/versioning?sdk=http).

### Returns

- `DeletedTelemetryDestinationWorkspace object`

  Confirmation that a workspace was removed from a destination's list.

  - `type: "telemetry_destination_workspace_deleted"`

  - `telemetry_destination_id: string`

    ID of the telemetry destination (`tdst_...`).

  - `workspace_id: string`

    ID of the workspace that was removed (`wrkspc_...`).

### Example

```bash
curl https://api.anthropic.com/v1/organizations/telemetry_destinations/$DESTINATION_ID/workspaces/$WORKSPACE_ID \
    -X DELETE \
    -H 'anthropic-version: 2026-10-21' \
    -H "Authorization: Bearer $ANTHROPIC_API_KEY"
```

#### Response (200)

```json
{
  "telemetry_destination_id": "telemetry_destination_id",
  "type": "telemetry_destination_workspace_deleted",
  "workspace_id": "workspace_id"
}
```

### Example (Claude Platform on AWS)

```bash
curl https://aws-external-anthropic.$AWS_REGION.api.aws/v1/organizations/telemetry_destinations/$DESTINATION_ID/workspaces/$WORKSPACE_ID \
    -X DELETE \
    -H 'anthropic-version: 2026-10-21' \
    --aws-sigv4 "aws:amz:$AWS_REGION:aws-external-anthropic" \
    --user "$AWS_ACCESS_KEY_ID:$AWS_SECRET_ACCESS_KEY" \
    -H "x-amz-security-token: $AWS_SESSION_TOKEN" \
    -H "anthropic-workspace-id: $ANTHROPIC_AWS_WORKSPACE_ID"
```

### Example (Google Cloud, Anthropic managed)

```bash
curl https://claude.googleapis.com/v1/projects/$ANTHROPIC_GOOGLE_CLOUD_PROJECT/locations/global/claudeOrganization/invoke/v1/organizations/telemetry_destinations/$DESTINATION_ID/workspaces/$WORKSPACE_ID \
    -X DELETE \
    -H 'anthropic-version: 2026-10-21' \
    -H "Authorization: Bearer $(gcloud auth application-default print-access-token)"
```

## Domain types

### Deleted Telemetry Destination Workspace

- `DeletedTelemetryDestinationWorkspace object`

  Confirmation that a workspace was removed from a destination's list.

  - `type: "telemetry_destination_workspace_deleted"`

  - `telemetry_destination_id: string`

    ID of the telemetry destination (`tdst_...`).

  - `workspace_id: string`

    ID of the workspace that was removed (`wrkspc_...`).

### Telemetry Destination Workspace

- `TelemetryDestinationWorkspace object`

  A workspace on a telemetry destination's workspace list.

  Under `include`, the destination covers the workspace. Under `exclude`, the destination covers every workspace except this one. The entry doesn't have an `id`. Its `telemetry_destination_id` and `workspace_id` together identify it.

  - `type: "telemetry_destination_workspace"`

  - `created_at: string`

    Time the workspace was added to the list.

    format: date-time

  - `telemetry_destination_id: string`

    ID of the telemetry destination (`tdst_...`).

  - `workspace_id: string`

    ID of the workspace (`wrkspc_...`).